# Changelog

## 2.1.358

- Windows: Improved auto mode to check an `rm` in Git Bash whose target isn't written out, such as `cd out && rm -rf *`, instead of asking or refusing

## 2.1.357

- Bug fixes and reliability improvements

## 2.1.356

- Bug fixes and reliability improvements

## 2.1.355

- Bug fixes and reliability improvements

## 2.1.354

- Added Claude Opus 5.6 (`claude-opus-5-6`), now the default Opus model on most plans and providers — 1M context, $4/$20 per Mtok
- Added Claude Sonnet 5.6 (`claude-sonnet-5-6`), now the default Sonnet model on most plans and providers — 1M context, $2/$10 per Mtok
- Changed Opus 5.5 and Sonnet 5.5 picks saved to your account to move to 5.6 (on Enterprise, once an admin allows it); model IDs in settings stay. To go back, use `/model claude-opus-5-5`
- Changed effort to start at medium on Opus 5.6 and Sonnet 5.6: a level or auto-compact window you saved for Opus 5.5 or Sonnet 5.5 doesn't carry over. Set it again with `/effort` or `/autocompact`
- On Enterprise plans, Opus 5.6 and Sonnet 5.6 are off at first, and an admin can turn them on. `opus`, `sonnet` and saved 5.5 picks then use them; the default stays on Opus 5.5 for now
- Opus 5.6 and Sonnet 5.6 aren't available yet on Amazon Bedrock's Mantle endpoint (`bedrock-mantle`)
- Added fast mode for Opus 5.6 on Google Cloud's Agent Platform (Vertex) and Claude Models on Google Cloud (Anthropic managed)
- Changed new sessions with fast mode on, in the terminal and VS Code, to stay on Opus 5.5 where Opus 5.6 can't run fast; pick Opus 5.6 in the model menu to switch
- Changed the default Opus to one that requires data retention, unless your organization is confirmed for zero data retention with it; to stay on Opus 5.5, set `ANTHROPIC_DEFAULT_OPUS_MODEL`
- Changed the Claude apps gateway to stay on the 5.5 models: `auto_include_builtin_models` leaves out Opus 5.6 and Sonnet 5.6, which are refused until an admin lists them under `models`
- Changed the default model on Microsoft Foundry to Sonnet 5.6. Deploy `claude-sonnet-5-6`, or set `ANTHROPIC_DEFAULT_SONNET_MODEL` to a model you have deployed
- Changed Amazon Bedrock to stay on an older Opus and Sonnet in the EU, Japan and Australia while they have no 5.6 profile; `ANTHROPIC_BEDROCK_REGION_PREFIX=global` moves all models to global profiles
- Changed Opus and Sonnet to 5.6 on Google Cloud's Agent Platform and most Bedrock regions. With no quota, requests fail or hang: set `ANTHROPIC_DEFAULT_OPUS_MODEL` and `ANTHROPIC_DEFAULT_SONNET_MODEL`
- Changed `sonnet` and `opusplan` to Sonnet 5.6 in most Bedrock regions (was 4.5) and on Claude Platform on AWS (was 4.6), which turns the to-do list off; `CLAUDE_CODE_ENABLE_TODO_TOOLS=1` keeps it
- Changed terminal and VS Code sessions moved to Sonnet 5.6 on Amazon Bedrock to start in auto mode if no mode is set; set `disableAutoMode` to `"disable"` to stop it
- Added sending local files to connectors that support it (terminal, VS Code, desktop app; not `-p`). Claude asks before the first file to each. On Team and Enterprise, an owner turns on File transfers
- Added saving files that connectors offer, in `connector-downloads` under `~/.claude/projects` (terminal, VS Code, desktop app; not `-p`). On Team and Enterprise, an owner turns on File transfers
- Added Shift+Up/Down (Apple Terminal: Ctrl+X then = or -) to set effort (on clouds, newest models only); not on Claude apps gateway or Claude API with telemetry off (anthropics/claude-code#61904)
- Added `sandbox.filesystem.ask`: paths that sandboxed commands can't open until you allow them on a prompt
- Added a notice when you resume a conversation in a terminal while it's still open in the desktop app or another terminal, because the two can't see each other's work
- Added a start-up warning and a `/status` line when auto memory's `MEMORY.md` is over its 200-line or 25KB load limit
- Added horizontal scrolling with the mouse for wide tables and code blocks in fullscreen, except on third-party providers; set `CLAUDE_CODE_HORIZONTAL_SCROLL=0` to wrap them instead
- Added image thumbnails to the fullscreen transcript in iTerm2 3.7.9 and later, except in tmux and on third-party providers
- Fixed `claude -p --json-schema` and workflow agents with a schema reporting success when the content filter stopped the reply (regression in 2.1.353)
- Fixed updates through npm failing on Linux and macOS when the home folder's path has a backslash (regression in 2.1.353)
- Fixed `/code-review --base <branch>` often reviewing that branch instead of your own changes (regression in 2.1.349)
- Fixed subagents limited to Read, Grep and Glob receiving your recent messages in auto mode (regression in 2.1.347)
- Fixed deleting a background session removing its worktree along with the uncommitted changes of another stopped session that was started inside it
- Fixed a background subagent with its own worktree editing your main checkout if it had changed nothing yet and was resumed after a usage limit or its turn limit
- Fixed worktrees and branches of finished agents sometimes being left behind when several agents end at the same time
- Fixed saves over sshfs emptying or corrupting a file when the server could not store the new content; the save now fails and the old file is kept
- Fixed the late or missing warning in the terminal when a broken link or a file in `~/.claude/projects` stops a conversation from being saved: it now shows at the first failed save and names the folder
- Fixed pressing Up after you queued a slash command such as `/clear` and then a message: it joined the two, so the message was never sent
- Fixed `claude -p` sometimes exiting before a background subagent reported back, when its Monitor or background command ended or it got a message just as it finished
- Fixed `claude -p` stopping background subagents and workflows after 10 minutes while a scheduled wakeup still kept the run open
- Fixed `claude -p` sometimes staying open after background work had finished, and then ending on a second answer, because of a fallback timer that Claude had set
- Fixed `claude -p` sometimes printing no reply when it was stopped by SIGTERM or Ctrl+C while waiting for background work
- Fixed `claude -p` exiting 1 with "No messages returned from query" when a usage-limit update arrived after the result (anthropics/claude-code#103253)
- Fixed `claude -p --json-schema` returning no structured output when `--agent` names an agent with a `tools` list
- Fixed prompt cache misses after a restart in `claude -p` and Agent SDK sessions, caused by a hint about charts in the system prompt that came and went
- Fixed a subagent losing the result of its own subagent if that ran over two minutes, in cloud sessions
- Fixed Claude blindly repeating a tool call after a cloud session was shut down mid-reply: it's now told that the call had started and its outcome is unknown
- Fixed Claude stopping partway to ask what to do when you request more subagents than can run at once: it now starts the rest as others finish
- Fixed Claude sometimes launching the next batch of subagents right after you stop all agents with Ctrl+X Ctrl+K
- Fixed the web search limit not resetting for running subagents after you send a follow-up message in the desktop app, VS Code and cloud sessions
- Fixed `claude stop`, `attach`, `logs`, `respawn` and `rm` not accepting the full session ID that `/status` shows
- Fixed the reply box in `claude agents` closing when the list re-sorted, which sent the rest of the reply to a new or different session
- Fixed reminders and `/loop` running twice when a session is open in two windows: they now run once, in the window you last wrote in
- Fixed Claude sometimes starting again by itself while a `/goal` is active: within a minute after you press Esc, or at a check-in after a usage limit resets when you've turned off auto-continue
- Fixed `/goal` not setting a goal, or losing the file, when sent with a file attached in cloud and Remote Control sessions
- Fixed `claude --model default` failing on Amazon Bedrock, Google Cloud's Agent Platform and Microsoft Foundry when the default model isn't enabled
- Fixed turns failing on Foundry, Bedrock and Vertex when a model alias and its `--fallback-model` or `fallbackModel` list were all unavailable: an older version of the model now answers
- Fixed skills and commands with `model: opus` or `sonnet` using the session's model when `availableModels` or your organization allows only an older version
- Fixed the offer of a newer model on Bedrock and Vertex: a Yes could move a pinned model to another region, such as from `eu.` to `global.`, and the offer came back if project settings pin the model
- Fixed `/model` replacing a saved alias such as `sonnet` or `opus[1m]` with a fixed model ID when you pressed Enter on its row with a third-party provider, so it stopped following newer models
- Fixed picking Sonnet in `/model` on Microsoft Foundry or Bedrock Mantle making later sessions fail when the newest Sonnet isn't available
- Fixed requests failing when a Claude apps gateway lists a model only under a provider's ID, such as `eu.anthropic.claude-opus-5-5`, and `haiku` and background requests when it lists only Haiku 5.5
- Fixed conversations on the default model sometimes switching models when the login expired partway through and was renewed with `/login`
- Fixed a session staying on a skill's or command's `model`, meant for one turn, after you move it to the background or use `--continue` or `--resume`
- Fixed fast mode staying on for the rest of the turn and in subagents after it was switched off
- Fixed long replies on Microsoft Foundry and Google Vertex AI being cut off after 5 minutes while the server was still sending keep-alive pings
- Fixed long answers on Amazon Bedrock never arriving, or being given up after 5 minutes and requested again, with `CLAUDE_CODE_DISABLE_EXPERIMENTAL_BETAS` set or after a stream fails
- Fixed every message and `/compact` failing with "does not support image input" after an image reached a model that takes none; it now answers without images instead of using `--fallback-model`
- Fixed an API error when a damaged PNG was read or pasted, and good images being dropped from the conversation when the Claude API refused a damaged one beside them
- Fixed every later message failing behind some gateways after a command printed NUL bytes, as `find -print0` does
- Fixed sign-in failing for some MCP servers that use Microsoft Entra ID, because Claude Code added a slash to the server's address
- Fixed `claude mcp login` signing you out of the MCP server when run without a terminal, such as in CI or over `ssh` without `-t`
- Fixed `/mcp` and `claude mcp list`, `get` and `login` showing raw HTML when an MCP server answers client registration with an error page; they now say what to check, such as the API key
- Fixed `mcp_tool` hooks sometimes being skipped just after their MCP server's session expired, mainly in `claude -p` and the SDK, and staying off after a remote HTTPS server had refused connections; set `"onFailure": "block"` to block the action when the hook gives no answer
- Fixed SessionStart, Setup, CwdChanged and FileChanged hooks being skipped when the config folder is read-only
- Fixed prompt hooks giving no verdict behind a gateway that doesn't serve the default model yet: they now also try the older model that the conversation falls back to
- Fixed a plugin newly enabled in server-managed settings staying off in VS Code and the desktop app while older settings were cached
- Fixed a missing warning for MCP deny and ask rules with a `C:/` path and no parameter name, and Claude not being told when a rule it saves, such as a `Write(path)` deny rule, won't work
- Fixed auto mode blocking safe actions behind gateways that send the stop reason `END_TURN` in capitals
- Fixed auto mode asking for permission when `cp`, or `sed -n` with `$` or a pattern, only reads a file through a symlink that leads out of the working directories
- Fixed auto mode making parallel subagents repeat Claude in Chrome actions when they work on different sites
- Fixed memory growing with every tool call in auto mode in repositories with many tracked branches
- Fixed needless Bash permission prompts on Bedrock, Vertex, Foundry and gateways: for a `cd` and then only allowed reads when a `Read` deny rule is set, and for `$$(` that is only text
- Fixed `/permissions` sometimes showing none of a project's saved rules in an open session
- Fixed Claude asking you to approve entering a worktree, then failing with "Cannot enter an existing worktree", in sessions that started outside a git repository
- Fixed some healthy worktrees being refused, with advice to remove their `.git` entry, when `git` was briefly slow to answer, as on a busy Windows machine
- Fixed `grep` in the Bash tool hiding lines or keeping blank ones with filters such as `grep -vE '(^#|^\s*$)'`
- Fixed `module`, `ml` and `spack` not being found in Bash commands on accounts that have no `~/.bashrc` or `~/.zshrc`
- Fixed `fnm use` having no effect in Claude Desktop's Code tab on Macs with fnm set up in `~/.zshrc`
- Fixed Claude not being told that a command's long output was cut when it couldn't be saved, or that Grep and Glob results are partial when a message sent with "Send now" stopped the search
- Fixed sandboxed commands sometimes failing to start on Linux when several sessions run at once, and continuing to run on macOS after Claude Code was killed or crashed
- Fixed a cause of unexpected logouts: an idle session renewing its login while a sleeping laptop was briefly awake
- Fixed every prompt failing with a 401 once the sign-in expired, when a leftover `.oauth_refresh.lock` folder had a file in it
- Fixed your subscription plan not being saved after a brief server or network error during sign-in, which could make Sonnet the default model
- Fixed `/usage` Stats showing token totals two to three times too high: each response now counts once, so your totals drop; saved ones are corrected for days whose transcripts are still on disk
- Fixed `/usage` Stats leaving out Workflow agents and the start of sessions whose transcript is over 100 MB
- Fixed `/feedback` saving a file instead of sending your report, and the session survey not showing in VS Code, on a Console sign-in without an API key
- Fixed Macs failing to connect with `NODE_OPTIONS=--use-system-ca`: on every OS it now keeps the built-in certificates, unless `CLAUDE_CODE_CERT_STORE=system` is set (anthropics/claude-code#91426)
- Fixed push notification switches in `/config` overwriting each other's value across devices, and not saving after the sign-in expired; a failed save now shows a warning
- Fixed a queued message taking the lines you had selected in your IDE for your next message
- Fixed CLAUDE.md imports that go through a link to a file outside the project being left out without asking (anthropics/claude-code#113267)
- Fixed background command and monitor output staying in the temp folder after a normal exit with `--no-session-persistence` or `CLAUDE_CODE_SKIP_PROMPT_HISTORY`; background sessions keep theirs
- Fixed the end of a long prompt being cut off below the task list in fullscreen mode
- Fixed Claude Desktop's Code tab asking for permission to read a file that you attached while Claude was working
- Fixed Claude Desktop's Code tab showing no diff for files that a shell command edited when a `PostToolUse` hook runs for Bash, and sometimes ignoring a project's `alwaysThinkingEnabled` setting
- Fixed model switching failing, and auto mode blocking a command, in Claude Desktop after a third-party provider's token expired
- Linux: Fixed some copied text, such as certificates and Perl code, not pasting in other apps on Wayland when `wl-copy` is installed
- Remote Control: Fixed a failed start deleting a returning session's worktree and unpushed commits. Folders from a `WorktreeCreate` hook stay too; if that hook then fails, back up and remove the folder
- Remote Control: Fixed files sent from sessions served by `claude remote-control` not opening in the Claude mobile apps
- Remote Control: Fixed sessions looking idle in the Claude apps after an API error or usage limit, or appearing to keep working after Claude Code couldn't load your organization's required settings
- Remote Control: Fixed faults under `ALL_PROXY` alone: a bare domain in `NO_PROXY` not covering its requests, slow quitting behind a silent proxy, and a stray `%` in a proxy login stopping start-up
- Windows: Fixed long commands being refused or failing to start: Bash over about 30,000 characters, such as one that writes a long file, and PowerShell over about 32,000
- Windows: Fixed "EMFILE: too many open files" errors in auto mode in repositories with hundreds of git worktrees (regression in 2.1.348)
- Windows: Fixed some Grep and Glob searches, mostly in subagents, failing with "Refusing to search" when a relative `Read` deny rule is set
- Windows: Fixed Claude's reply briefly disappearing or showing late when a background task or queued prompt started the next turn
- Windows: Fixed `/desktop` and `claude --desktop` saying that Claude Desktop isn't installed on PCs where company policy blocks registry tools
- Reverted letting `SubagentStop` hooks block structured output or read it in `last_assistant_message` (added in 2.1.353); use a `PreToolUse` hook on `StructuredOutput`
- Improved `/goal`: it takes up to 8,000 characters, up from 4,000, Claude stops sooner once the goal is met, and it says when only a limit such as "or stop after 20 turns" ended the goal
- Improved subagents after you decline one of their tool calls: they're less likely to look for another way to do it
- Improved subagents resumed after your plan's usage limit: they're now told that files may have changed, so they're less likely to overwrite edits you made during the wait
- Improved sandbox permission prompts in fullscreen mode: you can now click a choice to answer, as well as press its keys
- Improved `/doctor prompt-audit` to check saved memories and find writing-style rules, such as "sacrifice grammar", that make Claude's writing worse
- Updated the `/claude-api` skill for Opus 5.6 and Sonnet 5.6, with migration and prompting guidance, and to offer a one-line install of the `ant` CLI on Linux, WSL and macOS
- On Amazon Bedrock, a full model ID such as `claude-opus-5-6` can go to the `global.` profile if your region has none; to stay in your region, map it to a regional profile in `modelOverrides`
- Changed Claude Platform on AWS, Claude Models on Google Cloud (Anthropic managed) and Amazon Bedrock (Mantle) to switch to an older Opus or Sonnet when your account lacks the new one
- Changed `enforceAvailableModels` to keep the previous default model when the list allows it but not the new one, instead of taking the first entry
- Changed skills and commands with `model: opus`, `sonnet` or `haiku` on Amazon Bedrock, Google Cloud's Agent Platform and Microsoft Foundry to use the session's version of that family
- Changed the 5.6 models on Google Cloud's Agent Platform to use the region set for 5.5 (5.5 stays if it lacks them), unless `VERTEX_REGION_CLAUDE_5_6_OPUS` or `VERTEX_REGION_CLAUDE_5_6_SONNET` is set
- Changed `/fast` in the terminal on Google Cloud's Agent Platform to switch to Opus 5.6 where it can run fast
- Changed `"fastMode": true` in `--settings`, which Opus 5.5 ignored on Google Cloud's Agent Platform, to run Opus 5.6 fast there at double the price (`global`, `us` and `eu` regions; no notice in `-p`)
- Changed (breaking) `sonnet`: Sonnet 5.6 gives an error if `CLAUDE_CODE_EXTRA_BODY` sets thinking to `disabled` or `between_tools`; drop that setting, or pin Sonnet 5.5, which accepts `between_tools`
- Changed MCP sign-ins that Claude starts to finish from your browser again, without the second question in Claude Code that 2.1.353 added
- Changed `mcp_tool` hooks to retry, so they may run twice, instead of blocking when their server restarts or its connection keeps dropping; set `"onFailure": "block"` to block if the retry fails
- Changed managed `PostToolUse` hooks: a failed tool call now stays an error when they rewrite its output, so they can't turn it into a success
- Changed Bedrock requests with betas off or after a failed stream to wait up to 15 minutes and retry less, unless `CLAUDE_CODE_RETRY_WATCHDOG` is set; `CLAUDE_STREAM_IDLE_TIMEOUT_MS=300000` undoes it
- Changed plugins installed from npm to need npm 7 or later; a wrapper around `npm` has to pass on `NODE_OPTIONS` and stay in the same folder
- Changed `forceLoginOrgUUID`: with `forceRemoteSettingsRefresh`, some sessions with a login from another organization no longer start; run `claude auth logout`, then `claude auth login`
- Changed `/rewind` to keep the current permission mode when you pick a prompt from before a resume or `/branch`; a plan mode prompt still turns plan mode on (anthropics/claude-code#104342)
- Changed @-mentions to leave out some symlinks that lead outside the project; to attach one, add a `Read` allow rule for the file that it leads to
- Changed status summaries and `--bg` names to send an `inference_geo` set in `CLAUDE_CODE_EXTRA_BODY`, using the session's model if the small model (`ANTHROPIC_DEFAULT_HAIKU_MODEL`) is Haiku 4.5
- Changed detailed beta tracing so that `OTEL_LOG_ASSISTANT_RESPONSES=0` also leaves `response.model_output` off request spans; unset it or set it to `1` to keep the attribute
- Changed most animations to hold still on Linux when GNOME is set to reduce motion. To bring them back, turn off "Reduce motion" in `/config`
- Changed cloud and Remote Control sessions to skip a connector with a reserved name, such as `workspace`, when the connector list updates, as they do at startup. Rename the connector to use it
- Windows: Changed project agents, commands and `.mcp.json` files that link to a network share to load once the folder is trusted
- Removed the "Sandbox blocked" line above the input: blocked sites show under the command that was blocked, and the notice that a background command ended gives their number
- Self-hosted runner: Fixed `git status`, `git diff` and other git reads failing without workspace trust on a split index, unless `index.sparse` is in use too (regression in 2.1.353)
- Self-hosted runner: Fixed start-up reporting `found <none>`, as if git were missing, when `git --version` fails or hangs, for example on a malformed git config file
- Self-hosted runner: Changed the error for a refused repository setting to name the file and the entry. Update alerts that match the old text: look for `[runner:session] repo-committed`
- Self-hosted runner: Changed the default Opus and Sonnet; without access or quota, sessions can fail, hang or switch model. Set both `ANTHROPIC_DEFAULT_OPUS_MODEL` and `ANTHROPIC_DEFAULT_SONNET_MODEL`
- Self-hosted runner: Those two variables don't cover a session sent `claude-opus-5-6` by name. If your gateway lacks it, add it, or set `"fallbackModel": ["claude-opus-5-5"]` in the runner's settings
- [VSCode] Added optional system notifications to the new look for when Claude needs you while you're in another window (turn on `claudeCode.systemNotifications`)
- [VSCode] Added a dismissible warning when `DISABLE_PROMPT_CACHING` or a per-model variable such as `DISABLE_PROMPT_CACHING_OPUS` turns prompt caching off
- [VSCode] Fixed number keys not answering permission prompts from the message box: type the number, then press Enter to confirm (anthropics/claude-code#117825, anthropics/claude-code#118211)
- [VSCode] Fixed a case where saving a terminal diff to accept it lost Claude's edit or unsaved text you had typed in the file
- [VSCode] Fixed an unsent prompt in the side bar sometimes being lost when VS Code crashes or is closed and reopened
- [VSCode] Fixed Claude finishing a rewound prompt, or redoing a rewound edit when a background task ended, in the original session that you had rewound from
- [VSCode] Fixed Rewind leaving out prompts from before a compaction after a window reload (see "Show older messages" in its list), and rewind or fork just after `/compact` losing skills and `/goal`
- [VSCode] Fixed plan mode being lost on a rewind or fork at a session's first prompt, or turning into auto mode when a new session with an unsent message is reloaded or moved to another window
- [VSCode] Fixed the chat jumping to the end when you answer a permission prompt or question after scrolling up, and the new look scrolling away from what you read when a command finished
- [VSCode] Fixed the panel giving no sign that a failed request is waiting to be retried when the new look is off
- [VSCode] Improved the sandbox question under a blocked command: text typed while it has focus goes to the message box, and isn't lost when the question closes
- [VSCode] Changed Session history in an editor tab to open the picked session in a new tab while Claude is working, so closing that tab no longer stops the work
- [VSCode] Changed chat text in the new look to use your theme's text color instead of a stronger one, with bold one step stronger (anthropics/claude-code#118341)
- [Remote Control] Fixed some sessions ending for good if you opened them while your computer had been asleep for several hours; they can now continue once it wakes up
- [Code Review] Added optional monthly spend limits per repository in Code Review admin settings: set a default for each repository, or a limit for just one, so a busy one doesn't use up your budget

## 2.1.353

- Skills from MCP servers are now generally available
- Added `earlier_results` to `claude -p --output-format json`: the answers of earlier turns, when background work starts another turn
- Added `ctrl+x d` to deny a blocked site or command and go on to the next prompt
- Added image thumbnails to the fullscreen transcript in Ghostty and kitty, except on third-party providers; click to enlarge, or set `CLAUDE_CODE_IMAGE_THUMBNAILS=0` to turn them off
- Added tooltips that show a link's address on hover in fullscreen, except on third-party providers
- Added a hand pointer over buttons and links in fullscreen in Ghostty, kitty and foot, except on third-party providers
- Added retirement warnings for Claude Opus 4.1, which retires on Bedrock on January 8, 2027 and was retired on Vertex on September 14, 2026; use `/model` to switch
- Added a Claude in Chrome section to `claude doctor` that shows when your organization's policy disables it and names the policy key
- Added `claude doctor` warnings on macOS and Linux for Windows-style sandbox paths in your own settings, and for a managed `sandbox.enabled: false` that turns off your own sandbox setting
- Mods: Added an `{ asApp: true }` option to `$.mcp.call`, to call MCP tools marked app-only (`_meta.ui.visibility: ["app"]`), which stay hidden from the model
- Fixed an invalid managed `sandbox` value, such as `false`, turning the sandbox on and blocking all sites on macOS (regression in 2.1.352)
- Fixed a plugin's settings, secrets and data being deleted before managed `pluginRedirects` could move the plugin, when its old marketplace stopped listing it and `forceRemoveDeletedPlugins` was on
- Fixed subagents starting in an empty folder after the folder Claude Code was started in is renamed or removed (regression in 2.1.348)
- Fixed `--teleport` refusing to switch to a cloud session's branch after a push from elsewhere, such as GitHub's Update branch: it now takes the session's own last commit (regression in 2.1.348)
- Fixed `find` commands in the Bash tool that use both `-prune` and `-delete` deleting files in the pruned folder (macOS and Linux); such commands are now refused
- Fixed `/rewind` overwriting or deleting files that only the previous conversation edited, after `/resume` into a conversation with no checkpoints
- Fixed `/rewind` restoring the wrong text on macOS and Windows after resuming a compacted session without a restart, and, in resumed sessions, skipping files changed by a prompt you had taken back
- Fixed Claude overwriting your saved edits to a small file after you @-mentioned other lines of it, and to a Jupyter notebook that you saved while Claude was reading it
- Fixed `claude purge` deleting memory and other files shared with a similarly named project (it now leaves and lists them), and skipping some subfolders' sessions
- Fixed sandboxed commands losing the end of an HTTPS download when the server closes the connection first, as it does for Python's `urllib` (anthropics/claude-code#99650)
- Fixed a queued message, a background task's report or an active `/goal` restarting work you had stopped, on Bedrock, Vertex and Foundry, or with telemetry off
- Fixed background commands being stopped when the terminal is closed while a session is still moving to the background
- Fixed Claude missing finished background commands and agent results when you stop background agents with Ctrl+X Ctrl+K
- Fixed `claude -p` and the SDK returning an empty result when a reply switched to a fallback model partway through
- Fixed `structured_output` missing from `claude -p --output-format json --json-schema` when background work or another session's message started a later turn
- Fixed every later message in a conversation failing with an API error after Claude made a tool call with very deeply nested input
- Fixed every turn failing with a 400 error when the system prompt was only whitespace
- Fixed Claude writing made-up tool calls and test results when all tools are turned off with `--tools ""`
- Fixed Claude being told you refused every queued tool call when you said No to one, and, in the desktop app and VS Code, that you refused a running call when you denied another
- Fixed tool calls that Claude put after a short `sleep` or Playwright's `browser_wait_for` running before the wait ended, which could show Claude a stale page or file
- Fixed auto mode denying some actions because its safety check failed when it ran on Opus 5
- Fixed Claude not using an MCP web search or fetch tool in auto mode when settings deny the built-in `WebSearch` or `WebFetch`
- Fixed file reads and searches that Claude had lined up but not started still asking for approval after you switch to auto mode
- Fixed auto mode refusing a tool call once, so that Claude had to send it again, after a hook changed that call or an earlier one in the same reply
- Fixed permission prompts not showing why auto mode asked about a file, Chrome or a workflow
- Fixed `SubagentStop` hooks being unable to block a subagent that reports through `SubagentHandback` (up to `CLAUDE_CODE_STOP_HOOK_BLOCK_CAP` times); `last_assistant_message` now holds that report
- Fixed `FileChanged` hooks no longer firing for their `matcher` files after a Bash command ended in a folder outside the project
- Fixed attached images and files being dropped ahead of newer tool screenshots in long sessions on Bedrock, Vertex, Foundry and gateways, and Claude saying you never attached a dropped image or PDF
- Fixed idle compaction repeating after every pause, while freeing almost nothing, in sessions with many tools or large instruction files
- Fixed Claude Desktop's Code tab and cloud sessions saying nothing when automatic compaction keeps failing
- Fixed MCP tool calls failing with "transport dropped mid-call" or "connection closed" when only an HTTP server's notification stream had dropped, or while waiting for you to answer its question
- Fixed Claude Code not reconnecting to HTTP MCP servers that answer with errors such as "Invalid session ID" after a restart
- Fixed a case where an MCP tool call could run twice after an HTTP server rejected another request's credentials
- Fixed the debug log missing stderr from connected local (stdio) MCP servers
- Fixed MCP tool list changes being missed while a tool call started just after the server connected was running, and new tools disappearing when an older tool list arrived late
- Fixed Stop not ending an MCP tool call waiting for its server to restart, or, in cloud, SDK and Remote Control sessions, a Bash command still running after a message interrupted the turn
- Fixed marketplace and plugin installs and updates failing when git is set up for Git LFS but `git-lfs` is missing; installs now say when files came as LFS pointers
- Fixed holding Enter after `/plugin`, `/plugin enable`, `/plugin disable` or Uninstall accidentally installing plugins or turning the wrong one on or off
- Fixed `claude plugin install --config` saying only "already installed" after it saved new option values (anthropics/claude-code#102304)
- Fixed `claude plugin validate --strict` passing a `commands`, `outputStyles` or `workflows` file in `plugin.json` that never loads because of its extension (anthropics/claude-code#114158)
- Fixed sometimes being signed out after pressing Ctrl+C at startup, or holding it to quit on macOS, while Claude Code was renewing your login
- Fixed the saved login not being picked up at startup on macOS when `CLAUDE_CONFIG_DIR` is set in your own settings
- Fixed Claude Code staying on the Team plan until the next `/login` after an organization moved to Enterprise
- Fixed organization policy and managed settings not loading behind proxies that reset connections sent with `Proxy-Connection: close` or without ALPN
- Fixed Bash commands never running where a login file such as `~/.bash_profile` starts another shell with `exec`, and `module load` and `spack load` failing with "command not found" errors
- Fixed every Bash command in the desktop app's Code tab waiting again for slow login files such as `~/.zprofile`
- Fixed Grep and Glob answering "No files found" when the session's folder, or a network or WSL folder given as `path`, doesn't exist
- Fixed web searches failing when Claude wrote an allowed or blocked site as a URL or with a leading wildcard, such as `*.example.com`
- Fixed WebFetch not saying that it had switched an `http://` address to HTTPS when the site refused the connection (anthropics/claude-code#100990)
- Fixed `@` finding no files after running `/clear` while a large repository was being indexed, or when a folder in the project's `.claude` gives an I/O error
- Fixed background sessions being unable to edit files in a git repository with no commits; they now edit the folder directly until the first commit
- Fixed `ultrathink` being ignored when the prompt starts with a file path
- Fixed `claude install` reporting success when interrupted with Ctrl+C (it now exits with code 130), and `claude doctor` reporting search as OK when the bundled ripgrep fails
- Fixed Claude missing cloud scheduled tasks past the first 20 when listing them
- Fixed `/run-skill-generator` missing an app's existing run skill when started from the root of a monorepo (anthropics/claude-code#81842)
- Fixed the "bash output unavailable" notice blaming another Claude Code process for every failed read (anthropics/claude-code#89161)
- Fixed a subagent with `memory` and `isolation: worktree` leaving an empty memory folder in the parent session's directory (anthropics/claude-code#103308)
- Fixed the sandbox's network prompt going missing after a queued command or message, or a teammate's report, including when several sites were blocked
- Fixed a fullscreen crash when clicking the blocked command, resizing the window or opening a background session while a sandbox prompt was showing
- Fixed `claude agents` cutting long questions to one line, and a background session's second question disappearing after the first was answered
- Fixed instructions meant for Claude showing in the output of commands whose network access the sandbox blocked, and, in the Claude apps, in place of a nested subagent's report
- Fixed washed-out colors in WSL sessions started from Windows Terminal (anthropics/claude-code#96982)
- Fixed links such as `http://localhost:3000` breaking when Chinese, Japanese or Korean text follows the port, and non-English text that Claude copied with `pbcopy` in Claude Desktop pasting garbled
- Fixed vim mode treating a Latin word and the Japanese, Chinese or Korean text next to it as one word (anthropics/claude-code#103206)
- Fixed `/diff` counting an extra blank line for each file Claude created (anthropics/claude-code#93710), and cutting long repository names in its tabs so that they looked the same
- Fixed fullscreen mode scrolling on mouse moves in urxvt after the wheel was turned (anthropics/claude-code#110876), and a blank row under full-width tool summaries (anthropics/claude-code#105395)
- Fixed `/stats` bullets not matching the chart's colors (anthropics/claude-code#85473), and inline code in replies ignoring a custom theme's `permission` color (anthropics/claude-code#73837)
- Fixed VoiceOver skipping some short replies in screen reader mode in macOS Terminal
- Fixed VoiceOver reading only part of the first `/` or `@` suggestion you arrow to in screen reader mode in macOS Terminal
- Fixed VoiceOver not saying the new permission mode in screen reader mode in macOS Terminal, after Shift+Tab or approving a plan or all edits
- Fixed NVDA skipping parts of yes/no questions in screen reader mode on Windows
- Agent teams: Fixed `TaskUpdate` not warning when an agent claims a task that is still blocked (anthropics/claude-code#101029)
- Mods: Fixed a theme set with `$.config.set` not applying until restart, and not showing in the next `$.config.list()` (anthropics/claude-code#102379)
- Mods: Fixed `$.mcp.call` losing `structuredContent`, `_meta` and long results when no hook may redact them (anthropics/claude-code#115958)
- Remote Control: Fixed `/usage`, `/goal`, `/rename` and other commands sent to a terminal session while Claude is working showing their answer only after the turn ended
- Remote Control: Fixed replies appearing only once finished, not as Claude writes them, when telemetry is off (`DISABLE_TELEMETRY` or `DO_NOT_TRACK`)
- Remote Control: Fixed a prompt for a blocked site or command not reaching your other devices when Remote Control connected after it appeared, or staying there after you quit and resumed the session
- Windows: Fixed most cases of scripts failing to move files right after you stopped a command in a slow Git repository (regression in 2.1.348)
- Improved the Bash permission prompt: for an `rm -r` on its own with a relative path, such as `rm -rf build`, it shows the folder the command runs in
- Improved the prompt after auto mode blocks a command: it shows Claude's description of the command, and comes up only when auto mode gives a reason for the block
- Improved workflows: in cloud and Remote Control sessions they can continue by themselves after a restart, and a resumed one no longer reruns agents that had finished out of order
- Improved auto-compact on Bedrock, Vertex and Foundry, and with telemetry off: it no longer starts too late with code or non-English text, and Claude reads messages sent during it right after
- Improved `claude --resume` in sessions that you used in the desktop app: the app's notes to Claude are now one line, not shown as your own message
- Improved CPU usage during a turn, most of all with many permission rules
- Improved the `/claude-api` skill: guides for Managed Agents in C# and for batches and files in Ruby and Rust, and code that fits the current Anthropic SDKs and uses their built-in helpers
- Changed `x-api-key` on requests with `ANTHROPIC_AUTH_TOKEN` and a custom `ANTHROPIC_BASE_URL`: only `ANTHROPIC_API_KEY`, `apiKeyHelper` or a custom header sets it; set one if your proxy answers 401
- Changed auto mode to show Claude the block rules from your settings (`permissions.deny`, `autoMode.soft_deny`, `autoMode.hard_deny`), on every provider, so it runs into them less often
- Changed MCP sign-ins from a link that Claude gives you: after you finish in your browser, Claude Code asks you to confirm, with No selected; sessions that can't ask are sent to `/mcp`
- Changed the folder trust dialog at launch to show only the folder or repository being trusted, one warning and a docs link, in place of lists of its rules, hooks and settings files
- Changed the prompt about a site that the sandbox blocked to two short lines under the blocked call; a green line confirms a site that you allowed
- Changed a sandbox site's "always allow" to end as soon as you delete its rule in `/permissions`, with no restart, in foreground sessions
- Changed `/background` to ask first when a running sandboxed command would lose its network access
- Changed web fetches to show as a single tool call, without a subagent row under the prompt or a separate "Message from @web-fetch" line
- Changed most animations to hold still when your Mac's Reduce Motion setting is on. To bring them back, turn off "Reduce motion" in `/config`
- Changed dialogs such as `/model` to dim the transcript in fullscreen, except on third-party providers; set `CLAUDE_CODE_DIM_BEHIND_DIALOGS=0` to turn this off
- Changed invisible characters to show as `U+` codes, which copied text includes, except on third-party providers; set `CLAUDE_CODE_SHOW_HIDDEN_CHARACTERS=0` to turn this off
- Changed desktop notifications on most claude.ai accounts to show the session's name and the start of Claude's reply; to hide them, turn off "Show previews in local notifications" in `/config`
- Changed `disableAllHooks`, `disableSkillShellExecution` and `"skipWebFetchPreflight": false` in user settings to win over a project's `.claude/settings.json`, but not over `settings.local.json`
- Changed `mcp_tool` hooks to block the action they guard in some cases when their server's connection or session is lost; set `"onFailure": "continue"` on the hook to let the action go ahead
- Changed Claude Code to ask for approval when a gateway's managed settings turn on `sandbox.autoAllowBashIfSandboxed`
- Changed `claude plugin disable --all` to leave built-in plugins that are on by default alone; if an earlier run turned one off, run `claude plugin enable cc-plugin-<name>@builtin`
- Changed native installs, from January 6, 2027, to stay on their version when a release channel moves back to a release before 2.1.353; `claude install <version>` still installs it
- Removed the long notice shown in the terminal the first time you switch to auto mode
- Self-hosted runner: Added support for Claude Tag configurations on self-hosted environments through `claude self-hosted-agent-proxy` (public beta, Linux)
- Self-hosted runner: Added `--hide-token-from-sandbox` (not on Windows), which gives commands in the Bash sandbox a stand-in for the session token
- Self-hosted runner: Fixed auto mode sessions moving to an older model behind a gateway that answers their safety check with a 403 (regression in 2.1.352)
- Self-hosted runner: Changed (breaking) git reads without workspace trust to fail on a split index, which `git update-index --no-split-index` undoes, and to refuse to search submodules
- [VSCode] Added `/plugin install <plugin>@<marketplace>` and `/plugin install <plugin> --marketplace <source>`, which open that plugin's install step
- [VSCode] Fixed an open window starting your MCP servers and running SessionStart hooks as often as once a minute after your login expired
- [VSCode] Fixed Claude on models before Opus 4.8 sometimes repeating an edit because of an editor error that the edit had already fixed (regression in 2.1.337)
- [VSCode] Fixed a rejected change in a proposed edit being written to the file when the rest was accepted right after, while the editor was busy
- [VSCode] Fixed a proposed diff appearing to undo the edit you had just accepted over a slow remote connection, and the permission prompt staying open after you accepted each change with its checkmark
- [VSCode] Fixed Claude trying again to delete a file that you had taken out of an `rm` command in the permission prompt
- [VSCode] Fixed Claude not knowing that a file it reads has unsaved changes when they could not be saved or Autosave is off
- [VSCode] Fixed Manual sessions reopening in another mode during planning or when they hold only slash commands, and quick Shift+Tab presses changing the mode that new sessions start in
- [VSCode] Fixed selected lines you had removed from the message box coming back after a reload, and a prompt Claude had already received coming back when a hook blocked another one
- [VSCode] Fixed dictation asking you to sign in after you signed in from another tab or a terminal, and the sign-in screen staying up after you sign in to the same account again from a terminal
- [VSCode] Fixed the new look ignoring `foreground` and `textPreformat.foreground` from your `workbench.colorCustomizations` (anthropics/claude-code#118110)
- [VSCode] Changed the sandbox's question about a blocked site to show under the command that was blocked, with short answers, in place of a card above the message box
- [VSCode] Changed Claude's tools for listing your open tabs and reading recent terminal commands to also work with telemetry off, and the first one also on Bedrock, Vertex and Foundry
- [VSCode] Changed the "Anthropic Console" sign-in to no longer create an API key on most setups. To create one, choose "Anthropic Console (API key)"
- [Claude Code on the web] Added `with-network-secrets` for cloud environment setup scripts: put it before a command to use the environment's network secrets, such as for your company's own registry
- [Claude Code on the web] Fixed an automatic check often telling Claude to commit and push while it waited for a subagent that was still working
- [Claude Code on the web] Improved scheduled task notifications: you can now also be told when a run starts but then fails (usage limits aside), usually once until a run works again
- [Claude Code on the web] Deprecated connections from cloud sessions to servers that support only DSA or the original Diffie-Hellman: they end on or after January 4, 2027; update such servers by then
- [Code Review] Added a "Pull request" choice to the cost CSV in Code Review admin settings: one row for each pull request reviewed in the dates you choose, with its review count and cost
- [Code Review] Changed Code Review to stop looking for errors your compiler or type checker would catch, so its comments focus on bugs that show up when the code runs

## 2.1.352

- Added `/code-review --stack` to review a branch and those it is stacked on in one run, with findings grouped by branch. With `--comment`, each finding goes to its own branch's pull request
- Added support in settings files for deny and ask rules on one parameter of an MCP tool, such as `mcp__github__create_pull_request(repo:acme*)`
- Added `pluginRedirects` managed setting: organizations can move users from a plugin to a vetted copy in a marketplace they manage, keeping its enabled state and non-secret options
- Added tabs to `/diff` for your session's repositories, such as one added with `/add-dir`, and `/diff` support for sessions started in a folder that holds several repositories
- Added `sandbox.network.allowLocalPorts` to let sandboxed commands on macOS connect to specific localhost ports
- Added fast mode (`/fast`) on Claude Models on Google Cloud (Anthropic managed), except in Claude Desktop, for Opus 5.5 and the newest Fable; it falls back to standard speed if refused
- Added `OTEL_LOG_TOOL_NAMES` to log MCP, skill and plugin names, without tool inputs, in OpenTelemetry's tool, `skill_activated` and `plugin_loaded` events
- Added Rust to the `/claude-api` skill: in Rust projects, Claude now uses the Anthropic SDK for Rust instead of suggesting cURL
- Added a warning at startup when `CLAUDE_CONFIG_DIR` starts with `~`: it isn't expanded, so each project gets its own config folder
- Added warnings to `/doctor` and `claude doctor` when macOS's file-watching service uses too much memory or your shell is slow to start even without its startup files
- Fixed Claude in Chrome replacing a page you were filling in more often than before when you asked for another website after `/compact` (regression in 2.1.349)
- Fixed git commands asking every time below a home folder that is a git repository: the prompt now names a command that lets you trust that repository and end the questions (regression in 2.1.349)
- Fixed `builtin: not found` lines in Bash output when `CLAUDE_CODE_SHELL` is a wrapper script that starts a plain `sh` (regression in 2.1.348)
- Fixed Bash commands that set a shell variable, such as `X=1; ls`, briefly asking for permission (or being refused with `-p`) early in a session (regression in 2.1.333)
- Fixed npm updates replacing a working Claude Code with one that doesn't start when the download was cut off
- Fixed headless, SDK and cloud sessions losing their earlier conversation on resume, for example after an empty message or a background job's report
- Fixed a message being lost when you sent it after `/clear` while Claude was working
- Fixed Claude being told that a command or edit was rejected when you pressed Esc after it had started, which could make it do the work twice
- Fixed workflow agents starting over from the beginning after a usage limit reset, or when you resumed the workflow; they can now continue from where they stopped
- Fixed `claude -p` results holding only the last part of Claude's answer, or nothing when the reply ends in thinking (anthropics/claude-code#117290, anthropics/claude-code#117229)
- Fixed removing a worktree deleting the files of a disk or folder mounted inside it (Linux and WSL)
- Fixed `claude purge` deleting the sessions of another project with a similar path, such as `my_app` when purging `my-app`; any memory that the two share is still deleted
- Fixed moving a session to the background, with `←`, `/background` or the exit dialog, losing a conversation that was never saved to disk; the session now stays open and says why
- Fixed a background copy made with `claude --bg --resume <id>` losing its conversation when restarted before its first turn
- Fixed one very long message making every later message fail with "Prompt is too long" on Bedrock, Vertex, Foundry and gateways, and with telemetry off
- Fixed very long sessions' transcripts growing by gigabytes, and resuming slowly, because every compaction saved another list of all tool calls
- Fixed Claude Desktop sessions overwriting the signed-in account in `~/.claude.json`, which could switch a terminal or VS Code session on the same machine to another account or organization
- Fixed being signed out when another program starts Claude Code and stops it right after its first answer, while your login is being renewed
- Fixed skills synced from claude.ai failing with "Unknown skill" after another session renewed the login, and synced plugins disappearing on a computer signed in to two accounts or organizations
- Fixed claude.ai connectors still showing as needing authentication in new sessions after you signed in to them again on claude.ai
- Fixed an expired claude.ai login showing "This session belongs to another account" when a Console key or `ant auth login` profile is also saved
- Fixed an ended subscription being reported as "Your organization has disabled Claude subscription access", or by `/model` as a raw "OAuth authentication is currently not allowed" error
- Fixed some subscription logins showing as "Claude API", and messages blaming your organization for a spend limit or a usage credits setting that is your own
- Fixed Claude apps gateway sessions defaulting to Opus 4.7 and Sonnet 4.6 instead of the newest Opus and Sonnet that the gateway offers
- Fixed the Default, `opus` and `sonnet` models failing every turn when an `ANTHROPIC_BASE_URL` gateway refuses the newest model; turns now move to the previous one
- Fixed `claude --agent` failing on the Claude API, Bedrock, Vertex and Foundry when the agent's `model: opus` (or another family) isn't available; it now steps down to an older model
- Fixed tool calls failing with a missing parameter behind gateways that send a call's whole input at once instead of in pieces (anthropics/claude-code#117301)
- Fixed `CLAUDE_CODE_EXTRA_BODY` failing all prompts when it turns thinking off on a model that allows it, and WebFetch and prompt hooks on one that refuses its `thinking` (anthropics/claude-code#99832)
- Fixed background subagents in the desktop app, VS Code, `claude -p` and the SDK not resuming, after their command or Monitor finished, until the main conversation's first turn ended
- Fixed a subagent refusing to continue after Claude stopped it, because it was told you had rejected its command
- Fixed programs started by a stopped subagent staying alive, and a subagent's result getting lost after another agent messaged it, on Bedrock, Vertex and Foundry, or with telemetry off
- Fixed a stopped teammate still running its queued tool calls
- Fixed sessions still showing as needing input after you answered Claude's question while a background agent was running
- Fixed cloud sessions starting a turn by themselves right after you press Stop because a notification was waiting; it is now read after your next turn
- Fixed Remote Control messages going unanswered while the `/remote-control` dialog was open, and file links in Claude's replies not opening over Remote Control after Claude changed into a subfolder
- Fixed wake-ups that Claude schedules for itself often running as a `/loop` that nobody started
- Fixed `/goal` running past a turn limit such as "or stop after 20 turns", or stopping short of it
- Fixed plan mode asking you to approve a blank plan when Claude hadn't saved the plan to its file, and losing a picture pasted into the approval prompt when you approved the plan
- Fixed a plan approved with "clear context" starting without Claude being told its working directory, model, tools, agents and skills
- Fixed the first turn after `/goal`, a `!` command or an MCP prompt starting without plan mode's instructions
- Fixed `/compact` and auto-compaction erasing the messages on screen in the classic renderer; they now stay in scrollback, except in screen reader mode
- Fixed the spinner and elapsed time freezing in fullscreen on macOS and Linux after a file edit or after scrolling away and back
- Fixed the `/` menu closing when typing a command or skill name with accented, Japanese, Chinese, Korean or Cyrillic letters
- Fixed letters going missing after some emoji, and background sessions redrawing the whole pane at every small change, in tmux 3.7
- Fixed an unknown-command error repeating in a loop after `source ~/.zshrc` or `source ~/.bashrc` when mise is set up
- Fixed Grep on macOS repeating a finished search, and sometimes losing its matches, when a file in the folder is stored only online
- Fixed built-in tool calls being refused when a `PreToolUse` hook in managed settings returned `updatedInput` with a field the tool doesn't have
- Fixed plugins enabled by server-managed settings loading without their MCP servers, skills or agents in VS Code and the desktop app when those settings weren't cached
- Fixed server-managed `autoCompactWindow` being ignored in sessions that start without cached managed settings; running sessions now also follow changes to a managed window
- Fixed `/reload-plugins` not restarting a plugin's local MCP server that had failed to start, and mouse clicks not moving the cursor in a plugin's input field (anthropics/claude-code#116701)
- Fixed `/sandbox exclude` being refused when `--settings` turns the sandbox on (anthropics/claude-code#98592), and `claude doctor` printing nothing when a macOS sandbox blocks the Keychain
- Fixed Claude repeating a connector's action, such as sending an email, when a new message from you cut it off
- Fixed Claude still saving memories in a conversation resumed with auto-memory turned off by `CLAUDE_CODE_DISABLE_AUTO_MEMORY` or `--safe-mode`
- Fixed Claude not seeing why a command was flagged after you answer No to a dangerous `rm`, or to auto mode's prompt after repeated blocks, on Opus 5.5 and later models
- Fixed `claude -p --input-format stream-json` failing with "This model does not support assistant message prefill" when a user message with empty `content` followed a reply
- Fixed `claude setup-token` printing its token with a line break in narrow terminals, which made a copied token fail to sign in
- Windows: Fixed conversation history losing messages when antivirus, backup or sync software briefly locked the transcript file
- Windows: Fixed programs such as `tail`, `grep` and dev servers running on after a Monitor or `npm run` was stopped
- Windows: Fixed Glob and Grep finding nothing for a pattern such as `src/*.ts` when searching a folder below the working directory
- Windows: Fixed rows shifting one column further left on each line after opening a background session, until the window was resized
- Improved reliability on recent macOS versions, where pasting text into the terminal could make the system end a session
- Improved `/model` behind a Claude apps gateway: it now shows the Opus, Sonnet and Haiku versions that the gateway offers
- Improved `/mcp` to list a project's `.mcp.json` servers that are pending approval or were rejected, with what to do about each
- Improved auto mode on Bedrock, Vertex, Foundry and gateways: the safety check of a subagent's actions now reads your recent messages
- Improved Node's `fetch` and `https` in the macOS and Linux sandbox: when they can't reach an allowed host, Claude is told to retry with `NODE_USE_ENV_PROXY=1`, which sandbox auto-allow now accepts
- Windows: Improved Grep and Glob speed by reusing one search process, including on Bedrock, Vertex and Foundry; to opt out, set `USE_BUILTIN_RIPGREP=0` with `rg` on `PATH`
- Updated Claude apps gateway defaults: to stay on an older Opus or Sonnet, set `ANTHROPIC_DEFAULT_OPUS_MODEL` or `ANTHROPIC_DEFAULT_SONNET_MODEL`
- Changed `/code-review` in `claude -p` and VS Code, on Opus 5.5 and Fable below max effort, to look for missed bugs and hide minor findings; `--include-nits` or `--include-pre-existing` shows them
- Changed auto mode to block a recursive delete that its safety check flags even if an ask rule covers it, where you can allow a blocked command; the rule's prompt opens once you allow a retry
- Changed fullscreen scroll acceleration to be off by default in Terminal.app, Ghostty and Rex; set `wheelScrollAccelerationEnabled` to `true` to turn it back on
- Changed commands over a minute old to move to the background when a subagent has a message, on Bedrock, Vertex and Foundry, or with telemetry off (not in `claude -p` or on self-hosted runners)
- Changed `PostToolUse` hooks to see an empty success, with no output, for a command moved this way; `CLAUDE_CODE_DISABLE_BACKGROUND_TASKS=1` avoids this but turns off all background tasks
- Changed Pro, Max and Ultra sessions with custom certificate or TLS settings: some model requests now use paths under `/v1/messages/`. Proxy rules should match the `/v1/messages` prefix
- Changed soon (January 5, 2027 or later): all paid subscriptions behind a proxy or custom CA will send some requests to paths under `/v1/messages/`. Proxy rules should match the `/v1/messages` prefix
- Changed subscriptions to events from MCP servers to no longer end after 30 minutes in Remote Control, VS Code and Claude Desktop sessions
- Changed the folder trust question in `claude remote-control` and `claude ultrareview` to a menu that starts on No
- Changed `claude plugin list --json` to show `${user_config.*}` placeholders for a plugin's `.mcpb` or `.dxt` server, as it does for other plugin servers
- Changed the Artifact tool to publish pages and files of up to 32 MiB, up from 23 MiB
- Changed auto-compact in Claude Desktop's Claude tab on third-party providers to a 500K window on Sonnet 5.5 and Haiku 5.5 (was 1M); admins can set `autoCompactWindow` to change it
- Removed the experimental `CLAUDE_CODE_ENABLE_XAA` sign-in for MCP servers (`claude mcp xaa`, `--xaa`, `oauth.xaa`, `xaaIdp`); these servers now use normal OAuth sign-in in `/mcp`
- Self-hosted runner: Added log warnings for a broken `managed-mcp.json`, invalid managed settings, `mcpServers` in `settings.json` (ignored there), and a host's MCP server that fails or needs a sign-in
- Self-hosted runner: Changed (breaking) log text, so update your alerts. `may be severed` and `NOT reaching the child` are gone; look for `WARNING` lines with `NOT delivered` or `never acked`
- Self-hosted runner: Changed (breaking) `EnterWorktree`, with workspace trust, to refuse a submodule or a repository the session didn't start with; use `cd`, or add `--add-dir <path>` in your wrapper
- [VSCode] Added a warning in the last 3 days before your sign-in expires, with a link to sign in again
- [VSCode] Fixed "string not found" after changing a proposed edit of text with direction marks, such as Hebrew or Arabic (regression in 2.1.349)
- [VSCode] Fixed a session leaving Manual mode when reloaded or reopened after another mode was picked in a different session
- [VSCode] Fixed code typed into a leftover tab of a proposed edit, such as one opened from Search, being lost when you saved it; that tab is now read-only
- [VSCode] Fixed a proposed edit being rejected and your own changes to it lost when you clicked Claude Code's terminal tab, then closed the diff tab and chose Save
- [VSCode] Fixed some prompts being lost when the window reloaded while Claude Code was starting, and the "stopped responding" notice hiding unsent text
- [VSCode] Fixed a chat that stopped at the usage limit starting a turn by itself after the window reloaded
- [VSCode] Fixed chats failing to start with "toUpperCase is not a function" when certain other extensions are installed (anthropics/claude-code#116393)
- [VSCode] Fixed a false "Diffs didn't load" warning, and a false plugin warning on tool calls, after a remote window was minimized
- [Claude Code on the web] Added a warning when the GitHub repository you pick for a cloud session is one your GitHub account may not be able to access or push to
- [Claude Code on the web] Added a "Skip for now" button to the GitHub step of cloud session setup for some Team and Enterprise members, who before couldn't continue without connecting GitHub
- [Claude Code on the web] Fixed editing a message, Rewind and side chats often failing in cloud sessions that had stopped while idle; they now usually start the session again
- [Claude Code on the web] Fixed some cloud sessions starting with repositories missing when the first clone was interrupted; the session now usually clones them again
- [Claude Code on the web] Fixed an MCP server's form, which asks for your input, disappearing when you reload a cloud session's page, or not showing if you open the session while it waits
- [Claude Code on the web] Fixed some cloud sessions looking idle in the sidebar while Claude waited for a build or test run it had started in the background
- [Claude Code on the web] Changed scheduled tasks whose model your organization turned off: a Sonnet task, for example, now usually runs on the newest allowed Sonnet instead of switching to Opus
- [Claude Tag] Added effort control in Slack: mention Claude with `!effort` and a level, such as `!effort xhigh`, to set how hard it works in that thread
- [Claude Tag] Added path patterns to allowed domains in access bundles, so admins can allow only some paths on a domain
- [Code Review] Fixed some new pull requests never getting a review when Claude didn't receive the notice that they opened; a label, reviewer or edit soon after can now start one

## 2.1.351

- Bug fixes and reliability improvements

## 2.1.350

- Bug fixes and reliability improvements

## 2.1.349

- Added subscribing to events from MCP servers (opt-in beta on Pro, Max and Ultra). See https://code.claude.com/docs/en/mcp, and share feedback at https://github.com/anthropics/claude-code/issues
- Added Claude Platform, a built-in plugin that searches the Claude API docs as you build, on Pro, Max and Ultra in interactive terminal sessions; turn it off in `/plugin`
- Added a sign-in prompt when an MCP server or a claude.ai connector asks for authentication during a tool call
- Added `CLAUDE_CODE_WEB_SEARCH_MODEL` to choose the model that runs web searches and summarizes the results
- Fixed Bash commands over 10,000 characters being blocked or asked about because a quoted heredoc, such as a commit message, mentions a command in your `deny` or `ask` rules (regression in 2.1.347)
- Fixed messages failing on Amazon Bedrock and Google Cloud's Agent Platform when no Opus model was available and `deniedModels` blocked Sonnet (regression in 2.1.348)
- Fixed `$PWD` in double-quoted shell aliases expanding to `/` with the sandbox on (macOS and Linux). It's now an empty folder; for the current folder, use single quotes (regression in 2.1.348)
- Fixed auto mode and plan mode asking about ordinary shell commands when `permissions.blockReadsOutsideWorkingDirectories` is on. Auto mode's classifier now decides; `Read` still refuses outside files
- Fixed a resumed session sometimes running a command or edit again after Claude Code was killed or crashed in the middle of a reply: Claude is now told that it may have run already
- Fixed Claude Code turning written unicode escapes such as `\u00e9` into characters in files, edits and commands
- Fixed Claude replacing a long conversation with a summary on your return after you had turned idle compaction off (anthropics/claude-code#108089)
- Fixed Claude overwriting an edit that you had saved in a small file when you @-mentioned other lines of that file, in a resumed session or after a formatter hook ran
- Fixed sessions forked in VS Code or with the Agent SDK's `forkSession()` losing earlier messages after a very long message
- Fixed lines missing on screen outside fullscreen when a reply was retried after an API error, or arrived while `Ctrl+O` or a tall panel such as `/status` was open
- Fixed text typed while the rewind menu is open getting lost or moving the menu's selection: it now closes the menu and goes into the prompt
- Fixed several lines pasted into an answer to Claude's question showing as one line with `�` between them
- Fixed the IDE's open file or selected lines disappearing from the prompt when MCP servers reloaded in the background
- Fixed Claude sometimes applying a queued request to a file that you opened in the IDE after sending the request
- Fixed Claude sometimes ignoring a request typed right after a pasted email that ends in a quoted line, in the desktop app and VS Code (regression in 2.1.347)
- Fixed Ctrl+C at an idle prompt stopping background agents for good: Claude can now resume them when you ask, also after `claude --resume`
- Fixed subagents losing a very large starting prompt to auto-compaction, and a `/login` to another account resetting a 400K auto-compact window to 1M
- Fixed subagents being unable to stop the background agents they started
- Fixed subagents mixing up facts between web pages that they fetched at the same time
- Fixed cloud session restarts leaving background agents stopped if you had written to Claude since they started, and making nested agents and forked skills start over
- Fixed a skill with `context: fork` sometimes returning "Skill execution completed" or "Command completed" instead of its last text in `-p`, SDK, VS Code, desktop app and cloud sessions
- Fixed skills and agents not loading from trusted folders listed in `permissions.additionalDirectories` in `.claude/settings.local.json`
- Fixed `--fork-session` copies working on the original session's `/goal` while the original is still open; the goal now stays with the original, and you can set one in the copy
- Fixed an MCP server losing all its tools when one tool is malformed, on Bedrock, Vertex and Foundry, with API keys, and with servers on the newest MCP protocol
- Fixed MCP sign-in not asking for the scope that the server names, which could give a token that the server then refused
- Fixed a plugin's `.mcpb` or `.dxt` MCP server failing to start when its manifest leaves out `args`
- Fixed `claude plugin test` losing the end of a long report, which could hide the totals or show passing tests as failed (anthropics/claude-code#103055, anthropics/claude-code#109252)
- Fixed `claude plugin validate` not warning about marketplace entries whose `hooks` is a file path or array, which never load
- Fixed sandboxed Monitor tool commands always asking for permission when `sandbox.autoAllowBashIfSandboxed` is on. They now follow Bash's permission rules, and can still ask in a few cases
- Fixed `-p` and SDK sessions losing a tool call when a `PreToolUse` hook deferred several in one response; the first stays deferred, and Claude is told to retry the others
- Fixed `claude -p --resume` running a tool call that a hook had deferred but giving Claude an error instead of its result, when the same reply had made other tool calls
- Fixed `/web-setup` uploading an expiring GitHub CLI token that cloud sessions can't renew. It now opens the web page for connecting GitHub instead
- Fixed a scheduled task's cloud run being shown as failed after you cancelled it
- Fixed Team and Enterprise members with a payment past due, an ended plan or no Claude Code seat being told that their organization had disabled Claude Code
- Fixed `/code-review` saying nothing about a mistyped flag such as `--fixx`; it now names the flag and lists the valid ones
- Fixed background sessions and agent view suggesting a restart that doesn't apply an update; they now name the `claude respawn` command that does
- Fixed OpenTelemetry `api_request` events missing for stopped and retried replies, billed auto mode checks, background requests and startup checks; `request_status` marks a reply that ended early
- Fixed `cost_usd` on an OpenTelemetry `api_request` event including earlier tries; each try now has its own event, so add up every event for a total
- Fixed OpenTelemetry metrics leaving out background requests and replies cut off at a Claude apps gateway, and `llm_request` spans leaving out the tokens of retried, failed and stopped replies
- Fixed some Claude Desktop sessions sending telemetry without the `OTEL_RESOURCE_ATTRIBUTES` from managed settings
- macOS: Fixed a repeated permission dialog about `rm` on managed Macs that block programs in the home folder (regression in 2.1.347)
- macOS: Fixed a MacBook with its lid closed sending the same long request again at each short wake, which used up usage overnight and then failed the turn
- Linux: Fixed dev servers and other programs stopping with "No space left on device" because Claude Code had used up the system's file watches
- Linux: Fixed `pgrep -f X` loops never ending, and `kill $(pgrep -f X)` ending Claude Code, in `claude -p "Run X"`, on systems whose `pgrep` has `--ignore-ancestors`
- Remote Control: Fixed slash commands sent from the web or mobile app while Claude is working being read as plain text instead of running when the turn ends
- Improved auto mode, when connected to Anthropic directly, to also ask you about a command it blocked in a subagent, once the subagent has finished
- Improved cloud, `-p` and Agent SDK sessions: when a background command reaches its two-hour limit, Claude can now keep waiting for a long job, or resume it
- Improved background commands that are stopped because memory runs low: Claude can now restart one to keep waiting for something or to resume a job
- Windows: Improved how fast Claude Code starts after the computer restarts (x64)
- Changed the sandbox's network prompt: a command to a site you haven't allowed now fails at once; a card asks after the turn. `Ctrl+X O` allows it this session, `Ctrl+X Y` always, and Claude retries
- Changed the default limit on subagents running at once in a session from 20 to 64, or 32 with 4 GB of memory or less; set `CLAUDE_CODE_MAX_CONCURRENT_SUBAGENTS` to choose another
- Changed commands with a long `sleep` to run instead of being blocked, now on every provider; they move to the background at their timeout, or when you send a message
- Changed `PostToolUse` hooks to get little or no output from a command with `sleep` that moves to the background; `CLAUDE_CODE_DISABLE_BACKGROUND_TASKS=1` avoids this but turns off all background tasks
- Changed interactive sessions to stop loading uninstalled plugins from a project's `enabledPlugins` when its `extraKnownMarketplaces` are set up. Install them, or run `/reload-plugins`
- Changed startup to stop downloading a plugin from your own `enabledPlugins` when only the project declares its marketplace or the project sets custom environment variables; run `claude plugin install`
- Changed sandboxed sessions on macOS and Linux to run shell startup files in an empty folder: project-only aliases and functions don't load, nor variables in Claude Desktop (set `env` in settings)
- Changed sandboxed sessions to ask before a Bash command that sets a variable runs outside the sandbox, or refuse it in `claude -p`, if your shell reads a startup file like `.zshenv` for every command
- Changed sandbox paths that end in a space on macOS, Linux and WSL: `allowRead` and `allowWrite` open only that exact name, so remove stray spaces from them
- Changed prompt suggestions in cloud sessions, the desktop app and VS Code to appear less often after 8 turns in a row started by background tasks, saving usage until you're back
- Changed `/design-sync` to publish only to Design System artifacts, now that standalone Claude Design has closed
- Changed Claude's `git status`, `diff` and `log` to ask first, except in auto mode, where you trust only a folder inside the repository; trust its top folder, or use `--add-dir ~` if it's your home
- Windows: Changed auto mode to assume you have uncommitted work when `git` comes from Cygwin or MSYS2. To let it check, put Git for Windows first on `PATH`
- Removed `/design-login`, `/design consent` and `/design revoke`, now that standalone Claude Design has closed
- Self-hosted runner: Changed (breaking) sessions without workspace trust to ignore a repository's agent named like a built-in one, such as `Explore`, along with its tool and turn limits; rename it
- Self-hosted runner: Changed `--release-idle-session-min` to also release a session that waits at a nested subagent's permission prompt; save uncommitted changes in a `post-session` hook
- [VSCode] Added a `full` option to the `claudeCode.transcriptWidth` setting, which lets the chat fill the panel in the new look
- [VSCode] Added a one-time notice when `~/.claude/CLAUDE.md` no longer loads because `CLAUDE_CONFIG_DIR` is set
- [VSCode] Fixed text pasted after a click in the chat being lost behind a permission prompt, where pressing Enter then approved the request
- [VSCode] Fixed a side bar chat without Remote Control coming back blank, and its task stopping, when the window reloaded or extensions restarted over 10 minutes into a task that Claude was working on
- [VSCode] Fixed a session not being reopened, and losing its draft, after its tab or side bar was hidden while it loaded
- [VSCode] Fixed a subagent's work being lost when you answer No to its permission request
- [VSCode] Fixed the sign-in page coming back at every message after an Anthropic Console sign-in with several chats open in the side bar
- [VSCode] Fixed the sign-in screen sometimes opening no browser after your sign-in was revoked, when your company requires a specific organization
- [VSCode] Fixed claude.ai connectors missing from the session you sign in from
- [VSCode] Fixed the MCP servers dialog giving no reason when a server didn't load because of a mistake in its config, such as a missing `type` or invalid JSON in `.mcp.json`
- [VSCode] Fixed the first skill or command added to a project or home folder missing from the slash menu of new side bar sessions
- [VSCode] Fixed the @-mention list hiding nested folders such as `src/lib` when only the top-level `lib` is excluded, and ignoring a folder's own `files.exclude` in multi-root workspaces
- [VSCode] Fixed extra tabs and duplicate copies when you click a cloud session again while it loads or after it failed to open
- [VSCode] Fixed the Plugins dialog offering no Install button for a plugin that is installed only for another project
- [VSCode] Improved Autosave to also save a file before Claude reads it with simple shell commands such as `cat` or `head`, and before some `sed` edits
- [VSCode] Changed Claude in Chrome, when it's enabled by default, to follow the session's permission mode: auto and bypass mode no longer ask before browser actions
- [VSCode] Changed the plan tab to follow the `claudeCode.transcriptWidth` setting in the new look, so plans can be wider than before
- [Claude Code on the web] Fixed Claude missing the end of a failed command's output when the command printed more than 30 KB

## 2.1.348

- Added `attachments` to the input of `UserPromptSubmit` hooks: the images and documents sent with the prompt, with a file path for each image
- Added keys to select text and open links in fullscreen mode: `Shift+Left` at an empty prompt shows a cursor to select from, and `Ctrl+]` opens the link under it
- Added `CLAUDE_CODE_RESTORE_CONFIG_FROM_BACKUP`: with it set, `claude -p` restores a damaged `~/.claude.json` from its newest good backup instead of exiting
- Added a warning on stderr when `claude -p` continues although a managed hook couldn't run, timed out or returned invalid JSON (on Windows, only with text output in a terminal)
- Added a note field to permission prompts in screen reader mode. Select an option, then press Tab
- Windows: Added a check that refuses an `rm` of your home folder typed directly in a Git Bash command, though not one in a script, `bash -c` or PowerShell
- Fixed some HTTP MCP servers losing their tools after a short network loss (regression in 2.1.347)
- Fixed every message failing on newer models behind a gateway or cloud proxy that refuses a new beta header with a 403 naming it (regression in 2.1.347)
- Fixed Claude restarting a background command, agent, monitor or MCP call that you had stopped, after the app restarts or you reopen the session
- Fixed the usage limit message repeating each time a background command, scheduled task, teammate or other notice woke Claude at the limit
- Fixed messages typed during `/compact` or a `!` command being sent as separate turns, one per message
- Fixed Claude removing passwords and codes from auto memory after you had asked it to remember them, in conversations started on 2.1.341 through 2.1.346
- Fixed auto mode blocking steps of a plan that you had just approved in the terminal, VS Code or Claude Desktop's Code tab
- Fixed auto mode refusing Claude's first edit to common project files, such as `package.json`, just because your `PreToolUse` or `PermissionRequest` hooks mention them (regression in 2.1.346)
- Fixed auto mode refusing some Bash commands that delete nothing as dangerous removals
- Fixed Claude waiting indefinitely when told to continue only after a background subagent completes
- Fixed auto mode behind a gateway sending a message up to 13 times when the gateway refuses it with an unexplained 400 or 422 later in a session (regression in 2.1.347)
- Fixed a slow commit or push being moved to the background when a subagent reported back, where a failing commit hook could erase Claude's next edits
- Fixed resumed sessions outside auto mode failing with a 400 at every message when a non-Claude model behind a gateway requires its earlier thinking (regression in 2.1.347)
- Fixed a session resumed right after a compaction overwriting its earlier file backups, so that rewinding code restored the wrong text
- Fixed rewinds in cloud and `claude remote-control` sessions: one to before a `/compact` came undone when the session restarted, and some were reported as done though the server hadn't saved them
- Fixed Claude being able to overwrite a notebook that it hadn't seen, or any file on older models, after you stopped it while it was reading that file
- Fixed Claude Code signing you out of the GitHub CLI (`gh` 2.103+) by stopping a `gh` call while it renewed your token; with `CLAUDE_CODE_SUBPROCESS_ENV_SCRUB` on Linux, also update to `gh` 2.104+
- Fixed a session rename or automatic title sometimes reverting to the old name, and background sessions being renamed after their first turn
- Fixed mouse movement interrupting Claude or typing text like `35;61;29M` into the prompt in fullscreen mode on a slow connection or busy container
- Fixed tall tables losing or repeating text in scrollback outside fullscreen when their column widths changed while streaming
- Fixed undo (`Ctrl+_`) removing typed text along with a paste, completion or history pick, and doing nothing after a dialog; it can now also restore a draft replaced by a recalled prompt that you sent
- Fixed a half-written prompt being lost when you pressed `↑` and then opened a dialog or `Ctrl+O`, and `↑` bringing back a stopped prompt without its image
- Fixed a stashed `!` or `/` command returning to the prompt by itself and running with the next line typed; it now waits for `Ctrl+S`
- Fixed a stray space being added to the prompt when a new line follows a pasted image (anthropics/claude-code#91929)
- Fixed plugin marketplace updates deleting your own unpushed changes in the marketplace's folder; they now go to `~/.claude/plugins/.trash` for a while
- Fixed automatic plugin updates replacing a working plugin with one whose npm packages couldn't be installed
- Fixed `git-subdir` plugins in private repositories failing to install on macOS when Apple's git keeps the HTTPS login in the keychain
- Fixed custom agents, commands, and output styles in `~/.claude` disappearing from a running session when reloading them took longer than 3 seconds
- Fixed "No transcript found for agent ID" when Claude messages an earlier subagent after `/branch` or after copying a session to another account
- Fixed some workflows failing immediately with the error "parallel() expects an array of functions, not promises"
- Fixed subagents not getting the new folder's `CLAUDE.md` after a `/cd`, and `InstructionsLoaded` hooks not firing for that folder's `CLAUDE.md`, `AGENTS.md` and rules
- Fixed Bash commands sometimes running in the wrong folder when a shell startup file, such as `.bash_profile`, changes directory
- Fixed a symlinked `.git/hooks` or settings file sometimes being deleted after a sandboxed command on macOS and Linux; it is now renamed, and Claude tells you
- Fixed stopping a status line, hook, or shell command on macOS and Linux sometimes terminating an unrelated process that had been given the same process ID
- Fixed connectors sometimes having no tools when their server refused a setup message
- Fixed a claude.ai connector being hidden in interactive sessions by a plugin's MCP server at the same address that you hadn't signed in to
- Fixed forms from MCP servers: some were cancelled after a sign-in or reconnect, the first stayed open after the server cancelled it, and HTTP tool calls timed out after 60 seconds while one was open
- Fixed dated model IDs such as `claude-haiku-4-5-20251001` failing on Microsoft Foundry when the deployment has its default name
- Fixed the `anthropic-user-profile-id` custom header having no effect on Amazon Bedrock, also through `claude gateway`: the ID now goes in the request body, for models that accept it
- Fixed OpenTelemetry export over gRPC with TLS to a collector set by IP address
- Fixed `CLAUDE_CODE_MAX_TOOL_USE_CONCURRENCY` not limiting how many of a reply's tool calls run at once
- Fixed the Read tool showing garbled text for many UTF-16 files that have no byte-order mark
- Fixed `/code-review <number>` reviewing the checked-out branch instead of that pull request in cloud sessions with a newer GitHub CLI
- Fixed `/permissions` and `/config` saying that a change was made when the settings file couldn't be written
- Fixed `claude purge` silently leaving the transcripts of git worktrees outside the project folder; it now warns about them
- Fixed Claude in Chrome setup waiting forever, and `/chrome` showing the installed extension as not detected, on macOS 27
- Fixed an unknown command starting shells until memory ran out on Fedora without `gettext` installed (anthropics/claude-code#115140)
- Fixed links in Claude's replies not showing their address in screen reader mode
- Fixed the folder trust prompt not showing the security guide's address in screen reader mode and in Terminal.app
- Fixed the timers on shell and agent pages in `/tasks` redrawing every second in screen reader mode
- Fixed Ctrl+Backspace, Option+Delete and Ctrl+W not deleting a word in menu text fields in screen reader mode
- Fixed screen magnifiers not following the selected row in `/diff` and other plugin panes. The cursor now moves to that row when `CLAUDE_CODE_ACCESSIBILITY=1` is set
- Linux: Fixed `pkill -f` ending the Bash command that ran it, and `pgrep -f` finding that command's own shell
- Linux: Fixed `~/.claude.json` not being saved, and first-run setup repeating, when the file is writable but its folder is read-only, as in a sandbox
- Remote Control: Fixed `claude remote-control` reopening an archived session at each start, and still refusing to run after an administrator had allowed it
- Remote Control: Fixed deleting a background session sometimes signing you out when your login had expired (regression in 2.1.347)
- Windows: Fixed most cases of editors and scripts failing to save large files, or to move or rewrite files in a slow Git repository, while Claude runs shell commands
- Improved the contrast of gray text, and of colored words in the light themes
- Improved the prompt after auto mode blocks a command: commands with pipes or `&&` can now be allowed for the session, not just once
- Improved `claude -p` and `dontAsk` mode: when a permission rule allows a program but not through `xargs`, Claude now runs the program directly instead of giving up
- Improved startup time of sessions with many plugin skills, most of all on slow disks
- Improved Remote Control and cloud sessions on desktop and web: they now show how far the branch is behind its base, and when its pull request has new commits to pull
- Windows: Improved Bash command speed on some slow PCs where Git Bash takes over 10 seconds to start; `ssh` there now needs an SSH agent for keys with a passphrase
- Changed `/code-review` in the terminal and cloud, on Opus 5.5 and Fable below max effort, to look for missed bugs and hide minor findings; `--include-nits` or `--include-pre-existing` shows them
- Changed auto memory so that `MEMORY.md` is no longer presented to Claude as instructions it must follow exactly; put strict rules in `CLAUDE.md`
- Changed VS Code and `claude -p` to stop before a Claude plan's chat continues on a Console API key. To go on, use `/fork` in VS Code, or `--fork-session` or `--allow-account-switch` with `claude -p`
- Changed OpenTelemetry cost, token and API request data, when you're signed in to Claude, to name third-party plugins and their skills; to keep those names out, set `OTEL_LOG_TOOL_DETAILS=0`
- Changed signing out in a container that mounts `.credentials.json` to also sign out the host and erase its saved plugin secrets
- Changed `claude -p` and piped runs: `!` shell lines in skills and commands that use piped arguments, beyond one plain word, are left for Claude to run; pass arguments you trust in the prompt instead
- Changed diff views in sandboxed, cloud and Remote Control sessions to show no content for files that the repository's own git filters change, such as notebooks under `nbstripout`
- Changed the Artifact tool to publish pages and files of up to 23 MiB, up from 16 MiB for pages and text files and 15 MiB for others
- Mods: Changed `ui.offer` to also fire before a prompt suggestion is generated, so that a mod can decline it; match `place: "toast"` to hear only toasts
- Self-hosted runner: Added orchestrator metrics that show when every `spawn-runner` hook slot is busy, and failures that could not be reported to Anthropic
- Self-hosted runner: Fixed failed repository downloads staying on the disk and filling it
- Self-hosted runner: Fixed `git fetch` being cut off after two minutes while Gerrit or an older git server prepares a large repository; it now waits up to ten minutes
- Self-hosted runner: Fixed auto mode turns failing with an authentication error behind a gateway that answers its safety check with a 403
- Self-hosted runner: Changed (breaking) `--nested-model-access` to work as in 2.1.346: no nested model access under server-managed settings or Anthropic-managed git
- Self-hosted runner: Changed (breaking) git reads without workspace trust to skip most of a clone's filters, not plain Git LFS: diffs can fail or show false edits. Partial clones may need a full fetch
- Self-hosted runner: Changed (breaking) those reads to fail on a symlinked `.git/index` or `.git/objects` entry, and to ask first for `git ls-remote`, after a prefix like `timeout` and on Windows
- Self-hosted runner: Changed (breaking) what those git reads need from your own `git` wrapper: it must allow `--exec-path`, `rev-parse` and `config`, and pass on `PATH` and `GIT_*` variables
- [VSCode] Added files that Claude changes with Bash commands in auto or bypass permissions mode to Review Session Changes (Git repositories only)
- [VSCode] Fixed permission prompts being answered by accident: by a number typed in the message box, by Enter after you click in the chat and type, or by Enter in Find (anthropics/claude-code#116867)
- [VSCode] Fixed sessions ignoring the Python environment selected from the status bar
- [VSCode] Fixed Claude's edit being lost when you typed in the same file on a mapped or `subst` drive on Windows, and rewinding a later message deleting unsaved text that you typed while Claude edited
- [VSCode] Fixed proposed edits: closing the diff with Save after clicking the chat lost your changes, and your keys went to a chat that the diff covered; the diff now opens behind that chat
- [VSCode] Fixed an unsent prompt in a Claude tab sometimes being lost when VS Code is closed and reopened
- [VSCode] Fixed file links in replies opening a same-named file of another folder after Claude moved into a subfolder, and links into that subfolder not opening over Remote Control
- [VSCode] Fixed Claude treating selected code as current after it had edited part of it, and a selection that you had removed from the message box coming back after you accept or reject an edit
- [VSCode] Fixed sessions being titled after browser automation when Claude in Chrome is connected
- [VSCode] Changed signing out to also turn off Remote Control in open chats; `/remote-control` turns it back on after you sign in
- [VSCode] Changed the new look: your messages are bubbles on the right, with selected code, terminal output and browser tabs as chips inside them
- [Claude Code on the web] Added a Copy conversation button to some cloud and Remote Control sessions, offered when copying a long one misses some messages
- [Claude Code on the web] Added `/memory` to some cloud sessions, where it shows the `CLAUDE.md` files that the session loaded
- [Claude Code on the web] Fixed sessions still showing as Active in a self-hosted environment's admin details after their runner stopped responding; they now read "Runner not responding"
- [Claude Code on the web] Improved a self-hosted environment's admin details: they now point out sessions queued with no runner connected, or waiting to retry after a failed start
- [Remote Control] Fixed a session often staying marked unread on your phone after you read Claude's reply in the desktop app
- [Claude Tag] Fixed people being notified when Claude posted in another Slack thread or channel on their behalf; the post now links to their profile instead of mentioning them
- [Claude Tag] Fixed pull request descriptions often not naming the person who tagged Claude in a Slack thread started by a bot

## 2.1.347

- Added `/eval-builder` (beta on paid Claude plans) to test `/code-review` on your past pull requests and see if a `REVIEW.md` change helps
- Added a prompt to allow an action that auto mode blocked, shown when Claude stops without it. For a command in the terminal, press `ctrl+x y` to always allow it or `ctrl+x o` to allow it once
- Added a prompt in VS Code and background sessions before a conversation continues on a different account or organization than it started on (rolling out)
- Added a check on macOS, Linux and WSL that refuses to `rm` your home folder, the whole disk or a top-level system folder, even in a script; not on self-hosted runners or with a temporary config folder
- Added `/desktop` and `claude --desktop` for people signed in with an API key or a Console account; `/desktop` asks before it copies your session to Claude Desktop
- Added company sign-in through device management: set `inferenceIdpOidc` and `ANTHROPIC_BASE_URL` in managed settings, and people sign in through your identity provider with no `apiKeyHelper` script
- Added skills from MCP servers (beta) on Bedrock, Vertex, Foundry and other clouds, though not in `claude -p`, if an admin sets `disableDirectMcpSkills` to `false` in managed settings
- Added MCP tasks (long-running tool calls) in forks, in subagents in VS Code and Claude Desktop, and in both apps on Bedrock, Vertex and Foundry; `CLAUDE_CODE_DISABLE_MCP_TASKS=1` turns them off
- Added a warning in the last 7 days before an Enterprise Admin Console sign-in expires: at startup, on stderr in `claude -p`, and as a date in `claude auth status`
- Added retries to OpenTelemetry exports over HTTP when the collector can't be reached, and support for IPv6 addresses and `user:password@` in endpoints
- Added search to Claude's Artifact tool, so that it can find your artifacts by title
- Added a warning when removing a plugin marketplace or running `claude plugin prune` can't delete a plugin's saved options or secrets
- Added a warning to `/logout` and `claude auth logout` that names the MCP server logins that could not be revoked
- Fixed Claude being told to carry on with its last task and ask you nothing after `/compact`, or when a compaction runs just before your new prompt
- Fixed auto mode ignoring what you say when it decides what to allow: to a running subagent, in the terminal when you decline a prompt or plan, and, behind gateways, in answer to Claude's questions
- Fixed `WebFetch` allow rules not covering pages that Claude reads through a subagent: auto mode reviewed each one, and an `ask` rule for `Agent` made them ask, or fail in `claude -p`
- Fixed Claude Code telling you to run `/login` or sign in when a firewall, proxy or organization policy refuses a request (403)
- Fixed Re-authenticate in `/mcp` signing you out of some servers; to revoke the old token, choose Clear authentication first (anthropics/claude-code#113862)
- Fixed MCP tools missing or out of date for a whole session when an HTTP server's first list of them is cut off, or they change while Claude Code loads them
- Fixed messages from a channel (`--channels`) being lost in the terminal when it sent them before Claude Code had listed its tools
- Fixed `claude --continue` in a worktree opening an old copy of a Claude Desktop conversation, and `/resume` listing a stopped background conversation twice or giving Claude an old `CLAUDE.md`
- Fixed `/rewind` leaving agents running that the removed messages had started, and not saying when a file has no usable backup; `--rewind-files` now exits with status 1 if that left nothing restored
- Fixed Claude overwriting saved memories that it hadn't read, or lines that another session had added to `MEMORY.md`
- Fixed Claude deleting or overwriting the wrong cells in Jupyter notebooks whose cells have no IDs
- Fixed subagents restarting after you stop them if a late message arrives from the Claude app, and "Send now" sometimes stopping a subagent instead of moving it to the background
- Fixed subagents being unable to write `.md` files whose names start with report, summary, findings or analysis (anthropics/claude-code#44657, anthropics/claude-code#81475)
- Fixed subagents and tools being unable to open images that you send while Claude is working
- Fixed prices such as `$20` in skills and commands being overwritten by arguments; `$N` is now one digit, so use `$ARGUMENTS[10]` for later ones (anthropics/claude-code#87109)
- Fixed plugins in your own `enabledPlugins` settings not loading when they weren't on your computer yet (anthropics/claude-code#76759), and claude.ai plugins never loading in short `claude -p` runs
- Fixed sessions with `--plugin-dir`, `--mcp-config` or `--agents` still being refused after an admin removed `disableSideloadFlags` from server-managed settings
- Fixed `SessionStart` hooks that append to `CLAUDE_ENV_FILE` adding the same lines at every resume and compaction, which could make every Bash command fail
- Fixed `SessionStart` hook messages not showing after `/clear`, plain text from `mcp_tool` hooks on a prompt not reaching Claude, and plugin `InstructionsLoaded` hooks not running as `claude -p` starts
- Fixed typing freezing for seconds when a hook's `watchPaths` names a huge folder, or at startup when your keybindings file is very large
- Fixed Enter, pressed to send a message at startup, accepting the offer to try fullscreen instead, which restarted Claude Code and lost the message
- Fixed every turn failing after `/effort` or a compaction behind a gateway that drops or rewrites effort settings, and turns failing behind LiteLLM when it falls back to an older model
- Fixed Esc while `/ultrareview` starts saying "cancelled" when the review still ran and could bill you; it now stops it, or says that it couldn't
- Fixed `/cost` and the status line reporting a prompt cache miss that didn't happen after Claude asked the advisor (anthropics/claude-code#114031)
- Fixed the red "Auto-update failed" line staying until you quit, even after a later update check succeeds
- Fixed plan mode in `claude -p` spending turns looking for a tool that isn't there before it gives the plan
- Fixed `claude purge` saying that it deletes memory that it keeps, such as a worktree's; it now warns about what it leaves
- Fixed a repository's git hooks no longer running after Claude Code makes a worktree, if its `core.hooksPath` starts with `~`
- Fixed teammates in tmux and iTerm2 panes leaving their team when you press `←` there or run `/background`, `/tui`, `/setup-bedrock` or `/setup-vertex`
- Fixed path lists such as `@./`: Tab closed the list on Windows, and Enter or Tab could overwrite another word or pick a file with a similar name
- Fixed copied text in fullscreen mode holding extra lines from behind the `@` and `/` menus, or missing words under the "Jump to bottom" label
- Fixed narrow windows cutting off file names in `/memory` and the default model in `/model`, and hiding "don't ask again" for Web Search
- Fixed screen reader mode: prompts in background sessions took only Esc, and VoiceOver skipped new text in macOS Terminal
- Fixed `/design-sync` leaving out some fonts, components and docs, and cropping some toasts and dialogs
- Fixed failed commands being blamed on low inodes when the disk doesn't report how many are free (anthropics/claude-code#113387)
- Fixed connection failures behind company certificates that limit the IP addresses they cover
- Fixed for mods: messages that a compaction hook removed came back on resume, tool calls from some third-party models were lost, and claude.ai connectors asked for a second sign-in
- macOS: Fixed sandboxed commands taking minutes to start on network and cloud drives when a wildcard `Read` deny rule is set (regression in 2.1.346)
- Linux: Fixed Claude Code crashing at startup where a seccomp profile blocks the `personality` system call
- Remote Control: Fixed a message running though you pressed Stop before Claude started on it, and Claude Desktop and VS Code sessions showing as idle while an auto mode prompt waits
- Windows: Fixed a crash at startup when Astrill VPN is installed
- Windows: Fixed folders and file links opening in an Explorer window that you can't see
- Improved `/effort` and `ultrathink` on Bedrock, Google Cloud and the Claude apps gateway: with newer models, changing effort keeps the prompt cache, and `ultrathink` runs its turn at xhigh
- Improved reading on Bedrock, Vertex and Foundry, and with telemetry off: Claude opens short PDFs that you @-mention, reads the first 10 pages of long ones, and finds up to 500 files at once
- Improved compaction on Bedrock, Vertex and Foundry, and with telemetry off: Claude is told which skills were cut short, so that it can load them again
- Improved mouse use in fullscreen mode: scrollbars, panel close buttons and slider arrows are easier to click
- Improved screen reader mode: headings and quotes say what they are, `/` and `@` say how many suggestions there are, and VoiceOver in macOS Terminal reads each reply once it's finished
- Windows: Improved startup time for projects on mapped network drives
- Changed (breaking) `CLAUDE_CONFIG_DIR`: when it's set, `~/.claude` instructions stop loading. To keep them, add `@~/.claude/CLAUDE.md` to its `CLAUDE.md` and link its `rules` to `~/.claude/rules`
- Changed (breaking) TLS to refuse trusted root and intermediate certificates that aren't marked as a certificate authority, or that are limited to another use. Reissue them and remove old copies
- Changed (breaking) Bash allow rules such as `Bash(rm *)` and `Bash(sed *)` to no longer cover those commands when `xargs` runs them: they now ask, or are refused in `claude -p`
- Changed (breaking) Agent SDK apps and Claude Code GitHub Actions: read-only Bash commands with shell syntax, such as `$` or brackets, now need the app's permission or a `Bash` allow rule
- Changed plan mode to ask you more often before it plans, where what you want is unclear
- Changed `/remote-control <message>` to turn Remote Control on and send the message to Claude; to name the session, use `/rename`. `/remote-control off` now turns it off
- Changed `claude remote-control --only-plugins claude-science`: root can use it with `--dangerously-skip-sandbox`, it asks about GPUs where there's a job scheduler, and most updates don't make it ask
- Changed a `$N` written after one or two capitals, such as `ID$1`, to stay as written in skills and commands; use `$ARGUMENTS[1]` instead
- Changed `/logout` and `claude auth logout` to ask MCP servers to revoke recently used logins where possible; some servers also sign you out on your other computers
- Changed `/code-review` with no target to review only the current branch of a Graphite or git-town stack. For all of it: `/code-review origin/main...HEAD plus uncommitted changes`
- Changed `/code-review`'s findings: ones about security or your `REVIEW.md` are labeled, and "Important" is gone, because any finding with no label is important
- Changed recovery from unexplained 400 errors behind gateways and on Bedrock, Vertex and Foundry: Claude Code retries once, then turns off optional API features until `/clear`
- Changed Bedrock, Google Cloud and Claude apps gateway requests to carry one more beta header. If a proxy refuses it, let it through, or drop them all with `CLAUDE_CODE_DISABLE_EXPERIMENTAL_BETAS=1`
- Changed the wait for a first response on custom base URLs, gateways, Bedrock, Vertex and Foundry to end at 5 minutes instead of 5 to 6. To wait longer, raise `CLAUDE_STREAM_IDLE_TIMEOUT_MS`
- Changed files that Claude saves from connectors and the web, when you're signed in to Claude: only you can read them on macOS and Linux, and macOS and Windows mark them as downloaded
- Changed Claude's `PATH` for the new `rm` check: if Bazel 8 or earlier rebuilds as you and Claude take turns, set `--action_env=PATH=<your PATH>` and `--host_action_env=PATH=<your PATH>` in its config
- Changed OpenTelemetry `claude_code.llm_request` spans: `gen_ai.request.model` drops the `[1m]` tag, and `gen_ai.response.id` is now the message ID, absent on failed requests
- Changed gateway hint headers: teammates in tmux or iTerm2 panes now send `x-claude-code-request-class: subagent` instead of `main`
- Changed mods to keep routine lines, such as loads and reloads, out of the transcript; failures still show
- Self-hosted runner: Added secret rotation without a restart: the orchestrator picks up a new secret from `--environment-secret-file`
- Self-hosted runner: Added a log warning and two `/metrics` gauges for low memory on Linux, and `connected` and `last_error` in `GET /healthz`, which show why a runner isn't polling
- Self-hosted runner: Fixed the runner exiting, and stopping all its sessions, when reading one session's output failed
- Self-hosted runner: Changed (breaking) sessions with `--nested-model-access` and server-managed settings: an older Claude Code started inside one is refused. Update it, or turn the option off
- [VSCode] Added a "Show older messages" button that brings back earlier messages in reopened compacted sessions and in very long ones
- [VSCode] Added the `claudeCode.transcriptWidth` setting (narrow, medium or wide) for the new look, which now uses more of a wide tab by default
- [VSCode] Added to the new look: a Delete button in a chat's session history (anthropics/claude-code#91945), and the minutes left on the prompt cache (anthropics/claude-code#115157)
- [VSCode] Fixed Claude missing unsaved changes in a file that you @-mention
- [VSCode] Fixed rewinding code deleting text that you had typed, but not saved, before sending the message
- [VSCode] Fixed edits to a proposed diff being lost when you save it right away or the file changes before you accept it, and a slow format on save losing Claude's next edit
- [VSCode] Fixed reopened conversations missing their later turns after a question or permission prompt that you left unanswered
- [VSCode] Fixed turns made in a terminal going missing when you return to the session in the panel, or after Kill Terminal
- [VSCode] Fixed `/model` saying that it switched back to the session's first model while prompts kept going to another
- [VSCode] Fixed subagents losing their earlier work ("No transcript found") after you fork or rewind a session
- [VSCode] Fixed Claude being unable to use the Chrome tab that `@browser` opens or that you pick from its list; `/clear` closes that tab unless you picked a page
- [VSCode] Fixed @-mention suggestions following links with `search.followSymlinks` off and, in very large folders, missing files or ranking an exact name low
- [VSCode] Fixed code pasted at the start of a line losing its first line's indentation when you send it
- [VSCode] Fixed renamed sessions getting their old name back after a large message
- [VSCode] Fixed the microphone button looking ready before it was recording, so that your first words were lost
- [VSCode] Fixed sessions that are working, run a background task or use Remote Control still sending usage events after you turn off VS Code's telemetry setting
- [VSCode] Fixed in the new look: text typed under an open prompt vanished from the fifth line on, and Session history and New session were missing from Cursor's side bar
- [VSCode] Fixed the plan link doing nothing in the new look while the plan's tab is open (anthropics/claude-code#116606)
- [VSCode] Improved the new look's speed: opening and switching between long sessions, Find, and the file list after `@`, which now updates as you type
- [Claude Code on the web] Added an Owner setting on Team and Enterprise plans that turns off personal cloud environments, so members can start new sessions only in ones shared with the organization
- [Claude Code on the web] Added a "Download all" button for when Claude sends you several files at once in a cloud session
- [Claude Code on the web] Fixed an MCP server's form or link request not appearing in your sessions on self-hosted runners, which could leave Claude waiting until it timed out
- [Claude Code on the web] Fixed some cloud sessions offering to edit environment settings that couldn't be saved
- [Claude Code on the web] Fixed scheduled tasks showing a run as completed when it had ended with a question from Claude
- [Remote Control] Fixed a disconnected terminal session sometimes looking as if Claude was replying after you sent a message; the page now says messages wait until it reconnects

## 2.1.346

- Added `sandbox.allowNewRepositories` for macOS: with it on, sandboxed commands can clone or create git repositories inside your project
- Added a warning to `claude plugin uninstall` and `/plugin` when a plugin's saved options or secrets may not have been deleted, with what to do next
- Added `OTEL_LOG_SYSTEM_PROMPTS`, which puts custom and appended system prompts on OpenTelemetry trace spans in terminal and SDK sessions; off by default
- Added `error.type`, request settings and tool names to OpenTelemetry spans. Failed turns now have the status error, so check dashboards and alerts that count it
- Added `cc_entrypoint`, the name of the Claude Code app in use, to `metadata.user_id` in requests through an LLM gateway; `CLAUDE_CODE_ATTRIBUTION_HEADER=0` leaves it out
- Fixed Claude often ignoring your next message after you press Esc on `/compact` or a `!` command, or `/rewind` to a command
- Fixed "Summarize from here" in `/rewind` losing part of the conversation when you pick a message that comes before an earlier summary
- Fixed long conversations failing with "Prompt is too long" after a large `CLAUDE.md` changes, and summaries being cut off at the end when the model reaches its output limit
- Fixed deleting a background session in `claude agents` also deleting a worktree that another session uses, with its uncommitted changes
- Fixed cloud and self-hosted sessions sometimes running an old message again after you press Stop, and Stop not ending a `/loop` that sets its own pace
- Fixed subagents ending early, without a result, after they start a Monitor, and sometimes losing their task when they're resumed
- Fixed commands with a `timeout` over 10 minutes being stopped early in `claude -p`, the Agent SDK and cloud sessions
- Fixed Claude sometimes undoing your edits to a file it wrote, after you mention only some lines of that file
- Fixed changes you make in VS Code's diff being dropped when you answer Yes in the terminal, and an edit that waits for your approval being rejected when another agent finishes
- Fixed the `@` list attaching the wrong file, or none, for some names with non-English letters, symbols or spaces
- Fixed Grep missing matches at the end of a line in files with Windows (CRLF) line endings
- Fixed Claude not being able to read part of a Jupyter notebook that's too large to read whole
- Fixed picking a built-in command such as `/login` in the `/` menu running a skill of the same name
- Fixed built-in commands such as `/plan` and `/goal` running twice when a new message interrupts a `UserPromptSubmit` hook
- Fixed Claude not getting a folder's `AGENTS.md` after you `/cd` into it, and `InstructionsLoaded` hooks not firing for a subfolder's `AGENTS.md` when Claude reads a file there
- Fixed skills with `context: fork` reporting only success when their agent hit `maxTurns`, or when `general-purpose` ran because their agent wasn't loaded
- Fixed Claude Code telling you to run `/login` when the API refuses a request for another reason, such as a blocked IP address
- Fixed earlier thinking and the prompt cache being lost when you resume a conversation behind a gateway that has its own names for models
- Fixed Claude not seeing changes to an MCP server's tools until it reconnects, when the server doesn't declare `tools.listChanged`
- Fixed an organization's effort cap of `low` or `medium` not applying when `CLAUDE_CODE_EFFORT_LEVEL` is `auto` or `unset`, or effort is a number
- Fixed Claude still starting workflows after you turn Ultracode off in a conversation that was compacted
- Fixed `/code-review` of a branch in a shallow clone reporting changes that the branch never made
- Fixed `claude plugin eval` in a terminal using an `ANTHROPIC_API_KEY` that you declined, instead of your claude.ai login
- Fixed an extra billed request at startup when `ANTHROPIC_AUTH_TOKEN` holds a Claude apps gateway token outside gateway mode; spend warnings in those sessions now wait for the first reply
- Fixed `/desktop` failing when you run it before your first message
- Fixed forking a `/btw` side question with `f` asking the question a second time
- Fixed `cp` and `sed` asking for permission to edit files in skill, agent, command and `--plugin-dir` folders when they only read them
- Fixed `claude agents` showing a resumed background session twice, and the error for an outdated session not giving the `claude respawn` command that restarts it
- Fixed `claude purge` reporting success when it can't read a transcript folder; it now lists the folder and exits with status 1
- Fixed copied text missing or repeating lines in fullscreen mode when you scroll or drag past the edge while selecting, or make the window shorter
- Fixed the cursor jumping out of the prompt while you type when an MCP server's form is waiting
- Fixed mods' floating boxes covering warnings and queued messages, and clicks landing on the wrong row in fullscreen in VS Code's terminal while a mod shows a clickable element
- Fixed web search failing with a 400 error on Vertex AI when Claude Code doesn't recognize the model ID
- Fixed requests with tools failing on Bedrock when the endpoint refuses the `eager_input_streaming` field
- Fixed plugin marketplaces on Bitbucket failing over SSH on a computer that trusts only one of `bitbucket.org` and `ssh.bitbucket.org`
- Fixed the error for adding an Anthropic web address as a plugin marketplace, which now names the official marketplace to add instead (anthropics/claude-code#64795)
- Fixed Git over SSH failing in the sandbox despite `allowRead` on your key, when `~/.ssh` or its files are symlinks or `allowRead` also lists `~`
- macOS: Fixed "Not logged in" at startup and remote MCP servers asking you to sign in again when the keychain is slow, and the keychain locking again after you enter its password
- macOS: Fixed `sysctl` failing in the sandbox for values that the sandbox allows, such as `hw.ncpu`; ones that it refuses are now left out of the output with no error
- Linux: Fixed sandboxed commands silently losing what they write to a hidden `~/.ssh`, `~/.aws` or `~/.okta`; most such writes now fail with an error
- Remote Control: Fixed messages that you type in a terminal being lost when the Claude app opens the same conversation again
- Remote Control: Fixed each notification starting a turn that fails after your stored sign-in expires, in terminal and `claude -p` sessions
- Windows: Fixed scripts that Claude pipes to another program in Windows PowerShell 5.1 losing their first command, and mouse hover in fullscreen in older versions of Windows Terminal
- Windows: Fixed MCP servers added in a terminal missing in VS Code for the same folder, and the other way round
- Improved npm 12 installs: when npm skips Claude Code's install script, the error now gives the command that fixes it, and `claude` exits with status 126
- Improved cloud sessions: when your network settings block a site, Claude can now use an allowed official source for the same thing, or ask you to allow the site
- macOS: Improved home-folder searches to cause fewer "access data from other apps" prompts: Claude's built-in `rg` now skips `~/Library/Containers` and `~/Library/Group Containers`
- Windows: Improved how soon PowerShell commands start on Bedrock, Vertex and Foundry, and with telemetry off; `CLAUDE_CODE_DISABLE_SHELL_HEAD_START=1` turns this off
- Changed auto mode to check Claude's edits to scripts that your `PreToolUse` and `PermissionRequest` hooks run
- Changed `claude -p` with text or JSON output to exit with status 1, not 0, when a skill or custom command can't build its prompt, such as when its shell command fails
- Changed `claude mcp get` to hide secret header and environment values, such as `Authorization` tokens; scripts that read them now get `[REDACTED]`
- Changed results of background MCP tools over 50,000 characters to be saved to a file, to use less context; a tool can raise this with `anthropic/maxResultSizeChars`
- Changed the sandbox on macOS and Linux to keep Claude Code's own program read-only; if your project installs Claude Code or the Agent SDK, run `npm ci` or update that package outside the sandbox
- Changed `OTEL_LOG_TOOL_DETAILS` to also put the names of the tools offered to the model on OpenTelemetry trace spans
- Changed `claude plugin validate` to report files in a plugin's `bin/` folder as a note, not a warning, so `--strict` no longer fails on them
- Changed Bedrock on AWS GovCloud, where `ANTHROPIC_BEDROCK_BASE_URL` names its host, to show long file writes as they're made; `CLAUDE_CODE_ENABLE_FINE_GRAINED_TOOL_STREAMING=0` turns it off
- Linux: Changed (breaking) the sandbox to start your system's `bwrap` and `socat` even if others come first on `PATH`; managed `sandbox.bwrapPath` and `sandbox.socatPath` pick others
- Self-hosted runner: Added a daily log warning, from 30 days before the environment secret expires, and a metric with its expiry time
- Self-hosted runner: Added `claude_code_self_hosted_runner_session_queue_wait_seconds`, how long sessions waited for a runner, to each runner's `/metrics`
- Self-hosted runner: Added a log line that says what to do when a session can't start because git has no credentials
- Self-hosted runner: Fixed most cases of a session resumed on a kept disk undoing a teammate's work: if a file its branch added differs or uses a git filter, it starts from its original branch again
- Self-hosted runner: Fixed a setup or Stop hook running twice at once when user settings list it in the background and project settings in the foreground
- [VSCode] Added support for MCP servers that ask you to open a link, such as a sign-in page, and for their forms in the panel's old look
- [VSCode] Fixed Claude's edit missing from an open file, or lost at your next save, when you type in the file at the same time
- [VSCode] Fixed unsent text in a Claude tab being lost when VS Code restarts its extensions
- [VSCode] Fixed chats missing from the session list, and blank after a reload, when their prompts begin with a tag such as `<task>` and no title was made
- [VSCode] Fixed a double-click on a collapsed permission prompt's arrow pressing one of its answers
- [VSCode] Fixed typing `/review` or `/new` running a built-in command instead of your own command of that name
- [VSCode] Fixed Rewind code deleting or reverting files that only the original session edited, in a session forked at a message sent while Claude was working
- [VSCode] Fixed session groups disappearing when you change groups in two windows of the same repository
- [VSCode] Fixed the extension being blocked as modified in Cursor when signature verification is on
- [VSCode] Fixed selected lines staying attached to your next message in Claude Code's terminal after you close their file (anthropics/claude-code#58886)
- [VSCode] Fixed voice dictation being off while `CLAUDE_CODE_DISABLE_NONESSENTIAL_TRAFFIC` is set, and its shortcut not working on Hindi, Bengali, Tamil and similar keyboards
- [VSCode] Fixed session search not finding two-character Chinese, Japanese and Korean words in messages
- [VSCode] Fixed file links such as `__init__.py` in Claude's replies losing their underscores
- [VSCode] Improved how quickly chats open when git is slow to start
- [VSCode] Changed a turn that a window reload interrupts to go on in the mode you sent it in, instead of in Manual
- [VSCode] Changed the usage bars to warn at the same percentages as claude.ai

## 2.1.345

- Added a way to resume workflows that failed or that you stopped: press `p` in `/workflows`. Agents that had finished don't run again
- Added Shift-click to select text in fullscreen mode without dragging. Click the start, then Shift-click the end. Works in terminals that pass Shift-clicks to Claude Code
- Added a notice for subscribers that fast mode draws from usage credits: at startup when it's on, and in `/fast`
- Added automatic model switching for messages that safeguards flag as cryptanalysis: Fable 5.2 switches to Fable 5.1, and Opus 5.5 to Opus 5
- Added Workforce Identity (Vertex AI) and Microsoft Entra ID (Foundry) sign-in to `/login`, for organizations managed in Anthropic's Enterprise Admin Console; it replaces gcloud or az
- Added `permissions.webFetchAllowRulesSkipAsk` to managed settings: Claude then fetches the sites that you allow without asking, even if a rule makes it ask about all others
- Added the managed setting `sandbox.allowManagedExcludedCommandsOnly`: with it, only admins can exclude commands from the sandbox
- Added `model` and `context_window.context_window_size` to what tool, permission and Stop hooks receive
- Added to OpenTelemetry: `canonical_model`, which names a model the same way on every provider, each request's cost and context window size, and an event for plugins that don't load
- Added warnings on Bedrock and Vertex when your region settings don't fit your model, or when only some of your model settings have `[1m]`
- Fixed `npm install` on Node.js 18 and 20 installing 2.1.197, a version from June: unless you pin a version, you now get the current one
- Fixed conversations staying stuck on "Prompt is too long" when your MCP tools are too large for one request (anthropics/claude-code#102389)
- Fixed MCP servers being skipped for up to 15 minutes after you correct their settings, and long calls to local MCP servers timing out when your computer wakes from sleep
- Fixed an unrelated program sometimes being ended when Claude Code stops a local MCP server, on macOS and Linux
- Fixed plugins being uninstalled after a rename when their marketplace can't be read, and no longer loading after a marketplace's update brought a bad `marketplace.json`
- Fixed `claude plugin install` failing for official plugins on a computer where you had never opened Claude Code
- Fixed plugin marketplaces on Bitbucket failing over SSH after Bitbucket's move from bitbucket.org to ssh.bitbucket.org
- Fixed `/model` on Bedrock, Vertex and Foundry leaving you on a model that your account can't use, and hiding other versions of the model you're on
- Fixed `/model` showing and running the wrong default model for Enterprise members who had saved a model, when their admin had set a default
- Fixed resumed conversations behind an `ANTHROPIC_BASE_URL` gateway switching to another model ID, which could make your next message fail
- Fixed rewind overwriting your own changes to a file after Claude's edit to it was refused
- Fixed pictures and documents being removed from the conversation without notice when the API refuses one
- Fixed background hooks failing silently: you now see when one fails, and Claude gets the message of an `async` hook that exits with code 2
- Fixed hooks in a project's settings getting the wrong `$CLAUDE_PROJECT_DIR` after `/cd`, and a CLAUDE.md that a `SessionStart` hook creates not being read
- Fixed rules in `~/.claude/rules` being ignored when that folder has a link that Claude Code can't read
- Fixed worktree sessions and subagents refusing ordinary Bash commands, such as loops and `source`
- Fixed Bash commands of parallel subagents waiting, sometimes for minutes, in repositories where `git status` is slow
- Fixed subagents in a scheduled task getting the whole task and sometimes doing all of it (anthropics/claude-code#115578)
- Fixed subagents' worktrees staying locked after their background work ended, or being deleted when a message arrived as the subagent finished
- Fixed Claude waiting for background agents that had already finished, after you rewind, retry or edit a message
- Fixed Stop and Esc not ending a command that the "Send now" button had moved to the background
- Fixed `/stop` typed in `claude agents` starting a new session; it now tells you to open the session you mean and run `/stop` there
- Fixed long background sessions stalling on the first turn after a restart
- Fixed `/code-review` asking for permission at every read when the branch or commit isn't checked out
- Fixed "Unknown skill" errors when Claude calls a skill it just saved with Write or Edit in an existing skills folder
- Fixed auto mode blocking ordinary work as if it were a way around tools that Claude Code itself had turned off, such as PowerShell on Windows
- Fixed Claude still saving memories in an open conversation after you turn auto-memory off
- Fixed `claude purge` reporting success while leaving data behind when `~/.claude/projects`, or a project's folder in it, is a symlink; it now exits with status 1 and lists what to delete by hand
- Fixed high memory use at each prompt in sessions where Claude edits very large files
- Fixed small or narrow windows hiding the selected option in questions and `/model`, "don't ask again" in prompts for MCP tools, and long setting names in `/config`
- Fixed copied text being repeated or out of order when you scroll while selecting in fullscreen mode
- Fixed macOS asking for access to your folders for no clear reason when you start Claude Code in your home folder
- Fixed sandboxed commands sometimes not starting on Linux when a folder they can't write to is inside one they can't read (anthropics/claude-code#111621)
- Fixed `CLAUDE_CODE_SUBPROCESS_ENV_SCRUB` on Linux stopping Bash from loading `~/.profile`
- Fixed `/voice on` being refused as an unknown mode (anthropics/claude-code#113361)
- Fixed an `opusplan` row from the `modelPicker` setting not showing in `/model` (anthropics/claude-code#89690)
- Fixed OpenTelemetry's active time counting the time that a computer slept during a reply (anthropics/claude-code#109242)
- Fixed cloud and Remote Control sessions sometimes waiting forever on a permission prompt, ignoring a model switch, or replacing the permission mode you picked
- Remote Control: Fixed sessions ending after one refused request on a computer whose clock is ahead, and `claude remote-control` writing screen codes into log files
- Remote Control: Fixed a session keeping its old name when you rename it while the terminal or VS Code is closed
- Windows: Fixed garbled command output in Japanese, Chinese and Korean, and slow downloads and zip commands in PowerShell
- Windows: Fixed subagents and workflows failing when your computer wakes from sleep
- Improved startup: the prompt can now appear up to 2 seconds sooner
- Improved screen reader mode: MCP questions and forms, tabs and `/diff` now say what's selected, and Ctrl+C clears the text field in prompts
- Improved screen reader mode: Up and Down move through the `/` and `@` suggestions, and Enter runs a command only if you arrow to it or type its full name
- Improved automatic session titles: they now name the goal of the work
- Improved costs behind an `ANTHROPIC_BASE_URL` proxy: status lines of subagents now use far fewer tokens
- Changed plan mode: Claude now decides whether to use Explore and Plan agents, and suggests plan mode only when the right approach is unclear
- Changed what happens after Claude asks you a question: other actions that it had planned in the same reply no longer run, and Claude decides again with your answer
- Changed auto memory: Claude can again act on a go-ahead that you asked it to remember, such as "always push after you commit", without asking each time
- Changed `/release-notes` to `/changelog`, which shows what's new since your last update and can be searched; the old name still works
- Changed `claude login` and `claude logout` to point you to `claude auth login` and `claude auth logout`, instead of starting a session
- Changed auto mode to ignore approvals from hooks of skills, commands and agents; hooks in your settings and plugins can still approve
- Changed auto mode to check sandboxed Bash commands like any other: `sandbox.autoAllowBashIfSandboxed` no longer approves them, and an ask rule on all of `Bash` asks for them too
- Changed `/model` on Bedrock and Vertex to also list versions older than one pinned with a setting such as `ANTHROPIC_DEFAULT_OPUS_MODEL`; use `modelPicker` to set your own list
- Changed macOS managed preferences profiles: `cleanupPeriodDays` and `desktopSessionCleanupPeriodDays` under `Settings` are ignored again, as before 2.1.341. Set them outside `Settings`
- Changed computer use on macOS: when you type a new prompt, Claude can again use the apps that you allowed in the last 24 hours
- Changed the sandbox to look for `@anthropic-ai/sandbox-runtime` on your PATH; if Java tools lose the network, reinstall it with `--prefix ~/.npm-global`
- Changed (breaking, since 2.1.283) managed `sandbox` settings that hold an invalid value: they're no longer ignored, and can restrict commands or stop startup. `claude doctor` lists most such values
- Changed for Workforce Identity admins: before people update, register the redirect address that ends in `/gateway-sign-in/callback` with your identity provider, or they can't sign in
- Changed for Claude Desktop admins: when only `allowedWorkspaceFolders` turns the sandbox on, sandboxed commands in the Code tab can again read saved SSH and cloud logins
- Windows: Changed `claude purge` to leave data in place and exit with status 1 in a few setups, such as `~/.claude` linked to a network share; its output lists what to delete by hand
- Self-hosted runner: Added log lines and metrics on how long each step of a session's start takes, and on tool calls that a failing `PreToolUse` hook didn't check
- Self-hosted runner: Added warnings when Anthropic stops trying to start a runner for a session, and when `--exec-path` names a file that can't be run
- Self-hosted runner: Fixed sessions with `--push-outcome-on-release` losing their commits after a slow push
- Self-hosted runner: Fixed runners exiting on output that they can't handle, and taking sessions with no usable temporary folder; those with a work order now keep trying to register
- Self-hosted runner: Changed resumed sessions on a kept disk with `--push-outcome-on-release`: old copies of files can undo a teammate's work when you commit. Use a new disk for each session
- Self-hosted runner: Changed (breaking) what Claude Code passes to git. If you put your own `git` script in git's place and it blocks what it doesn't know, sessions and plugin installs can fail
- Self-hosted runner: Changed (breaking) who can edit a runner's `--base-dir` on macOS and Linux: other sandboxed sessions must start in it, or allow it in user or managed settings
- Self-hosted runner: Changed (breaking) runners with `--hooks-dir`: the runner or a session can now fail to start if that folder hangs or errors for 60 seconds
- Self-hosted runner: Changed (breaking, in 2.1.283) a wrapper's `--system-prompt` or `--append-system-prompt` text to add to the server's prompt. To replace it, use the flag's `-file` form
- Self-hosted runner: Changed (breaking, since 2.1.283) Anthropic-managed git behind a proxy that inspects TLS: set `GIT_SSL_CAINFO` to its CA file, since `GIT_SSL_NO_VERIFY` may no longer be enough
- Self-hosted runner: Changed `--push-outcome-on-release`: a slow push can hold its session for up to 15 minutes. Give a runner at least 110 seconds to stop
- Self-hosted runner: Changed on-demand runners: they keep trying to register, and `/healthz` doesn't answer meanwhile. Give a liveness probe two minutes or more
- Self-hosted runner: Changed background hooks in the host's `settings.json` to run even if a project lists the same hook; list it in one place, or it can run twice
- Self-hosted runner: Changed log lines that your alerts may match: look for `account workload drained` when a runner exits, and for `RefreshToken call:` and `IssueSessionToken call:`
- [VSCode] Added tools that let Claude see your recent terminal commands with their output, and list your open tabs; permission rules can make each ask, or turn it off
- [VSCode] Fixed pressing Enter twice, after typing a message under a permission prompt, approving the request
- [VSCode] Fixed the session list starting your MCP servers and running your session hooks each time a window opens
- [VSCode] Fixed the window freezing when Claude reads part of a very large file
- [VSCode] Fixed `/model` typed in the Claude panel not saving the model for new chats
- [VSCode] Fixed the model picker on Bedrock, Vertex and Foundry leaving you on a model that your account can't use
- [VSCode] Fixed a chat taking the keyboard from the file or chat you type in when its permission prompt closes by itself
- [VSCode] Fixed sign-in to your company's organization being refused while you're signed in to another one, and an MCP server's "Reopen sign-in page" leading to a dead page
- [VSCode] Improved CPU use while Claude replies, and how fast long, compacted sessions open
- [VSCode] Improved permission prompts and questions in a short chat panel: No and Submit are less often out of view
- [Claude Code on the web] Added a message box to a running subagent's panel in most new cloud and Remote Control sessions (Remote Control needs Claude Code v2.1.339 or later)
- [Claude Code on the web] Added a "Retry on any runner" option for admins when a queued session in a self-hosted environment is being kept off runners that already failed it
- [Claude Code on the web] Fixed Add repository in a cloud session showing nothing in the side panel while Claude is working; the repository you pick now appears there right away
- [Claude Code on the web] Improved /autocompact: the size you set is now saved for most of your later cloud sessions on the same model (in a terminal or VS Code, this needs v2.1.340 or later)
- [Claude Code on the web] Improved one-time, Run now and API-triggered scheduled task runs: most that hit a temporary problem while starting are now retried instead of failing
- [Claude Code on the web] Improved the card shown when Claude can't access a repository you want in a cloud session: it can now name it, and "See how to fix" opens a check of your GitHub access
- [Claude Code on the web] Improved the message when repositories or branches can't load because your GitHub email is unverified: it now links to GitHub's email settings
- [Remote Control] Added the Fast mode switch to the model menu at claude.ai/code, shown in sessions where fast mode is available (requires Claude Code v2.1.340 or later)
- [Claude Tag] Changed Claude Tag in Slack from beta to generally available on Team and Enterprise plans

## 2.1.341

- Added `customHeadersHelper`, a setting for a command that adds HTTP headers to model requests, for gateways that need a short-lived token
- Fixed sessions starting in auto mode when `"defaultMode": "default"` is at the top level of your managed or user settings; they now start in manual mode
- Fixed plugins and skills from your claude.ai account not syncing when `DISABLE_TELEMETRY` or `DO_NOT_TRACK` is set, or when your editor's telemetry is off in VS Code
- Fixed remote MCP servers asking you to sign in again after several sessions used them at once, and your answer to a server's question sometimes being lost
- Fixed images sometimes being dropped from the conversation
- Fixed compaction failing in conversations with many large images, and some turns that read many large files ending with "Autocompact is thrashing"
- Fixed scheduled tasks sometimes running in several sessions at once, or not running in a background session that was restarted
- Fixed background sessions sometimes repeating their first prompt or a tool call after a restart
- Fixed background sessions on macOS losing their sign-in and network access after you log out of your Mac; they now restart the next time you open `claude agents`
- Fixed auto mode denying some actions on models such as Sonnet 5.5 and Haiku 5.5; its notice about billed safety checks now waits for your answer
- Fixed "Always allow" rules being asked for again after you accept a plan in the desktop app or an IDE
- Fixed resumed sessions sometimes missing earlier messages in `claude -p`, and refusing edits to files that hadn't changed
- Fixed `claude -p` printing a blank line, instead of the error, when a built-in command such as `/compact` fails
- Fixed `/model` and `/fast` sometimes saying that fast mode is on when it isn't
- Fixed memory growing by a gigabyte or more when Claude edits large files many times in one turn, in the desktop app, VS Code and `claude -p`
- Fixed Claude working outside its worktree after you rewind or edit a message in the desktop app
- Fixed Claude's `pkill` commands on macOS sometimes ending other sessions in the desktop app
- Fixed `claude doctor`, `claude update`, `/status` and plugin installs hanging for up to 10 minutes when npm or git doesn't respond
- Fixed freezes when you expand a very large diff, import another agent's settings with thousands of MCP servers, or change thousands of files that a `FileChanged` hook watches
- Fixed finished subagents not getting your messages after you move a session to the background
- Fixed the agents view forgetting your `/model`, `/effort` and `/fast` choices for new sessions after an update
- Fixed failed Xcode, Swift and Android Gradle test runs not being marked as failed when their output was piped through another command
- Fixed Claude Code sometimes undoing another program's edit to `settings.json`, and deleting mistyped permission rules before it could warn you about them
- Fixed MDM and `managed-settings.json` rules, except `cleanupPeriodDays`, being ignored when server settings hold nothing valid; they can now stop startup (`sandbox.failIfUnavailable`)
- Fixed settings in a macOS managed preferences profile being ignored when they're under a `Settings` key; a `cleanupPeriodDays` there now deletes older conversations
- Fixed Vertex requests being refused since 2.1.340 when your credential file names your own token service; if they still are, set `CLAUDE_CODE_GOOGLE_CREDENTIAL_HOSTS` to its host in the environment
- Fixed Bedrock requests failing in the desktop app on networks that need a proxy, when your AWS profile assumes a role
- Fixed `claude --teleport` not accepting session links, and `/teleport` asking you to sign in again when it didn't need to
- Fixed `/code-review` not following a repository's REVIEW.md in cloud sessions
- Fixed cloud sessions sometimes leaving a message unanswered, ignoring Stop, or bringing back a message that a rewind had removed
- Fixed Claude in Chrome switching to another session's browser, and saying that no browser is connected when the connection had stopped answering
- Fixed the terminal being left unusable when `claude attach` is killed, and the keyboard staying stuck after another program exits; pressing Enter now brings it back
- Fixed words like "down" or "escape" acting as keys in menus and questions when you type quickly or dictate
- Fixed fullscreen mode sometimes not copying the text you selected, and not following new output after you scroll to the bottom
- Fixed missing items in very long lists, tables inside lists showing as plain text, and Hindi, Bengali and similar text being cut at the right edge of the window
- Remote Control: Fixed the connection ending after one refused request, and Claude starting again by itself after you press Stop all tasks
- Remote Control: Fixed session titles changing after a reconnect, and new names not reaching VS Code or the Claude apps
- Remote Control: Fixed phones and the web not telling you when a safeguard switched the conversation to another model
- Windows: Fixed commands that Claude runs continuing after you quit the app, and background commands after you rewind
- Windows: Fixed folders that you trusted in VS Code being asked about again in a terminal, and the other way round
- Improved compaction speed: `/compact`, auto-compact and `/rewind` now write the summary directly, without a draft first
- Improved how quickly plugins load when you have many, especially on Windows
- Improved the agents view: while it's open, agents that have finished usually stay ready for up to 4 hours instead of one
- Improved plan approval: if you start typing while "Yes" is selected, your words now go to Claude as feedback
- Improved Linux and WSL: Claude Code now says why when the sandbox can't start
- Improved cloud sessions: Claude can now tell when your network settings blocked a site, so it's less likely to try other sites
- Improved managed settings: turning auto mode off for your organization now also applies to running sessions, soon after they next enter auto mode
- Changed sandboxed commands to no longer read saved SSH, cloud and similar logins by default; allow one with `sandbox.filesystem.allowRead`, or all with `sandbox.credentials.preset` set to `"none"`
- Changed for Claude Desktop admins: hiding saved logins is paused in Desktop, except with telemetry off, or on third-party providers where Claude Code's own settings turn on the sandbox
- Changed for Claude Desktop admins: to keep access, set `sandbox.credentials.preset` to `"none"` in managed settings; without `parentSettingsBehavior: "merge"`, any setting there turns the sandbox off
- Changed demo mode (`IS_DEMO`) and background sessions to ask for folder trust; to skip it, set `projects["<path>"].hasTrustDialogAccepted` to `true` in `~/.claude.json` (use `/` in Windows paths)
- Changed Claude to ask before it uses a worktree of another repository, such as a submodule, that you haven't trusted
- Changed `claude -p` to stop before continuing another account's or API key's session (rolling out). `--allow-account-switch` or `CLAUDE_CODE_DISABLE_ACCOUNT_DIALOG=1` lets it continue
- Changed auto mode to tell Claude to stop only the programs it started, unless you ask it to stop another
- Changed claude.ai connectors that your organization limits: tools without a setting of their own now ask before every use
- Changed how MCP sign-in picks its local port: if your provider accepts only one port, set it with `--callback-port`
- Changed the "You should know" plugin to show notes less often
- Changed key hints in dialogs to lower case, such as `enter to confirm`; update any scripts that look for the old text
- Gateway: Changed the gateway to start with a warning, instead of not starting, when a `desktop` setting is one that Claude Desktop has removed
- Windows: Changed Bash to refuse most commands whose backslashes a `PreToolUse` hook doubled. Remove such a hook: since 2.1.340 it isn't needed, and it can make `rm` delete the wrong files
- Windows: Changed Bash commands to ask before they write, move or delete shortcuts (`.lnk`) and system files
- Self-hosted runner: Added `--health-host 127.0.0.1`, a `/readyz` page on the orchestrator, and metrics for refused model requests and for how sessions are released
- Self-hosted runner: Added startup warnings for hooks that can't run and host config that can't be read
- Self-hosted runner: Fixed sessions failing to start when Anthropic's API asked the runner to wait, when their tool lists were very long, and after some failed or leftover git fetches
- Self-hosted runner: Fixed all sessions ending when the runner ran out of open files, and sessions left running after the runner had an internal error
- Self-hosted runner: Fixed sessions' worktrees being deleted when the server or a proxy refused the session, and sessions picking up another conversation
- Self-hosted runner: Fixed the runner not exiting while a program that a post-session hook started still runs, and ignoring time limits and shutdowns when a hook prints without end
- Self-hosted runner: Changed the git commands that start a session; a `git` wrapper must allow new ones, such as `symbolic-ref`, `for-each-ref`, `version` and fetches into `refs/worktree/`
- Self-hosted runner: Changed how sessions with very long tool lists start: a wrapper script must pass on `--session-args-file`, `--sdk-url` and `CLAUDE_CONFIG_DIR`, and start this version or newer
- [VSCode] Fixed text in the message box being lost when a session reopens after a window reload, or when the Claude tab moves to another window
- [VSCode] Fixed chats and session history going missing when the open folder is the top of a Windows network share
- [VSCode] Fixed chats not starting on Amazon Bedrock when the AWS sign-in takes longer than a minute; its link and code now show while you wait
- [VSCode] Fixed pasted text over 50,000 characters being refused: up to about 150 KB is now attached
- [VSCode] Fixed "Something went wrong" errors when another extension or a page translator changes the chat's text
- [VSCode] Fixed new sessions starting at Extra high effort after you moved the effort slider up to Max
- [VSCode] Fixed `@terminal` mentions sending another terminal's output, or none
- [VSCode] Fixed links that open Claude Code cutting off or garbling their prompt
- [VSCode] Fixed Claude in the terminal not knowing which file is open until you click in it
- [VSCode] Fixed Claude continuing to run after you archive an idle chat from Session history
- [VSCode] Improved the speed of long chats, and of session history with many sessions
- [VSCode] Changed permission prompts and questions to leave the keyboard in the message box, so you can keep typing when one appears
- [VSCode] Changed chats to start only in folders that you trust, including your home folder
- [Claude Code on the web] Added automatic resuming of subagents after a cloud session restarts; you can still answer their permission prompts
- [Claude Code on the web] Fixed recurring scheduled tasks sometimes being skipped when their session couldn't start, and showing as finished while subagents were still working
- [Claude Code on the web] Fixed the working indicator and Stop button disappearing after you set a goal with `/goal`
- [Claude Code on the web] Improved the error when a session can't start in a self-hosted environment: it can now say that the repository couldn't be prepared or the branch or tag couldn't be found
- [Remote Control] Added "Compare against" to a session's Changes pane at claude.ai/code, to compare its pushed commits with another GitHub branch
- [Remote Control] Improved choosing where a new session starts at claude.ai/code: you now pick a computer first, then one of its folders
- [Claude Tag] Added a read-only level for github.com repositories in admin settings, so Claude can read a repository from Slack but can't push or comment
- [Code Review] Fixed placeholder names in angle brackets, such as an ID in a URL path, sometimes missing from review comments on GitHub

## 2.1.340

- Added `lockedEffortLevel` to managed settings, so admins can lock the effort level for their organization
- Added Google sign-in in `/login` for organizations that use Vertex AI and are managed in Anthropic's Enterprise Admin Console; it's used instead of your own gcloud credentials
- Added warnings when a plugin that your organization set up can't be installed, and when `claude -p` can't save its transcript
- Gateway: Added `managed.require_loaded_settings`, which refuses requests from people whose Claude Code hasn't loaded your organization's settings
- Gateway: Added sign-ins, and each request's IP address and user agent, to the audit events
- Gateway: Added startup warnings for four settings that Claude Desktop stops accepting on December 17, 2026, such as `chatTabEnabled`
- Fixed Claude Code crashing in Intel (x64) Linux containers on Macs with Apple silicon
- Fixed messages sometimes missing from a resumed conversation after Claude Code was killed in the middle of a response
- Fixed Claude Code hanging when git doesn't respond, such as when you quit, resume a session or use a worktree
- Fixed pasted text being lost when you paste twice in quick succession, and some garbled non-English characters
- Fixed a message you type at startup being taken as your answer to the question about Remote Control
- Fixed computer use not being available after you sign in until you restart Claude Code
- Fixed Code Mode sometimes closing questions and permission prompts before you could answer, and holding back your messages while a background agent was busy
- Fixed Code Mode stopping when it took over 20 seconds to read or edit a file; it now waits up to 5 minutes
- Fixed long waits with nothing on screen after an API error when telemetry is turned off
- Fixed auto mode refusing many actions that one of your hooks had changed
- Fixed MCP tools staying unavailable after a slow reply from a remote server, calls hanging after a bad reply, and results with many images being cut short
- Fixed HTTP hooks at `localhost` being refused on some computers, and SessionStart hooks' output not reaching Claude after you edit an earlier message in the desktop app
- Fixed artifacts that couldn't be published after `/clear`, a rewind or a fork, couldn't be opened after switching accounts, or were wrongly reported as missing
- Fixed `pkill` and `kill` commands that Claude runs sometimes crashing the desktop app or ending their own session
- Fixed Claude being told, in side chats and forks in the desktop app, that running background commands had stopped
- Fixed `/goal clear` doing nothing in the desktop app while Claude is working
- Fixed a `grep` or `diff` that was killed being reported as "No matches found" or "Files differ"
- Fixed pressing Esc in a cloud session sometimes stopping background agents too
- Fixed messages to a running subagent being refused in organizations that turn on the security-guidance plugin
- Fixed some plugins being turned off by an update (regression in 2.1.339)
- Fixed `claude respawn --all` repeating shell commands that had already run, and leaving finished background sessions on the old version after an update
- Fixed Ctrl+C and Ctrl+D doing nothing at some prompts, such as the ones about Chrome and Remote Control
- Fixed a mistyped `maxEffortLevel` or `forceLoginMethod` in managed settings being ignored without a warning
- Fixed `/logout` not being available on Bedrock, Vertex and Foundry in organizations managed in Anthropic's Enterprise Admin Console
- Fixed Claude Code crashing when `~/.claude.json` contains an invalid value
- Fixed Claude Code not starting when `NODE_OPTIONS` has `--inspect` in it
- Fixed workflows sometimes stopping with a "bad file descriptor" error
- Fixed a freeze when a long file or notebook cell is shown in a very narrow window
- Fixed descriptions of running commands not showing in Hindi, Thai and some other languages
- Remote Control: Fixed messages being lost when Claude Code closed or restarted before Claude had read them
- Windows: Fixed tools of local Python MCP servers hanging when they start another program, such as Git
- Windows: Fixed commands that hang or keep running after you stop them, on an unreachable network drive or over SSH
- Improved the speed of diffs for small edits in very large files
- Improved cloud scheduled tasks: if nobody answers when Claude asks to open a web page, it now searches for the page instead
- Windows: Improved memory use, by about a quarter for each session, and how quickly hooks start on Bedrock, Vertex and Foundry
- Changed accept edits mode to ask before every `mv`; headless, background and scheduled runs in that mode now need an allow rule such as `Bash(mv *)`
- Changed auto mode to block browser and simulator actions from MCP servers, such as Playwright clicks, when its safety check flags them, even if a rule allows them
- Changed computer use on macOS 15 or later to work in the background, so you can keep using your Mac; to go back, change "How Claude uses the apps you allow" in `/config`
- Changed Claude Code to usually stop when a Team or Enterprise login expires, instead of continuing on a saved Console sign-in
- Changed Remote Control to stop when the computer signs in to a different account, and in the desktop app to start without earlier messages that belong to another account
- Changed plugins from third-party marketplaces: most edits to a plugin's marketplace listing now reach you only with a new version or a reinstall
- Changed plugin downloads to fail when git can't apply an address rewrite (`insteadOf`) from your git template
- Changed skills, commands, and agents from a project or plugin to not load if the frontmatter at the top of their file is over 64 KB; `/status` names the file
- Changed Esc to also cancel a workflow that you asked to resume while Claude was working
- Changed the "You should know" plugin to ask why you dismissed a note only about one time in five
- Windows: Changed how Bash commands treat backslashes, to match Git Bash; check skills and instructions for commands with two backslashes in a row
- Self-hosted runner: Changed (breaking) sessions to use the cloud provider and sign-in command in `managed-settings.json`, on your cloud bill; before you update, delete any there that you don't want
- Self-hosted runner: Changed the orchestrator to delete the files it wrote to `--debug-dir` when it exits
- [VSCode] Fixed typed text being lost and clicks being ignored in the chat panel, and keyboard shortcuts acting on the open file after you answer a prompt
- [VSCode] Fixed the session list showing deleted sessions, and sometimes failing to load Web sessions
- [VSCode] Fixed suggested tasks starting in your default mode instead of the one their session uses
- [VSCode] Improved memory use, mostly in long sessions, and fixed a short freeze when a very long session opens
- [VSCode] Improved how quickly Claude Code first starts after you install the extension, on macOS 14 or later
- [VSCode] Improved the start screen in the new look: recent sessions now show which one needs your input
- [Claude Code on the web] Added live output for more commands in some cloud sessions, so you can follow them while they run
- [Claude Code on the web] Fixed Claude sometimes starting again just after you press Stop in a cloud session
- [Claude Code on the web] Fixed scheduled tasks for draft pull requests often not running, and one-time tasks missing from the Scheduled tasks page while they run
- [Claude Code on the web] Fixed the full output of long commands, and files in sessions without a repository, often not opening
- [Claude Code on the web] Fixed `/output-style` being refused in cloud and Remote Control sessions
- [Claude Code on the web] Improved files you have open: they now usually update while Claude edits them, not only when it finishes
- [Claude Code on the web] Improved cloud sessions to accept more images in one message
- [Claude Code on the web] Improved scheduled tasks that can't run because GitHub isn't connected: their page now usually says so
- [Claude Code on the web] Changed archiving an idle cloud session to usually skip the confirmation when background tasks are running; archiving can stop them
- [Remote Control] Fixed sessions seeming stuck while they wait for an answer that you can only give on your computer; they now say so (requires Claude Code v2.1.326 or later)
- [Remote Control] Fixed Open in Terminal and `/teleport` sometimes giving you a command that opens an empty session
- [Remote Control] Fixed claude.ai/code showing a cost of $0.00 for terminal sessions, and hiding unchanged lines with no way to show them
- [Claude Tag] Added a record in the Compliance API, on Enterprise plans and with Slack IDs, when Claude is first added to or used in a Slack channel
- [Claude Tag] Fixed an environment's setup script running again for most new Slack threads, so Claude can often start sooner
- [Claude Tag] Fixed Claude sometimes being unable to use a channel's GitHub repositories when the environment has limited network access

## 2.1.339

- Added Haiku 5.5 to `/model` on Bedrock, Vertex and Foundry
- Added a prompt in the terminal before a conversation continues on a different account or organization than it started on, with options to exit, change login or continue in a copy
- Added a "don't ask again" choice to the "This session belongs to another account" dialog, and `CLAUDE_CODE_DISABLE_ACCOUNT_DIALOG=1` to turn the dialog off (anthropics/claude-code#113656)
- Added Remote Control, `/background` and `/fork` to Code Mode
- Added View live output to running commands in Remote Control sessions
- Added a warning that auto mode's built-in safety check is ending, in sessions that connect to Anthropic directly or through a gateway and don't get the server-side check that replaces it
- Added a warning about what will change for hooks that edit tool input after auto mode's built-in safety check ends, for sessions that connect to Anthropic directly or through a gateway
- Mods: Added messages, tools and a `from` option to `$.model.complete` and `$.model.stream`; `from` continues a conversation from its cached prefix
- Self-hosted runner: Added a startup warning when the host config can't be copied; fix the cause before you next update
- Fixed worktrees being removed although work had just been saved in them, a workflow was running in them, or the session was launched in them
- Fixed Edit rewriting every line ending in files that mix CRLF and LF
- Fixed a partly shown reply disappearing when the connection drops and Claude can't finish it
- Fixed the first message after a pause, or after resuming a session, occasionally being sent twice and counted twice toward usage
- Fixed `/btw` after a break making your next message pay for the whole conversation again; it now follows `promptCacheTtl`, not `subagentPromptCacheTtl`
- Fixed recurring scheduled tasks skipping a run after a resume or restart, and firing extra times on `*/11` and `*/55` minute schedules
- Fixed conversations not being saved on encrypted Linux home folders when the project path is long
- Fixed text that you paste, dictate or type in Japanese, Chinese or Korean at a permission prompt being lost: it now goes to your message
- Fixed Ctrl+C and Ctrl+D doing nothing at permission prompts, in MCP server forms and in `claude setup-token`: pressed twice, they now cancel or exit
- Fixed more menus, lists and forms ignoring keys and clicks just after they open, and background sessions on Windows doing the same
- Fixed a multi-line paste being sent line by line when a slow connection interrupts it
- Fixed Page Up skipping messages in a fullscreen session reopened after a compaction
- Fixed the mouse wheel scrolling lists and panels that the pointer isn't over in fullscreen
- Fixed a middle click pasting twice in fullscreen in the VS Code and JetBrains terminals on Linux
- Fixed Ctrl+B not moving a command to the background when pressed in the command's first seconds
- Fixed usage limit warnings that came too early on phones, and that never came in the terminal for Team and Enterprise members whose usage credits won't cover them
- Fixed numeric environment variables dropping a unit: `64k` now means 64000, and durations like `60s` are ignored instead of read as 60
- Fixed `~` not being expanded in some flags written with `=`, such as `--settings=~/settings.json` and `--debug-file=~/debug.log`
- Fixed `/add-dir`, `/cd` and `/export` not accepting a quoted or dragged-in path
- Fixed `CLAUDE.md` imports of Markdown files not loading when a comma or period follows, and `@agent-name` mentions being ignored when a period follows
- Fixed the external editor not opening on macOS and Linux when `$EDITOR` or `$VISUAL` contains quotes
- Fixed MCP prompt commands splitting quoted arguments, and Claude not seeing images in failed MCP tool results
- Fixed artifact updates being refused when Claude sent edits to the page together with its other files
- Fixed `/code-review` showing "Invalid tool parameters" instead of accepting its findings when one had a label that was too long
- Fixed Stop hooks receiving an earlier turn's reply in `last_assistant_message` when a turn ended with no text
- Fixed Claude not being told when a message it sent to another session on the same computer was lost because that session ended before reading it
- Fixed the desktop app's automatic "continue" after a restart, sleep or a usage limit showing as your own message on phones and claude.ai with Remote Control on
- Fixed Claude starting a reply by itself after you press Stop all tasks in a cloud session
- Remote Control: Fixed Changes and Create PR using the default branch instead of the branch the session's worktree was made from
- Remote Control: Fixed answers picked on a question card being lost when you typed the last answer as a message
- Remote Control: Fixed the goal set with `/goal` not showing when you follow a session on claude.ai/code
- Windows: Fixed `.claude.json` being replaced with default settings when it was online-only in a cloud drive and could not be read
- Windows: Fixed worktrees being refused in VS Code; they now use the main checkout's trust, auto memory and MCP servers, so servers you added in a worktree must be added again
- Fixed `claude --bg` crashing on Windows when stdin is a named pipe that nothing has connected to; `-p` now warns there, and stream-json input exits with an error
- Self-hosted runner: Fixed running sessions ending when tokens couldn't be renewed for a few minutes, and sessions failing to start on SHA-256 git repositories
- Reverted the 2.1.337 fix for repeated refused requests in cloud sessions at a usage limit, because it could make Claude start again after you pressed Stop
- Improved subagent launches: Claude is now less likely to pick a costlier model than your session's without being asked
- Improved memory use, especially in folders with very many files, such as a home folder
- Improved Claude's multiple-choice questions: type on any option to answer in your own words, and Esc moves what you typed to the prompt
- Improved switching to auto mode during a reply when connected to Anthropic directly: fewer of its remaining edits and commands ask for approval
- Improved recovery on Vertex and Foundry when a server error cuts off a response: `claude -p` and subagents now wait between retries and retry up to the retry limit
- Changed the binaries for every platform to be compiled ahead of time; they ignore `BUN_INSPECT` and most `BUN_OPTIONS` flags, and on Linux and macOS need a stack limit of at least 540 KB
- Linux: Changed what Claude Code needs to start: it may fail to start with `vm.overcommit_memory=2`, at some `ulimit -d` values under 7 GB, or as x64 under Rosetta with its cache on
- Changed permission prompts and questions to wait while you have an unsent message: send, clear or stash it (Ctrl+S) to answer
- Changed Remote Control to ask in the terminal before it turns on by default; admins can still turn it on with `remoteControlAtStartup` in MDM or `managed-settings.json`
- Changed how `disableRemoteControl` is read: to get Remote Control back where it's now off, remove `disableRemoteControl: true` from your settings files
- Changed auto mode to ask you in more cases, instead of refusing, when its safety check can't run: about actions, and about new hosts that sandboxed commands try to reach
- Changed edits to a plugin loaded from a local marketplace folder to ask first in default and accept edits modes
- Changed `/plugin install <name>@<marketplace>` to install at user scope right away when you type it, instead of opening the details screen
- Changed open sessions to load newly installed plugins on their own, instead of asking or waiting for `/reload-plugins`
- Changed resuming a Code Mode session where Code Mode is off: it usually moves to the ordinary tools for good instead of being refused
- Changed how HTTP hooks are sent behind a company proxy with the Bash sandbox on; list each hook's host in `sandbox.network.allowedDomains`
- Changed the question about your organization's managed settings at startup to open on "No, exit Claude Code"
- macOS: Changed computer use to require macOS 14 or later, and to refuse apps on the Claude desktop app's denied apps list
- Windows: Changed Claude Code's temp paths to long names where `%TEMP%` has a short (8.3) name; hooks and permission rules that name the short path should name the long one too
- Mods: Changed a mod's own code to run without a JIT, so heavy computation takes longer
- Self-hosted runner: Changed (breaking) `--trust-workspace false`: before you update, put the allow rules, folders (full paths), sandbox hosts and model that sessions need in the host's `settings.json`
- Self-hosted runner: Changed (breaking) how config mounted read-only from a Kubernetes ConfigMap or Secret is read: review its settings, rules, hooks and `env` before you update
- Self-hosted runner: Changed Kubernetes-mounted config: hook scripts need `defaultMode: 0755`, and a step that links or copies the config into sessions should add only the files that are absent
- Self-hosted runner: Changed how HTTP hooks are sent with `--proxy-authorization-*` and the Bash sandbox on; list each hook's host in `sandbox.network.allowedDomains`
- Self-hosted runner: Changed which variables a wrapper script must pass on: a fixed list now needs `SESSION_INGRESS_URL`, `CLAUDE_RUNNER_API_BASE_URL` and `CLAUDE_CODE_RUNNER_FORWARDER_ORIGIN`
- Removed auto mode's one-time question before its first read outside the working directories; `permissions.blockReadsOutsideWorkingDirectories` still blocks such reads
- Removed option previews and the "Chat about this" row from Claude's questions in the terminal
- [VSCode] Changed new installs to start in the panel's new look; to go back, turn off `claudeCode.newLook` in the settings
- [VSCode] Added suggested tasks in the new look: Claude can suggest a follow-up, and one click starts it in a new session
- [VSCode] Added Find to the chat in the new look, with Ctrl+F (Cmd+F on macOS)
- [VSCode] Added a way for Claude to rename its session in the new look, when you ask or when the topic has clearly changed
- [VSCode] Added forms to the new look for answering MCP servers that ask for your input
- [VSCode] Added commands to the new look that switch to the next or previous session, and go to your next or previous prompt
- [VSCode] Fixed most cases of Claude's edit missing from an open file, or lost at the next save, when you type in the file while Claude asks to edit it
- [VSCode] Fixed both sides of a merge conflict being lost from the file when Claude reads it while VS Code's merge editor is open
- [VSCode] Fixed losing queued messages when the window reloads (they come back unsent), answers you'd begun when you switch sessions, and Claude's unfinished reply when you close its tab
- [VSCode] Fixed queued messages being lost when Claude Code stops unexpectedly, and messages staying unsent after you trust a folder
- [VSCode] Fixed a message being lost when you stopped it while a `UserPromptSubmit` hook was running
- [VSCode] Fixed chat tabs not coming back when the window reloads after a lost remote connection or a crash: a notification now offers to reopen them
- [VSCode] Fixed most cases of Claude Code not starting when another extension uses the same command names
- [VSCode] Fixed open chats failing after an update removed the version that the window was running
- [VSCode] Fixed an error in one permission prompt or dialog making the whole chat panel unusable until a reload
- [VSCode] Fixed typed text being lost or landing in the editor after picking a model or mode, closing the session history or opening Claude's side bar in a new window
- [VSCode] Fixed most cases of Claude's proposed edit taking the keyboard from the file you're typing in
- [VSCode] Fixed permission prompts ignoring clicks in their first half second, and losing words typed on them when you chose Yes or pressed Esc
- [VSCode] Fixed a permission request showing beside another session's diff or plan
- [VSCode] Fixed proposed diffs: accepting one change also marked others with the same text as accepted, and, in the new look, closing the tab declined the edit
- [VSCode] Fixed replies in remote windows (SSH, WSL, dev containers) appearing only once complete; they now show as Claude writes
- [VSCode] Fixed `localhost` links in remote windows opening the port of your own computer instead of the forwarded one
- [VSCode] Fixed sessions missing from the session list: those that Claude moved into a worktree, and those that only got messages from other sessions
- [VSCode] Fixed Rewind listing only the latest prompts in long sessions, and Fork and Rewind dropping a prompt's images and files
- [VSCode] Fixed cloud sessions having no Cancel button while they load, and not showing a question that waits for your answer when you open them
- [VSCode] Fixed Remote Control ending when the window reloads, and finished replies showing as still working for a few seconds while it's on
- [VSCode] Fixed file links in replies opening the same-named file of another workspace folder, or saying a file was moved or deleted when it's in an agent's worktree
- [VSCode] Fixed background agents that keep running after `/clear` filling the new chat with their steps and missing from the agent map
- [VSCode] Fixed spreadsheet cells pasting as a picture, attached `.jsonl`, `.tf` and other text files being refused, and attached CSV files from Excel on Windows losing accented letters
- [VSCode] Fixed the @ file menu missing files in other workspace folders, and missing files and folders when ripgrep is not installed
- [VSCode] Fixed voice dictation stopping right after a slow press of the microphone, and losing your words if you stopped while Claude Code was starting
- [VSCode] Fixed dictation tools and Shift+Insert inserting nothing into Claude Code in the integrated terminal on Windows
- [VSCode] Fixed Shift+Tab sticking when Bypass permissions can't be switched on, and allow rules that auto mode turns off missing from the Permission rules dialog
- [VSCode] Fixed long formulas and matrices in replies showing as typed code, and numbered lists showing other numbers than Claude wrote
- [VSCode] Improved the @ file list in the new look: it now lists files outside the workspace for paths such as `@~/` and `@../`, and finds names with spaces
- [VSCode] Improved the session list in the new look: search also finds text in messages, and the menus have Delete for sessions and Archive Sessions for groups
- [VSCode] Improved startup: the message box of a new or reopened session appears sooner while other extensions are starting
- [VSCode] Improved speed when Claude edits a file and then runs a command: the command often no longer waits for the editor to look for problems
- [VSCode] Changed rewinding a session in the new look to continue in the same tab, with the later messages in an archived copy
- [VSCode] Changed the Up key in the new look to keep your draft instead of replacing it with an earlier prompt
- [VSCode] Changed the shortcut that focuses Claude to work from the terminal too. On Windows, programs in the terminal no longer receive Alt+Y
- [VSCode] Changed `/effort` without a level to open the model picker, which has the Effort slider
- [Claude Code on the web] Added Copy session ID to the session menu for cloud and Remote Control sessions
- [Claude Code on the web] Fixed some cloud sessions failing to start on repositories that use Git's SHA-256 object format
- [Claude Code on the web] Fixed some cloud sessions failing to reopen when the branch they started from had been deleted; they now start on the session's own branch if it was pushed
- [Claude Code on the web] Fixed some scheduled task runs triggered by a new pull request failing to start when the pull request couldn't yet be fetched from GitHub; the fetch is now retried
- [Claude Code on the web] Fixed the scheduled task form offering Add cloud environment in organizations that hide Anthropic-hosted environments, where saving the new environment failed
- [Claude Code on the web] Fixed Claude being unable to add a repository named .github to most running cloud sessions
- [Claude Code on the web] Improved the error when a cloud session can't clone a GitHub repository: it can now name single sign-on, an IP allow list or a missing GitHub connection as the cause
- [Remote Control] Added a folder picker for new sessions at claude.ai/code, to start in a subfolder of the one `claude remote-control` runs in (requires Claude Code v2.1.334 or later)
- [Claude Tag] Fixed members with the Claude Tag Admin permission getting "Couldn't load scheduled work" on the Activity page; they can now see, pause, resume and delete channels' scheduled tasks

## 2.1.337

- Added `overflowY="scroll"` for a mod's pane, unbound chords in `ui.key`, a spinner for a running `Progress`, and clickable file paths in a mod's Markdown
- Added `/plugin install <git address>` in the terminal: type or paste a `git@`, `https://` or `owner/repo` address to install a plugin and use it right away
- Added picture cards for mods: in the terminal, a `Button` can hold `Box` and `Image` elements as one control
- Added `built_in` to the MCP server details that hooks receive: Claude Desktop sets it on its own servers, some of which run commands or control the computer
- Added "Run in background" for a running skill in Desktop, cloud and Remote Control sessions, except on third-party providers; `background: false` in its frontmatter keeps it in the conversation
- Fixed more cases of Claude and artifact publish prompts calling an artifact private when other people can open it
- Fixed Claude losing the git branch and status after a compaction in folders where `git status` is slow
- Fixed multi-line commands copied from Claude's replies with their left margin not running correctly when pasted in shell mode
- Fixed a long pasted `!` command running twice after pasting it again to expand it
- Fixed a freeze when a long diff with tabs or thousands of small hunks was shown with syntax highlighting off
- Fixed background sessions being restarted with "Session not responding" when they were only slow to start
- Fixed worktree sessions and subagents refusing commands that name a path or branch such as `tests/eval` or `x/source`
- Fixed `/loop` and other session-only scheduled tasks running twice after forking a session that is still open
- Self-hosted runner: Fixed a resumed session getting no branch when git refuses its pushed branch under `--push-outcome-on-release`, unless the local branch has unpushed commits
- Fixed empty Remote Control sessions staying in the session list after Claude Code was killed before the first prompt
- Fixed session names splitting Persian, Urdu or Hindi words and joined emoji at a zero-width joiner or non-joiner
- Fixed cloud and self-hosted sessions telling Claude a workflow was lost after a restart, when it could be resumed without rerunning its finished agents
- Fixed an in-process teammate's spinner showing the lead's effort, and its compaction between turns running at the lead's effort, when the teammate has its own level
- Fixed `/diff` showing "No diff content" instead of file changes when git's `color.ui` or `color.diff` is `always`
- Fixed voice dictation staying on while the external editor (Ctrl+G) was open or Claude Code was suspended (Ctrl+Z)
- Fixed launches stopping when `--allowedTools` or `--tools` held an old tool name or a bare `*`, and the resume command printed at exit being refused for some lists (regression in 2.1.333)
- Fixed cloud sessions at a usage limit sending a refused request for every new notification
- Fixed background sessions attached from Terminal.app triggering a macOS prompt to control Terminal when they send a notification
- Fixed messages being refused after `/login` to the Amazon Bedrock proxy of an organization managed in Anthropic's Enterprise Admin Console: Claude Code can now restart into the conversation
- Fixed a case of `claude auth login` losing the new sign-in after a slow token renewal
- Fixed computer use on macOS failing to type multi-line text that ends in a newline
- Fixed `/feedback`, `/bug` and `/share` staying on "Submitting report…" and losing what you typed when the report couldn't be built
- Windows: Fixed long Bash commands being cut short in Git Bash, and improved error notes and `cd` into temp folders, on Bedrock, Vertex, Foundry, gateway sign-ins, and with telemetry off
- Fixed background subagents that had stopped to wait on a Monitor watch not waking in the terminal when the watch ended
- Fixed signing in to an MCP server from VS Code, Claude Desktop or Remote Control deleting a still-working sign-in that another session had stored
- Fixed Claude Code refusing to send emails, messages and calendar invites through MCP tools when they included your email address and a link to the SEC's website
- Fixed Claude not recognizing attached files by name in cloud sessions when the name has non-English letters, such as 報告.txt
- Fixed `/feedback` ignoring clicks on its answers, offering to send a transcript that is too large, and not saying when one you chose was left out
- Fixed read-only helper processes of the IDE extensions and the desktop app showing up as sessions in `/list-agents` and `claude agents` and accepting messages that nobody read
- Fixed commands on Windows sometimes outliving Claude Code when it exits on a heavily loaded machine
- Fixed some menus, dialogs and surveys ignoring keys pressed just after they open
- Fixed messages from before a compaction disappearing in fullscreen mode after returning from the agents view, using `/tui` or resuming a session
- Fixed `/code-review` skipping some REVIEW.md rules: past 150,000 bytes, in folders with brackets or parentheses in their name, and sometimes in every folder of a large repository
- Fixed `/plugin help` closing without leaving its list of commands on screen
- Fixed clicks in fullscreen mode being ignored just after a tab, link, suggestion or agent row appears, or after you press "N more" in a list
- Fixed `/plugin tag` hanging on "Preparing the tag…" after an unexpected error, and drawing parts of its report as Markdown
- Fixed Enable, Disable and Clear authentication in `/mcp` and `/plugin` going wrong when the MCP server had changed since the screen was drawn
- Fixed `/desktop` exiting and losing the conversation when transcript saving is off; it also names the launch flags that Claude Desktop won't use
- Fixed teleporting a Remote Control session opening an empty session instead of saying that there is nothing to copy
- Fixed conversations being lost at exit when `claude` ran in a terminal opened by another Claude Code session
- Fixed read-only side chats in the desktop app's Code tab telling Claude that CLAUDE.md and rules files were no longer present
- Fixed the `/plugin` usage page leaving out a plugin's skills: it now lists them and counts their context cost as the skill listing does
- Fixed skills from MCP servers (beta) disappearing when the server rate-limited a second request for them at startup
- Fixed a background session running a turn again after a restart when the turn had been cancelled before Claude's reply began
- Fixed the Artifact tool's login error behind an LLM gateway telling people to unset the credential their session needs
- Fixed computer use on a Mac selecting all the text instead of pasting, copying or saving when a Korean, Russian or similar keyboard is on
- Fixed Ctrl+R starting a prompt history search behind an open slash-command screen while Claude is working, outside fullscreen mode
- Fixed the "Claude is waiting for your input" notification firing while a background subagent waits on its own command or monitor (anthropics/claude-code#98373)
- Fixed cloud sessions losing the messages since the last compaction when an earlier message ran again after a restart
- Fixed conversations failing on every message when the API rejected the advisor's model; the request now retries without the advisor
- Fixed newly built artifact pages that log timed entries, such as doses or feeds, saving the time the page loaded instead of the time of the entry; pages built earlier still do
- Fixed `--model default` failing on Amazon Bedrock (Mantle) in headless runs when the newest Opus model is not enabled
- Fixed the diff of an edit in cloud and `claude remote-control` sessions showing another file's changes when the file name holds brackets or a star
- Fixed missing terminal titles with `CLAUDE_CODE_DISABLE_NONESSENTIAL_TRAFFIC` set: each takes a model request, and `CLAUDE_CODE_DISABLE_TERMINAL_TITLE` stops them (anthropics/claude-code#106307)
- Fixed Claude Code in a VS Code terminal staying disconnected from the editor after a window reload, and no longer hearing of new editor errors after a reload or `/clear`
- Fixed Ctrl+C twice exiting Claude Code from the thinking mode picker instead of closing the picker
- Fixed auto mode refusing actions in VS Code, the desktop app's Code tab and background agents when its safety check can't run: Claude now asks you to approve most of them
- Fixed missing spend limit warnings, and the missing limit in `/usage`, for people who sign in to the Claude apps gateway of an Enterprise Admin Console organization
- Fixed voice dictation falling back to English when the language setting includes a region, such as "Português (Brasil)" or "Brazilian Portuguese"
- Fixed `/plugin` not telling you when turning off computer use could not be saved
- Fixed removing a marketplace in `/plugin` turning off its plugins when the removal was refused, or uninstalling a plugin that the confirmation didn't list
- Fixed a press, typed text or pick on a mod's button, link, field or list being lost when a hook was still running and the mod redrew
- Fixed clicking a file path in a reply showing "File could not be read" after Claude had changed folder
- Fixed many cases of later messages being blocked because an earlier one in the conversation was flagged
- Fixed a crash when giving up a search in the transcript view (`ctrl+o`) that began deep in a long message
- Fixed transcript search in fullscreen mode sometimes reporting a match without scrolling to it
- Improved memory use of terminal, desktop app and VS Code sessions and of `claude -p`
- Improved auto mode on gateways, cloud providers and self-hosted runners: when its safety check is refused or may be blocked, Claude or the session's error says so and who can fix it
- Improved detection of streamed replies damaged on the way, so fewer tool calls run on incomplete input
- Improved MCP tool calls after compaction on third-party providers or with telemetry or feature flags turned off: Claude now knows which tools it had loaded and can load them again
- Improved the file shown when you click a path: it scrolls to the end, ctrl+x tab lets you scroll and close it by keyboard, and paths in replies are underlined only where it can open
- Improved mod panes: tabs keep their scroll place, tabs that don't fit are counted (`+5 more`), and PgUp and PgDn scroll while a text field has focus
- Improved plugins installed by `claude plugin install` in another terminal or by a SessionStart hook: an open session can now load them without `/reload-plugins`
- Improved key hints in many dialogs: one order and wording, and the first Ctrl+C says what a second one does
- Improved auto mode to read a short reply such as "yes" together with Claude's question in more sessions, including Remote Control and Team and Enterprise cloud sessions
- Improved the spacing and wording of permission prompts: shorter for shell commands and plan mode, with the command set apart
- Improved memory use in long fullscreen sessions where Code Mode scripts make many MCP calls
- Self-hosted runner: Changed a session re-opened with nothing to run to be released at `--release-idle-session-min` if that is sooner; a `ready_idle_sessions` metric counts such sessions
- Changed most warnings, errors and notices in the conversation to start with a ∷ mark, so they are easier to tell apart from Claude's replies
- Changed `claude plugin configure`, `claude plugin install --config` and `/plugin install` to refuse options for a plugin that your organization blocks
- Changed ← and `/background` to refuse a session that uses `CLAUDE_CODE_OAUTH_TOKEN` from your shell when your saved login belongs to another organization
- Changed number shortcuts above the prompt, such as a survey's, to ignore a digit that was pasted or recalled from history; it stays in the prompt as text
- Changed sign-in to an Enterprise Admin Console organization to keep the computer's managed allow rules and default mode, and its status line and MCP server list unless the console has its own
- Changed `claude -p` and SDK runs to end with `is_error: true` and exit 1 when auto mode could not check an action; set `CLAUDE_CODE_DISABLE_UNCHECKED_ACTIONS_ERROR=1` to opt out
- Changed `allowedMcpServers` to no longer block Claude Code's own Artifacts server; `deniedMcpServers` and your organization's Artifacts setting still do
- Changed a click that brings the terminal window to the front to also act on the tab, agent row or suggestion under the pointer, in fullscreen mode
- Changed `←` to open agent view on the first press right after you empty the prompt or move through prompt history, instead of asking for a second press
- Changed self-hosted runners to tell Anthropic's service when their host asks for another model provider, defaults to plan or accept edits mode, or bans auto mode in managed settings
- Changed dialogs to take fewer lines: text fields have no border, and the output style and theme menus are more compact
- [VSCode] Added a View button to the notification for a session that waits behind another one in the same panel
- [VSCode] Fixed the session survey losing a typed note, and thanking you for it, when sending fails
- [VSCode] Fixed many cases of permission cards, the message box, diff icons and dialogs such as MCP servers and Manage plugins ignoring a key or a click
- [VSCode] Fixed ordinary text showing as codes or marked as unusual in command output, diffs and permission cards: colors, `wsl.exe` text, line breaks and, in the new look, tabs and curly quotes
- [VSCode] Fixed typing not reaching the message box after a tab switch in a remote window and, in the new look, after closing a menu while Claude works or a quick return from Open diff
- [VSCode] Fixed saved sessions being hidden in folders you chose not to trust, and crash errors leaving out the end of the log
- [VSCode] Fixed "Loading…" staying for seconds in some sessions after moving or reloading a busy chat panel, and made the session list load sooner while VS Code starts on a busy machine
- [VSCode] Fixed parts of the panel missing in some sessions, mostly in the new look: tool rows, link tooltips, a stopped command's output and background agents' steps
- [VSCode] Fixed voice dictation leaving the microphone on after a quick stop and restart with SoX or arecord, and its button missing from the first window on some Macs
- [VSCode] Fixed Escape doing nothing in a question's "Other" field, and edit cards not saying when you changed the edit in its diff tab
- [VSCode] Fixed errors about a missing sign-in to your organization's gateway suggesting `/login`, which doesn't start it in the panel, and added "Try again" when organization settings can't load
- [VSCode] Fixed the cursor jumping to the start of an unsent message after replying to a permission prompt, clicking in the conversation, using Find or closing a dialog
- [VSCode] Fixed a chat in an editor tab sending old line numbers for a selection after an edit had moved the selected lines
- [VSCode] Fixed most cases of being signed out on Windows after reloading or closing a window or tab while the login was being renewed
- [VSCode] Fixed screen readers missing a waiting prompt when you return to its session, or a reply sent while a saved session loads, and VoiceOver leaving the panel after some links are pressed
- [VSCode] Fixed a blank chat showing while a cloud session opened from the side bar loads
- [VSCode] Fixed file searches piling up and keeping the CPU busy after typing in the @ menu when ripgrep is missing or times out
- [VSCode] Fixed diagrams with code, addresses or brackets in a label showing their source in the new look
- [VSCode] Fixed the last character of a message being lost on Windows when Enter follows a dead key, such as the quote on the US International keyboard
- [VSCode] Fixed sessions jumping to the top of the session list when you click them
- [VSCode] Improved the new look: the sessions view follows VS Code's own lists with New session and New group in its title bar, and most tool text opens in an editor only from "Open in editor"
- [VSCode] Changed proposed diffs: saving one accepts the edit with no click in it first, and its Accept and Reject icons show at once beside a Claude tab
- [VSCode] Changed permission requests to show soon after you stop using an open menu, not up to 20 seconds later, unless a screen reader is in use
- [VSCode] Changed `vscode://anthropic.claude-code/open` links to accept prompts over 5,000 characters again
- [VSCode] Changed plugin installs to ask only for required options that have no default, with no restart banner after saving them
- [VSCode] Removed the warning about reading outside the project from permission cards for reads and searches in the new look

## 2.1.336

- Added hooks and a status line to the settings that Claude Code applies from an organization managed in Anthropic's Enterprise Admin Console, including hooks already saved in the console
- Added support for a base URL on Amazon Bedrock, Mantle, Google Cloud's Agent Platform and Microsoft Foundry connections in organizations managed in Anthropic's Enterprise Admin Console
- Added identity provider sign-in for an Amazon Bedrock proxy in Enterprise Admin Console organizations: run `/login`, once an admin has registered the `/gateway-sign-in/callback` address
- Added rows to `/status` for organizations managed in Anthropic's Enterprise Admin Console: the AWS profile they chose, and how their sign-in relates to your own `ANTHROPIC_BASE_URL`
- Added answering an in-process agent teammate's permission prompt from Remote Control
- Added search to the command lists in `/help`, and changed search fields to one line instead of a box
- Added clickable file names and labelled links in Claude Code Desktop's terminal (macOS and Linux)
- Added for mods: `$.process.open` to hold a long-lived child process, and `view.isScrolledBack` to tell when the fullscreen transcript is scrolled away from the bottom
- Added a `claude plugin validate` warning for a plugin with files in its `bin/` folder, which claude.ai refuses; `--strict` now fails on such a plugin
- Added a line that says when automatic compaction gives up
- Added the time you last opened each artifact to the Artifact tool's list, so Claude can find what you opened recently
- Added `CLAUDE_CODE_RETRY_WATCHDOG_MAX_SUBAGENT_MODEL_LIMIT_WAIT_MS` so unattended retry mode can end a subagent's wait at some usage limits instead of sleeping until they reset
- Added `BASH_DEFAULT_BACKGROUND_TIMEOUT_MS` to lengthen the default time limit of background shell commands in Agent SDK and cloud sessions, leaving foreground timeouts alone
- Added the `allowedAdminConsoleOrgUUIDs` managed setting: it applies an Enterprise Admin Console organization's settings after sign-in and, unlike `forceLoginOrgUUID`, still allows API keys and tokens
- Fixed a freeze when an edit or overwrite changed thousands of lines; very long diffs now show their line counts, and ctrl+o shows the whole diff
- Fixed exiting a worktree session hanging on a blank prompt for up to 10 minutes when git was slow or stuck
- Fixed subagents and `/clear` each waiting 30 seconds before their first request in folders where `git status` is very slow
- Fixed a delay of up to 25 seconds before tools appear from HTTP MCP servers whose change-notification stream is never acknowledged (anthropics/claude-code#91414)
- Fixed a background session repeating work after a restart: a turn you stopped with Esc, a prompt you took back with Esc, or a turn that ended on purpose, such as a `/goal` at its Stop-hook limit
- Windows: Fixed a script and the programs it ran, such as a running `rm`, going on after a Bash command was stopped
- Fixed Remote Control on a slow connection never receiving a large message, such as one with pictures, or anything sent after it
- Fixed WebFetch reporting a domain as blocked when a proxy answered the domain safety check with its own page
- Fixed a freeze of several seconds when Claude saved hundreds of artifact database documents to files
- Fixed `/plugin` showing no error when a plugin's MCP servers file can't be loaded (for example, one saved with a byte-order mark) or one of its server entries is invalid
- Fixed `claude plugin update` failing for GitHub plugins where SSH isn't set up: it now falls back to HTTPS (anthropics/claude-code#103638)
- Fixed idle Remote Control sessions moving to the top of session lists as just used when Claude Code exited
- Fixed a message stopped right after sending sometimes being lost from cloud and SDK sessions
- Remote Control: Fixed `SessionStart` hook titles not showing on claude.ai and mobile for new `claude remote-control` sessions
- Fixed errors, `/voice`, the notice by the prompt and `claude agents` wrongly suggesting `/login` in organizations managed in Anthropic's Enterprise Admin Console
- Fixed `/setup-bedrock` failing to verify a profile or key pair when `AWS_BEARER_TOKEN_BEDROCK` is set but empty
- Fixed old tool results staying in memory after `/clear`, and after compaction outside fullscreen
- Fixed first-run setup asking for a sign-in again after `claude auth login` to an organization managed in Anthropic's Enterprise Admin Console
- Fixed managed settings' OpenTelemetry metric temporality being ignored when Anthropic's Enterprise Admin Console sets the telemetry collector
- Fixed a permission prompt from an in-process teammate staying open after the teammate was stopped
- Fixed a file that is attached again in Remote Control or a cloud session overwriting a copy that Claude had edited
- Fixed a resumed conversation sometimes missing its last messages after a crash or kill in Anthropic API sessions with no feature flags loaded, such as with telemetry off
- Windows: Fixed an endless loop in Claude Desktop's Code sessions that filled up memory within hours when `%LOCALAPPDATA%\Temp\claude` is a junction or symlink (anthropics/claude-code#95489)
- Remote Control: Fixed `/btw` side questions from a connected app getting no answer until a turn had finished, such as after `--resume` or `/clear`
- Fixed a certificate error during sign-in through your organization's identity provider being reported as a network problem
- Fixed `claude plugin eval` scoring a plugin that managed settings require without loading it; the plugin now loads, or the case fails with an error
- Fixed one cause of background sessions on macOS losing folder access after updates
- Fixed a forked subagent being unable to read web pages after it loaded the `claude-api` skill
- Fixed Team and Enterprise members not being warned in the terminal when they get close to their monthly spend limit
- Fixed the usage limit message repeating each time a background agent or workflow finished while the session was at its limit
- Fixed new cloud scheduled tasks made with `/schedule` moving an hour when daylight saving starts or ends
- Fixed cloud sessions with very long histories being restarted repeatedly while they resumed
- Fixed a case where a resumed session on macOS found its scratchpad files gone
- Fixed shortened command output sometimes ending in part of a color code, such as `[38;2;105;120`, shown as text
- Fixed vim mode's ciw and ciW doing nothing on an empty prompt, so the text typed next ran as vim commands
- Fixed opening a session from the agents view changing the terminal title when `CLAUDE_CODE_DISABLE_TERMINAL_TITLE` is set
- Fixed a rare case where a session stopped answering prompts without showing an error (regression in 2.1.335)
- Fixed the status line's `used_percentage` and `remaining_percentage` to count against the auto-compact window, like `/context`; for the full window, use `total_input_tokens / context_window_size`
- Fixed `/install-github-app` putting quotation marks around its commit messages
- Windows: Fixed shell commands being refused in a folder that is a junction onto a volume with no drive letter
- Fixed Stop not ending a turn while Claude was still loading some built-in skills
- Fixed Claude Code freezing while it removes a large worktree on Windows, or one with a very large folder on macOS
- Fixed most cases of cloud sessions being stopped mid-turn while a mod's tool made many short tool calls in a row
- Fixed `/passes` and the guest pass notice showing the wrong number of used and remaining passes, and the notice appearing with none left
- Fixed `claude plugin update` saying a plugin was at the latest version when its marketplace couldn't be refreshed
- Fixed one-shot `claude -p` runs started inside a Desktop, cloud or Remote Control session waiting on a background status request before finishing
- Fixed your own mods from a marketplace URL with a query not loading in untrusted VS Code folders
- Fixed `claude -p` waiting up to 30 seconds at exit when a plugin's npm registry refuses connections or can't be resolved
- Fixed managed `OTEL_RESOURCE_INCLUDE_HOST=0` being ignored in some sessions started by the Claude desktop app
- Fixed the one-time auto-compact prompt coming back at each launch when `~/.claude.json` is read-only or reset between runs, and needing an answer in every terminal when several start together
- Fixed computer use in the desktop app often taking an extra step before Claude could ask to use an app
- Fixed `claude -p --resume` and `--continue` failing when the session's saved name in its file isn't text
- Fixed a finished tool call running again when its permission answer was repeated in a session whose transcript is over 5 MB
- Fixed messages waiting several seconds to start when a file that Claude had edited was on a slow or network drive, or was large and changed outside Claude Code
- Fixed messages and tool results missing on claude.ai and mobile in Remote Control and cloud sessions when an upload was rejected: it is now sent again in smaller parts, leaving out oversized content
- Fixed typed `/mcp__server__prompt` commands going out as plain text in headless sessions while the server was still connecting
- Fixed `/status` listing a computer's managed settings as skipped when they partly apply beside an organization's settings from Anthropic's Enterprise Admin Console
- Fixed computer use asking people to install Claude in Chrome for websites when Claude has another browser
- Fixed CLAUDE.md edits being missed by the next message after a `/btw` asked right after resuming in VS Code or Desktop
- Fixed `/plugin install`, `/plugin list` and `claude plugin list` saying that a plugin couldn't load when only part of it didn't load
- Fixed fullscreen mode sometimes needing a second click on buttons and on links that mods draw
- Fixed the `/claude-api` skill to say that a request failing the history-editing check might or might not return a 400, instead of tying it to the account's creation date
- Fixed a command continuing to run in the background after being reported as stopped when Stop or Esc came right after Send now
- Fixed `claude -p` from the sandboxed Bash tool being refused or delayed for an organization managed in Anthropic's Enterprise Admin Console whose settings run commands
- Fixed skills with `disable-model-invocation: true` being refused in the terminal when you ask for them in a message sent while Claude is working
- Fixed a plugin's hooks sometimes being dropped after `/reload-plugins`
- Fixed Claude often asking you to approve commands such as `npm install` that could not work because managed settings give the sandbox no network access
- Improved memory use in resumed terminal sessions, sessions with many MCP servers or Remote Control on, longer `claude -p` and Agent SDK sessions, compacted conversations and `/usage`
- Improved Glob speed in large repositories: a pattern that names a folder, such as `src/**/*.ts`, now searches only that folder
- Improved `/plugin` to stop offering Configure options for plugin options whose one choice is already the default, unless the plugin has command hooks
- Improved WebFetch to give up after 30 seconds with no data from a site, instead of a minute or more. Set `CLAUDE_CODE_WEBFETCH_SILENCE_MS` to change the limit (0 turns it off)
- Updated the bundled dataviz skill to mark charts drawn from made-up values as simulated on the chart itself, and to keep a bar's end label to one number
- Updated computer use on macOS to newer safety rules, so more clicks are refused and some apps are view only
- Changed Amazon Bedrock connections in AWS GovCloud with no base URL to use the FIPS endpoints, in organizations managed in Anthropic's Enterprise Admin Console
- Changed managed hooks, managed MCP servers and credential helpers to no longer get an `ANTHROPIC_BASE_URL` that an Enterprise Admin Console organization sets
- Changed Claude-drafted feedback to be offered less often for mistakes that cost you nothing
- Changed answering No at the startup `--add-dir` trust prompt to start the session without that directory in most cases instead of exiting; Esc still exits
- Changed auto mode to review more Bash and PowerShell commands
- Changed `/model` to leave out retired models, except the one in use
- Windows: Changed 2.1.335's long-command, path-hint and working-folder Bash fixes to also apply on Team, Enterprise and API keys; `disableWindowsBashCommandSplit` turns off the command split
- [VSCode] Added a "Try again" button to the sign-in screen's error box, which checks again whether Claude Code starts and who is signed in
- [VSCode] Added a "Request" control to MCP tool rows in the new look that shows what Claude asked the server
- [VSCode] Added an "Open in editor" button to the image preview in the new look, to see a screenshot at full size in an editor tab
- [VSCode] Added a "Sign in again" link to the error shown after your organization's sign-in has ended
- [VSCode] Fixed many commands on Windows continuing to run, and sometimes running twice, after a reload, extension restart, quit or closed tab in the middle of a response
- [VSCode] Fixed the sign-in screen opening for most missing or refused credentials in Enterprise Admin Console organizations with your own `ANTHROPIC_BASE_URL`
- [VSCode] Fixed long URLs and paths cut off in the plan preview, Rewind's Cancel button in the new look, and the "Folder trusted" notification, which also promised lasting trust for the home folder
- [VSCode] Fixed the prompt that asks before Claude runs notebook code closing, and refusing the run, when you click elsewhere
- [VSCode] Fixed an earlier conversation losing its saved permission mode when `/clear` was the first message after a reload
- [VSCode] Fixed Alt+K and the focus shortcut attaching no file when several folders are open
- [VSCode] Fixed Manage plugins showing a newly added MCP server as not loaded after a plugin update
- [VSCode] Fixed waiting agents pointing at the wrong permission request: all of them at one request, or a card in the agent map at a prompt that held another request
- [VSCode] Fixed the Sandbox dialog saying that every command runs in the sandbox while it is off, and the Hooks dialog saying "Saved" after a hook was removed
- [VSCode] Fixed the plan tab still saying "Ready for review" and offering comments after the plan was turned down
- [VSCode] Fixed Focus view hiding a chart that Claude drew
- [VSCode] Fixed dialogs: text typed in `/feedback` comes back after Escape or the X, Export says that compacted turns are left out, and Status no longer counts the extension's own MCP server
- [VSCode] Fixed the open file or selection missing from the next message after one that was never sent, such as in an untrusted folder or after a failed start
- [VSCode] Fixed cloud session errors staying over other sessions, and cloud sessions opening a blank tab without an error
- [VSCode] Fixed a running command's output disappearing in most cases when you stop it in the new look
- [VSCode] Fixed a closed 5-hour or weekly limit warning coming back in every new session while usage credits are off
- [VSCode] Fixed Rewind saying the code had not changed after commands or agents changed it; its warning now says that files can be deleted, and its choices read more plainly
- [VSCode] Fixed the Consumer Terms notification coming back by itself after it was closed, and appearing over the choices in the terminal that asks about the terms
- [VSCode] Fixed a queued message looking sent, and missing status messages, in a session that was refused for folder trust
- [VSCode] Fixed `vscode://anthropic.claude-code/open` links to an unknown session opening an empty session without saying so
- [VSCode] Fixed the model button and menu naming the earlier model after `/model` switched to a model ID that is not in the list
- [VSCode] Fixed dictated messages: one was lost when its tab closed within a second of Send, and one could take a later editor selection while it waited for the last words, with Escape not stopping it
- [VSCode] Fixed the panel crashing in the new look when returning to a session that waits for a permission or an answer
- [VSCode] Fixed a Claude tab after an extension restart: messages and answers were lost for several seconds after picking it, and reopening it cut off typing in a file or terminal
- [VSCode] Fixed Claude tabs staying unresponsive after adding a folder to the workspace or saving the workspace; a tab with unsent text, a queued message or side questions still needs a reload
- [VSCode] Fixed the diff tab taking the keyboard when the chat is in a tab: keys went into a proposed edit after Quick Open or a terminal toggle, and the diff opened over the file you were typing in
- [VSCode] Fixed a word typed with an input method right after closing the mode or model menu changing the mode or model, or answering a permission request, in the new look
- [VSCode] Fixed a second chat's edit of the same file declining the first chat's request, and a new edit showing old text after a reload when you had typed in the earlier diff
- [VSCode] Fixed the panel crashing when reopening a session that ends on a question without options, or when Claude sends a malformed to-do list in Focus view
- [VSCode] Fixed Claude being told that you changed an edit that you approved as it was, on lines with Unicode direction marks
- [VSCode] Fixed voice dictation showing no error for some accounts when the speech service could not be reached before you stopped
- [VSCode] Fixed a chat in an editor tab keeping a selection after an edit had replaced the selected text
- [VSCode] Fixed many faults when VS Code runs in a browser, such as Safari copies taking hidden text and, in the new look, Safari freezing at a theme change and edits to a card's command going wrong
- [VSCode] Fixed the result of `/code-review` and other skills that run in a sub-agent disappearing after a reload, and in the new look the answers of other typed commands
- [VSCode] Fixed a session left through a tab's history opening blocked as "still open somewhere else"; an idle tab that still runs it now switches back to it
- [VSCode] Fixed a chat that had failed to start keeping its error after you signed in again
- [VSCode] Fixed an empty Claude Code side bar in the first window of a new profile when VS Code's AI features are turned off
- [VSCode] Fixed a reply disappearing from the chat when the message was sent while a reopened session was still loading
- [VSCode] Fixed `/btw` using usage credits before you agreed to it after a resume
- [VSCode] Fixed the auto-compact notice staying in other open sessions after it was closed or answered in one, and limited an ignored notice to three sessions
- [VSCode] Fixed typed text being lost when an edit's diff opened over the plan tab
- [VSCode] Fixed most cases of being signed out on macOS and Linux after reloading or closing a window or tab while the login was being renewed
- [VSCode] Fixed the command permission card asking "Run outside sandbox?" when no sandbox is turned on
- [VSCode] Fixed the panel staying on its sign-in screen for members of an organization managed in Anthropic's Enterprise Admin Console that connects through its own gateway
- [VSCode] Fixed a diff opened from an edit, and Quote and Side question, ignoring clicks just after they appear, in the new look
- [VSCode] Improved tool rows in the new look: Chrome and GitHub calls say what they act on, review findings show as a list, many long failed runs show their first failure, and edits show more counts
- [VSCode] Improved the new look: permission cards ask in plain words, question cards count answers, dialogs lead with what matters, and an empty session list offers Clear filter when a filter hides it
- [VSCode] Improved agents: the agent map keeps workflow and MCP task names if a plugin draws tool rows, clocks count hours, and in the new look cards read plainer and permission prompts name the agent
- [VSCode] Improved replies in the new look: bold and code marks flash less as the first paragraph arrives, a retry after a server error says so, and arrows cover fewer group names in diagrams
- [VSCode] Improved Manage plugins: a failed marketplace add shows the source, load errors say where to look, and in the new look installed plugins have a switch and one menu and say when a server fails
- [VSCode] Improved the message box's menus: the @browser list says when it's looking for tabs and points to `/chrome`, and in the new look menus show hints, matched names and tab titles
- [VSCode] Improved the MCP dialogs: a plain command line pasted into Command is split, a claude.ai connector's sign-in says how it ends, and in the new look a server's page shows its scope and address
- [VSCode] Improved the error banner of a failed start: Try again shows after more failures, the error names the fix for a missing program or wrapper, and the keyboard returns to the message box
- [VSCode] Improved dialogs in the new look: Rewind's list wraps, Memory says what its switch does, and Add server, Add hook and the hook form's buttons stay in view
- [VSCode] Improved the Learn Claude Code checklist: no outdated pictures and shorter rows in narrow panels in the new look, and the right message after an edit of a CLAUDE.md
- [VSCode] Improved several notices and error banners in the new look: they lead with the cause, a refused start offers Try again where it can help, and pressing Stop during a start is a plain warning
- [VSCode] Improved the Slash commands dialog in the new look: each command says what it does, `/skills` lists skills first, and `/help` opens it
- [VSCode] Improved screen reader support: "Ready for your input." no longer cuts off Claude's last reply in VoiceOver, and the new look stops saying an agent's state twice
- [VSCode] Improved chats opened from the session list: edits open in a diff tab again where there is room beside the chat
- [VSCode] Improved how fast chats with very long turns open, and how fast permission prompts for very long commands show, in the new look
- [VSCode] Improved how fast chats start and answer first on busy Windows machines and on slow or network folders, and the model name and command list wait less for Claude Code to start
- [VSCode] Improved CPU use of the panel while Claude works in long sessions and, in the old look, while a permission or question card waits for an answer
- [VSCode] Improved start-up on slower machines by starting a second Claude process less often, and, from the next update on, the first start after an extension update on macOS 14 and later
- [VSCode] Improved Grep and Glob rows in the new look: found files open as links under the row, and counts say what they count
- [VSCode] Improved permission prompts to warn before a worktree removal discards work
- [VSCode] Improved Open diff in the new look to show a finished edit in the diff editor with the whole file
- [VSCode] Improved streaming in the new look: finished list items now show while a long list arrives instead of all at once
- [VSCode] Improved narrow panels in the new look: long table cells show under their row, and permission prompts no longer flicker
- [VSCode] Changed open chats to restart after a sign-in to an Enterprise Admin Console organization without waiting for background tasks; a notice names the tasks that stopped
- [VSCode] Changed the panel to wait for Claude Code's sign-in check: with an API key the sign-in screen no longer shows first; signed out, the chat view shows until the check answers
- [VSCode] Changed archived local sessions to return to the session list when you send a message in them
- [VSCode] Changed the "allow all edits" answer on permission prompts to say that it also allows deletes
- [VSCode] Changed chat tabs: a diff's Accept and Reject icons and commands work after a click into the diff, and Ctrl/Cmd+W in the chat closes the chat
- [VSCode] Changed voice dictation to be unavailable while `CLAUDE_CODE_DISABLE_NONESSENTIAL_TRAFFIC` is set
- [VSCode] Changed cloud sessions: with `CLAUDE_CODE_DISABLE_NONESSENTIAL_TRAFFIC` set they can be refused once a chat has started; open them on claude.ai/code
- [VSCode] Changed the trash icon on each change in a proposed diff to a chevron that folds the bar, which the gutter icon unfolds again
- [VSCode] Changed a click on a thinking block in the new look to open only that block; Ctrl+O opens or closes all
- [VSCode] Changed the Claude button and status bar item to go back to your last session tab instead of opening another empty tab; the button on a Claude tab starts a new session
- [VSCode] Changed the plan title in the new look to bring back the plan tab, with comments while the plan waits for approval
- [Claude Code on the web] Fixed a cloud session's Changes pane showing only Claude's edits, or an error, when the branch name contains #; it now shows the changes pushed to the branch
- [Claude Code on the web] Fixed most cases of messages you rewound coming back after you reload a cloud session, when you had sent them while Claude was working
- [Claude Code on the web] Improved Outputs: a Show earlier files button looks for older files in long cloud and Remote Control sessions, and published artifacts appear above files
- [Claude Code on the web] Improved cloud and Remote Control sessions showing "Some messages may be missing": the page now usually keeps trying to load them without a click
- [Claude Code on the web] Improved editing a scheduled task's GitHub trigger: its repository menu now lists the task's own repositories first, replacing a second menu that could appear below it

## 2.1.335

- Added `claude mcp add --web` to add a remote MCP server as a claude.ai connector from your terminal, on paid plans
- Added Tab completion for `/model`, `/effort`, `/mcp`, `/advisor`, `/tui` and `/color` arguments; in these and the `/plugin` and `/config` menus, Enter runs what you typed unless you arrow to a row
- Added click to view: in fullscreen outside VS Code, in a git repository and a window 110 columns or wider, click a file path in a reply or tool row to see the file beside the chat, at the line named
- Added support for cloud sessions loading the plugins and mods in a repository's `.claude/skills`; a hook that reaches out of its plugin's folder with `../` fails there and can block shell commands
- Added a way to finish signing in to your organization's gateway through its identity provider from `/login`, over SSH or on Linux with no display
- Linux: Added `/desktop` and `claude --desktop` on Linux desktops
- Added `/claude-api harness-audit` to find agent harness code written for older models (loop limits, sub-agents, context management, injected reminders, session-start code) and propose fixes as a diff
- Added support for mods calling `on()` inside their `session.start` hook, so hooks can be registered based on a fetch or MCP call
- Added `source` and `via` to the `session.stop` mod event, saying who sent the Stop and how it arrived
- Added `requiredByOrganization` to `claude plugin list --json` for plugins your organization requires
- Added an `Interrupt` hook event that fires when a turn is interrupted and says whether a person, another session or the system stopped it
- Added `/access` to view the verification programs your claude.ai account is in, such as the Cyber Verification Program
- Windows: Added the `disableWindowsBashCommandSplit` managed setting: on Pro and Max, `true` keeps Bash commands in one argument for tools matching command lines; long ones may fail (v2.1.319 or later)
- Fixed the model button in the Claude mobile apps keeping the old model after `/model` in a cloud session
- Fixed self-hosted runners reporting a session as failed after the service had archived it or taken it from them; post-session hooks now usually get `completed` or `interrupted` there
- Fixed `/schedule` not listing your organization's self-hosted environments, and creating a cloud environment where one of those could be used
- Fixed charts misreading some cells: `(7` drawn as a negative number, `$1.2bn` without its multiple, `1e-400` and malformed durations as zero, and a first row lost from a table with no header
- Fixed the result of a running command missing from the session transcript when `claude -p` is stopped with SIGTERM
- Fixed TaskUpdate reporting a dependency as added when the other task does not exist
- Fixed starting several worktree-isolated agents at once sometimes failing with "failed to read commondir"
- Fixed `forceLoginOrgUUID` in managed settings refusing its own organization when the ID is written in capital letters
- Fixed the Artifact tool blaming the owner's organization when Claude can't reach the stored data of an artifact shared from another organization
- Fixed the Artifact tool dropping your edits to most pages' built-in styles or body tag on the next publish, after it restored the page's missing source file
- Fixed code display: syntax highlighting breaking a line before `${` in some CSS template literals, and inline code losing its formatting or turning into a link after a `~` right before a backtick
- Fixed "nice(5) failed: operation not permitted" printed for each background job of a zsh command in the macOS sandbox
- Fixed a reply stopped at a permission prompt running again after a cloud, self-hosted runner or Remote Control session restarted
- Fixed `claude stop` and `claude rm` sometimes exiting with no output and no effect right after the background service died
- Fixed Claude in Chrome not connecting on Windows when the path to Claude Code contains non-ASCII characters
- Fixed the report URL from `/insights` not opening on Windows or when the path contains spaces
- Fixed the `/setup-vertex` wizard on Windows not finding a service account key given as `~\keys\key.json`
- Fixed `/terminal-setup` refusing to update a VS Code `settings.json` that has trailing commas
- Fixed `/import` destroying an existing `CLAUDE.md` that isn't saved as UTF-8
- Fixed dropping an image whose file name has an apostrophe pasting its path instead of attaching it, in terminals that quote dropped paths
- Fixed `/keybindings` and `/plan open` reporting a file as opened, and Ctrl+G doing nothing, when no editor is installed
- Fixed `~/.claude.json` being replaced with default settings at startup when the drive returned an I/O error or timed out
- Fixed `/model` listing no gateway models when the gateway returned `"display_name": null` for one of them
- Fixed `claude --resume <name>` and `/resume <name>` not finding a session whose name has zero-width characters, as in Persian and Hindi words and some emoji
- Fixed MCP forms that couldn't be accepted after an optional text field was filled in and emptied again
- Fixed `/config` not saying so when "Show tips" or "Reduce motion" could not be saved
- Fixed `claude plugin list` and VS Code's Manage plugins showing the wrong on or off state for a plugin that managed settings decide
- Fixed messages in IDE extensions and the Desktop app waiting up to a minute behind a plugin's unanswered question or a pane waiting for an answer
- Fixed a retried or edited message coming back into a cloud session's context after a failed request and a restart
- Fixed `/diff` leaving out blank lines and showing wrong line numbers when git's `diff.suppressBlankEmpty` is on
- Fixed terminal color codes in the git status Claude sees at the start of a conversation when git's `color.ui` is set to `always`
- Fixed added and removed line counts in cloud and Remote Control sessions leaving out changed lines that begin with `++` or `--`
- Fixed `/context` listing MCP tools as deferred after the API endpoint had refused tool search
- Fixed `/code-review` with no target printing "REVIEW.md wasn't followed" in repos where only folders untouched by the committed changes have a REVIEW.md
- Fixed `/rewind` leaving out the row of a stopped `context: fork` skill when a message was queued as you pressed Esc, so its edits counted under the prompt before
- Fixed a Haiku, Sonnet or Opus subagent model set in a project's settings not applying in Claude Desktop's Code tab
- Fixed Remote Control showing a session as waiting for input after Stop left an MCP form open, or after an MCP link was accepted
- Fixed `/design-sync` and artifact updates overwriting a teammate's newer edit after a compacted session was resumed
- Fixed `claude plugin marketplace add --claudeai` refusing right after a first sign-in, until two sessions had been started
- Fixed cloud and Remote Control sessions forgetting the focus view when they wake or restart
- Fixed resumed sessions, also in VS Code, showing "Background shell command didn't finish" for a Monitor that had expired or ended by itself
- Fixed MCP servers with five-minute OAuth access tokens getting a token refresh before every request; short-lived tokens are now used for half their lifetime
- Fixed sandboxed `git` on macOS failing on every HTTPS host when a certificate in `NODE_EXTRA_CA_CERTS` has blank lines in it
- Fixed Remove at the worktree exit question deleting files or commits made while it was open, when it had shown none
- Fixed computer use on macOS refusing "Try again" after you grant Accessibility, until Claude Code restarted
- Fixed pull requests opened or merged with `gh api` not being recognized as such in the transcript
- Fixed `/background` leaving its own command in the conversation that the background session continues
- Fixed a background agent losing its task when it was woken in a session that saves no transcript
- Mods: Fixed a toast pushing a warning off the notification line outside fullscreen, a `placement: "full"` pane docking after a long wait, and ctrl+x ctrl+a saying "plugin panel hidden" with no panel
- Fixed `/design-sync` stopping with "no design system" on a large design system that someone outside your organization can edit
- Fixed the one-time auto-compact prompt opening over a history search or menu
- Fixed computer use on macOS leaving your terminal behind the app Claude was using after a turn, if your terminal was in front when Claude started
- Fixed `/exit` in an idle terminal hiding turns made in another terminal when the session was resumed
- Fixed `/exit` in a new session leaving an empty conversation for `--continue` to open
- Windows: Fixed long Bash commands reaching Git Bash cut short: they now arrive whole, or are refused with a message (on Pro and Max plans)
- Improved `/claude-api prompt-audit`: it now flags broad ask-first rules, always-delegate instructions and "treat earlier answers as done" lines, and keeps stop-early guidance the model needs
- Improved the "Autocompact is thrashing" error to name instruction files such as CLAUDE.md when they take up more of the context than anything else
- Improved `/usage` for screen readers: each limit's percentage is now read once, not twice
- Improved sessions whose host app is disconnected: Claude is told that the app's tools can't run, so it moves on instead of retrying each one
- Windows: Improved what Claude is told about Git Bash paths and failed commands, and working-folder tracking (on Pro and Max plans)
- Updated computer use on macOS to newer safety rules, so more actions are refused and more apps have less access
- Updated the `/claude-api managed-agents-onboard` Bug hunter template to run at most 20 agents at once, matching the Claude Console
- Updated the `/claude-api` skill with the SDKs' error codes and stream errors, simplified its retry guidance, and fixed its rate limit header names and C# exception classes
- Changed Claude Code in an organization managed in Anthropic's Enterprise Admin Console to stop local MCP servers when "Allow local MCP servers" is off, unless an admin's allowlist names them
- Changed the managed settings approval dialog to stop showing when an organization only enables a plugin
- Changed computer use approvals to end after 2 hours without computer use (30 minutes for the clipboard and system shortcuts), and always 24 hours after you approve
- Changed turning on computer use in `/mcp` on macOS to ask first in a dialog with its warnings; people who already have it on aren't asked
- Changed Claude Code to treat ssh.bitbucket.org as Bitbucket Cloud: sessions name bitbucket.org as their source, `--teleport` matches them, and OpenTelemetry repository attributes report bitbucket.org
- Self-hosted runner: Changed `--git-ssh-rewrite ssh.bitbucket.org` to also cover bitbucket.org sources, so its key needs access to those repositories; update runners before users' CLIs update
- Changed subagent progress summaries in terminal sessions on Amazon Bedrock (Mantle) and Claude Platform on AWS to use far fewer tokens by writing them from short notes
- Changed Read's PDF page images: hooks and scripts should read them while the call and the `PostToolUse` hooks it waits for run, not later
- Changed the Telemetry row of `/status` to say what the session is set to send to your organization's collector, since it can't tell whether the data arrived
- Changed how `ssh.bitbucket.org` and `altssh.bitbucket.org` sources are sent: update self-hosted runners whose `--git-ssh-rewrite` lists only those hosts before users' CLIs do, or they clone over https
- Changed `/mcp enable` and `/mcp disable` with no server name in the terminal to open the MCP screen; type `all` to change every server
- Changed Bedrock and Mantle requests for a main model that is the small fast model under another spelling to use your main AWS region, not `ANTHROPIC_SMALL_FAST_MODEL_AWS_REGION`
- Changed plugins fetched during a headless first start (`-p`, Agent SDK): they may not load until a later start or an SDK reload
- [VSCode] Added a Switch model button in the new look under a reply that failed because the model is unavailable
- [VSCode] Added the `claudeCode.openSessionsInActiveGroup` setting to open sessions from the session list in the active editor group instead of a new one
- [VSCode] Added a Reload window button to the "Something went wrong" page
- [VSCode] Fixed `~/.claude/settings.json` being left empty on macOS and Windows when a save was interrupted in a folder that refuses renames
- [VSCode] Fixed plugin installs and updates saying the source couldn't be reached for a name with "network" or a package npm says doesn't exist, and showing a general error when git lost its connection
- [VSCode] Fixed rejecting a single proposed change leaving a broken character when the change swaps one emoji for another
- [VSCode] Fixed the chat showing only "Loading…" for about 7 seconds on Windows after moving the panel or running Reload Webviews while Claude was working
- [VSCode] Fixed plugins that redraw often: clicks on their buttons being ignored, and long conversations getting slower by the minute
- [VSCode] Fixed clicks on a permission prompt's Yes being ignored in some cases in the new look
- [VSCode] Fixed typing being lost after closing an agent's transcript or a background command's output in the new look, and the plan card's hint saying "Esc to cancel" when Escape sends your comments
- [VSCode] Fixed the panel crashing on a reply with very deeply nested quotes or lists
- [VSCode] Fixed the chat sometimes no longer following new output after a command finished
- [VSCode] Fixed the Cloud tab: sessions with several repositories missing when the open folder isn't their first repository, and archived sessions looking live; they now appear under Archived sessions
- [VSCode] Fixed the context usage indicator showing full after a session went back from the 400K auto-compact window to 1M
- [VSCode] Fixed a new session starting in an earlier permission mode after the mode was picked in another tab or window, or while Claude was not running
- [VSCode] Fixed voice dictation dropping the last words spoken just before you stopped it or pressed Send
- [VSCode] Fixed most background tasks, such as dev servers, running on in Windows after their chat was closed or the window reloaded between turns
- [VSCode] Fixed browser tabs being listed above files when typing `@t` or `@te` in the message box
- [VSCode] Fixed the warning about a broken settings file being replaced by usage and error banners, and added an Open file link to it
- [VSCode] Fixed `/memory` not leading to CLAUDE.md files: the Memory dialog now has an Instructions row, and Context usage no longer points to the removed `/agents`
- [VSCode] Fixed a garbled first Korean, Japanese or Chinese word after picking a model or mode in the new look, in each new tab or after a reload; click the message box to type there
- [VSCode] Fixed the Effort label breaking inside words in a narrow panel in the new look
- [VSCode] Fixed Manage plugins showing a running MCP server as not loaded when a plugin's own name differs from the name its marketplace lists
- [VSCode] Fixed the Account & usage dialog vanishing when a permission request arrived
- [VSCode] Improved the session list: you can drop a session anywhere on a group, not only on its header, and View details opens Account & usage there instead of in a chat
- [VSCode] Improved the new look: the sessions view puts sessions first with usage limits at the bottom, and the `/` menu, right-click menu, session history and Account and usage are easier to read
- [VSCode] Changed the "Remote Control is active" message to stop showing each time a session connects at startup, and the "Browser connected" banner in every session with Claude in Chrome on by default
- [VSCode] Changed sessions you put in plan mode to reopen in plan mode after a reload, a restart or from session history
- [VSCode] Changed edits to `.env` and similar files in the new look to show only the text Claude wrote, as in the old look
- [VSCode] Changed permission prompts that wait for an unfinished Japanese or Chinese word to take keys again once the wait of up to 20 seconds is over
- [VSCode] Changed the `claudeCode.newLook` setting to a checkbox
- [VSCode] Changed the mode menu: "Edit automatically" is now "Accept edits", as in Desktop and the terminal; the new look lists only modes, with Effort and Ultracode in the model and `/` menus
- [VSCode] Changed the prompt cache clock in the new look to show only once the cache has likely expired or after a compaction, without a countdown
- [VSCode] Changed sign-out: with no Claude view open, a failed sign-out now shows an error and you may stay signed in; behind a process wrapper, the notice says where the sign-out ran
- [VSCode] Changed the Windows shortcuts to Alt+Y (focus Claude) and Shift+Alt+Y (new tab), since Windows takes Ctrl+Esc and Ctrl+Shift+Esc
- [VSCode] Changed the working indicator and the in-progress to-do mark from a star to three dots

## 2.1.334

- Added a search box to `/model` when the list has more than 25 models, matching names and model IDs; press ↓ for `s` and number keys (anthropics/claude-code#99239) (anthropics/claude-code#107237)
- Windows: Added `/desktop` and `claude --desktop` on Arm computers
- Added an Auto-compact window row to `/config` to see and change the size that `/autocompact` sets
- Self-hosted runner: Added `--health-host 127.0.0.1` to the orchestrator, for its health and metrics pages
- Added `placement: "full"` and `Client` `autoFocus` so a mod's pane can fill the terminal in fullscreen mode until you press Esc, with its `Client` taking keys from the start
- Added `cacheWrite5m`, `cacheWrite1h` and, for Haiku 5.5, `longPrompt` to `modelPricing`, and `cache_write_5m`, `cache_write_1h`, `long_prompt` to gateway `pricing.overrides`; old keys still work
- Added folder-level REVIEW.md support to `/code-review`: local reviews also follow REVIEW.md files in folders above a committed change
- Gateway: Added `claude gateway --config <file> --check config` to check a config file without starting, and a start now reports a bad managed policy before it connects to Postgres
- Fixed requests failing with thinking turned off on models that don't accept turning it off: Claude Code now resends without that setting, so the model may think on those requests
- Fixed sessions with an mTLS client certificate switching to expired or unusable certificate files on disk after a single temporary HTTP 400 certificate error
- Fixed worktrees starting from the wrong branch or local HEAD after Claude moved into another repository, and with `--worktree` in some bare repositories whose default branch isn't `main`
- Fixed resuming an unchanged worktree dropping an unpushed commit that only its branch still had
- Fixed a plugin's SessionStart hook being skipped in terminal and background sessions when the plugin finished loading after the session started; a mod on that event can now hear it twice
- Fixed plugins enabled through `--settings` or user settings not loading on the second start of a new machine, including resumed and background sessions
- Fixed sessions stuck behind a gateway that rewrites API errors: an unknown 400 or 422 is silently resent, then without earlier thinking; `CLAUDE_CODE_DISABLE_REPLAYED_THINKING_PROBE=1` turns it off
- Fixed needless auto-compaction, or a false "Prompt is too long" error, after a response hit the output token limit before it wrote any text
- Fixed a session failing on every request after Claude called a tool with an input that is not an object
- Fixed most cases of Claude Code exiting when a session holds a message it can't display: that message now shows a placeholder
- Fixed `/context` drawing the compact buffer as used space when auto-compact is off
- Fixed `/ide` and auto-connect not finding the editor on Linux hosts with no `ps` installed
- Fixed the computer use permissions panel: it now updates as you grant each permission, names your terminal, and opens one window for Accessibility
- Fixed Claude asking which design system to use for every deck or design after you turned your organization's default design system off for yourself
- macOS: Fixed `git` failing certificate checks in sandboxed commands when a corporate CA is trusted through the keychain or `NODE_EXTRA_CA_CERTS`
- Fixed /compact and auto-compact sometimes keeping the model's draft notes in front of the conversation summary
- Self-hosted runner: Fixed a runner or orchestrator hanging forever on a call that never finishes, and a stopped runner staying alive: each call now ends after 60 seconds by default
- Fixed `prompt.attachment` hooks not being asked again on resume after their plugin was updated
- Fixed a failing telemetry collector or signal on the Claude apps gateway dropping exports to other collectors and signals and repeatedly delaying model requests
- Fixed `claude plugin update` not saying that a plugin's npm or bun packages could not be installed when the plugin is a folder of its marketplace's repository
- Fixed OTLP/HTTP exports in Claude Desktop sessions still sending an expired sign-in token after the token was renewed
- Fixed `/design-sync` showing no component previews for Storybooks that use CSF factories (`preview.meta`, `meta.story`)
- Remote Control: Fixed it turning back on by itself after you switched it off in `/config` while it showed a sign-in failure
- Fixed the PowerShell permission prompt showing thousands of characters of encoded text when PowerShell couldn't be started
- Fixed `/design-sync` refusing to run in a signed-in session after a Claude Code process of this version or later ran on the same machine with an API key
- Fixed Remote Control and self-hosted runner sessions exiting when a message from their host arrived in two parts
- Fixed @-mentions picked from the menu finding no agent when the agent's name contains "agent-"
- Fixed `/cd` not loading the new folder's CLAUDE.md after entering and leaving a worktree
- Fixed `claude -p --resume` failing with no message for a session title that contains a colon
- Fixed `claude purge` reporting success when the history file is a symlink: it now reports that item as not deleted and says where to remove the prompts
- Fixed `/export` never finishing after a subagent ran when a mod draws assistant messages
- Fixed Stop being ignored for up to a minute in cloud sessions waiting for refreshed credentials
- Fixed a running workflow's progress not being saved after the session moved to another folder or worktree
- Fixed `--continue` not restoring the permission mode and worktree of a session that held only slash commands
- Fixed a branch made with `/branch` under `--agent` losing the agent when resumed
- Fixed `/model` not naming the effort level in screen reader mode
- Fixed saving a plugin's options turning an untouched list option into one string
- Fixed plugin install records: a failed read of the list during an install no longer drops other plugins' records, and project or local installs are recorded for the launch folder after a shell `cd`
- Fixed hold-to-talk voice dictation losing the last words when Space was pressed or held again while "Transcribing…" was showing
- Fixed `/design-sync` stopping with "still connecting" when run as the first prompt (`claude /design-sync`): it now waits up to 10 seconds for the connection
- Fixed `/design-sync` refusing to publish large design systems to Claude: it now takes up to 4,080 files, up from 1,024
- Fixed `.worktreeinclude` skipping files whose names are not ASCII
- Fixed Code Mode drawing tool calls as empty rows, hiding a script's error, and calling a finished script lost after a resume, when a mod adds to or rewrites tool results
- Fixed Code Mode counting a script's tool calls toward the context size, which caused early compaction, and sending an image or PDF again after the API rejected it
- Fixed Code Mode freezing the terminal while checking a script's `rm` of many files, refusing a hook-allowed MCP skill, and showing an MCP call as called after you pressed Esc at its permission prompt
- Fixed subagents in Code Mode failing again in 2.1.333 with "Agent stalled" and losing their command when a script ran for more than 10 minutes
- Fixed some cases of Code Mode scripts overwriting an outside edit of a file after `/compact`
- Fixed settings changes going unnoticed when the file was replaced just as Claude Code began watching it
- Fixed MCP servers causing high CPU use when they ask for a zero retry delay and keep closing their event stream, and memory growing each time a connection drops and reconnects
- Windows: Fixed official plugin marketplace updates failing when another program briefly held one of its files
- Fixed one-line JSON tool output not expanding on click in fullscreen mode
- Fixed several Skill calls in one reply each re-sending the agent list and MCP server instructions
- Fixed Vim mode's `p`, `x`, `s`, `r`, `~`, text objects and Visual-mode edits breaking an image or pasted-text placeholder, which dropped its content from the prompt
- Fixed Vim mode keys acting unlike Vim: `b` skipping empty lines, `db` joining lines, `dF` taking an extra character, `ci"` at escaped quotes, `;` after `t`, and arrow keys after `r` or `f`
- Fixed Markdown table borders out of line when a cell holds a tab, an ideographic space or a no-break space, and MCP tool results out of line when their keys have wide characters
- Fixed the cursor landing one character off on wrapped prompt lines that start with a full-width space
- Fixed MCP forms blocking Accept after a valid pick, a pasted date such as “tomorrow” staying marked invalid, and a typed date being replaced by an older answer
- Fixed the reason being left out when an Agent SDK `PreCompact` callback hook blocks a compaction
- Fixed the git commands printed by `claude plugin tag` failing when the repository path has a space
- Fixed `claude plugin details` not listing agents that `plugin.json` names by file (anthropics/claude-code#99999)
- Fixed `/memory` naming `~/.claude/CLAUDE.md` when `CLAUDE_CONFIG_DIR` points elsewhere (anthropics/claude-code#113013)
- Fixed missing checkboxes on task list items that start with a heading, quote, list or code block
- Fixed the Grep tool's description naming an `include` parameter that doesn't exist (anthropics/claude-code#112938)
- Fixed the LSP tool showing results from git-ignored files with non-ASCII names, and wrong paths on Windows for servers that encode the drive colon as `%3A`; ignored files are now left out there too
- Fixed `/stats` leaving out today where daylight saving time skips midnight, and showing no models after switching date range while scrolled
- Fixed files that start with a UTF-8 byte-order mark being misread: `.mcp.json` in `/team-onboarding`, custom themes, a plugin's `.lsp.json` and `claude gateway`'s managed settings
- Fixed colors being lost in command output (some 256-color and true colors, or any sent with underline) and, for colors written with colons, on the later lines of a multi-line status line
- Fixed `/plugin list` marking a working plugin as "couldn't load" when a namesake from another marketplace failed, and a disabled favorite being listed twice in the Installed tab
- Fixed `/hooks` showing no hooks for an event whose plugin hooks have a matcher it does not take
- Fixed a stray icon and misaligned row in the `/` menu for commands named `agent-*`, `file-*`, `mcp-resource-*` or `mcp-template*` (anthropics/claude-code#73911)
- Fixed `/remote-env` reporting success when the setting couldn't be saved
- Fixed path suggestions, in the prompt and the `/add-dir` dialog, showing results for older text over what you typed since
- Fixed stream-json input: a user message whose `uuid` is null is handled as one without a uuid
- Fixed scheduled tasks with a cron step over 59 minutes or 23 hours being listed with an interval they do not run at
- Fixed sign-in waiting forever when its sign-in page could not be shown
- Fixed voice dictation falling back to English when the language is Norwegian Bokmål or Nynorsk
- Fixed full-width digits not choosing an option in questions with previews
- Fixed importing MCP servers from Claude Desktop giving two servers the same name
- Fixed WebFetch not converting pages whose content type is written in capitals, and reporting "Command failed with no output" when it could not connect to a host with several addresses
- Fixed `claude auth status` reversing Hebrew and Arabic folder names, which left the VS Code session history empty (anthropics/claude-code#99816)
- Fixed `claude -p --continue` exiting with no message when the previous conversation could not be loaded
- Fixed Bash reporting a failure when a grep, rg, diff or git diff with a variable set before it, such as `LC_ALL=C grep`, finds no match, except after `&&`
- Fixed `CwdChanged` and `FileChanged` hooks: `watchPaths` from HTTP hooks being ignored, and a slower hook from an earlier `cd` replacing the paths of a later one
- Fixed agent team messages showing "[invalid id]" as the pane ID under cmux (anthropics/claude-code#112605)
- Fixed `/insights` failing when a saved session contains a tool call with no name (anthropics/claude-code#101933)
- Fixed Read numbering a file's lines from 0 when it is called with offset 0
- Fixed the Agent SDK blaming a libc mismatch when `cwd` does not exist (anthropics/claude-code#97275)
- Fixed Glob and Grep finding nothing for a pattern that starts with `./`, and Grep for a list with a brace pattern, such as `*.{ts,tsx},*.js`
- Fixed wrong line numbers after the first change in the snippet Claude is given when a file it read changes on disk
- Fixed a user's shell alias named `hash` or `typeset` running in every Bash command (anthropics/claude-code#101498)
- Fixed a plugin from a claude.ai-hosted marketplace refusing to update or download again in another project where it was enabled
- Fixed the Bedrock setup's profile picker listing `[services …]` and other sections of `~/.aws/config` that are not profiles
- Fixed nested braces in a rule's or skill's `paths` (such as `src/{a,b/{c,d}}/*.ts`) expanding wrongly, so some of the files they name never matched
- Fixed NotebookEdit reporting a markdown cell as a code cell to hooks and SDK hosts
- Fixed Read sending a notebook's output image with the wrong format when its bytes don't match its saved type
- Fixed `${user_config.KEY}` in plugin skills and agents not using the option's declared default
- Fixed an agents view row going back to "needs input" when a suggested reply was saved while its question was being answered
- Fixed Claude Code hanging after the worktree exit question when a later step failed
- Fixed the LSP tool giving the line of an annotation or comment instead of the symbol's name
- Fixed /resume renaming or previewing the wrong session after collapsing and reopening its group
- Fixed `--tmux` and `--worktree` after `--`, or as another flag's value, being read as flags (anthropics/claude-code#111498)
- Fixed a background session's status being undone by a `/clear` or `/cd` saved at the same moment
- Fixed teammates and TaskCompleted hooks getting a task's old subject or description when the same update changes it
- Fixed pasted text being swallowed when a key chord such as Ctrl+X was waiting for its second key
- Fixed a false "matches no known tool" warning for `Cd(...)` deny rules (anthropics/claude-code#104546)
- Fixed IDE diagnostics being lost for a whole turn when the IDE's reply contained a malformed entry
- Fixed an agent team teammate no longer showing that it waits for its lead's approval when an earlier tool call of the same turn was answered first
- Fixed LSP tool calls wrongly reporting no server for a file during a plugin reload, and plugin language servers that list an upper-case extension such as `.R` getting documents as plain text
- Fixed Edit writing curly quotes into code when the text it replaced was given with a `\u2019`-style escape
- Fixed a freeze when opening the transcript after tool output with very deeply nested JSON
- Fixed skills not reloading when their folder is located under a `.git` directory
- Fixed /teleport, /autofix-pr and cloud agents asking you to log in right after your login was refreshed
- Fixed a cloud session's worker skipping SessionEnd hooks when its session was archived
- Fixed files attached to the message Claude was working on, other than images, going missing when a cloud session moved to a new container mid-turn
- Fixed sessions with more than 4,096 skills resending the skill list and losing prompt cache on every resume
- Fixed some plugin installs using far more disk space than the plugin needs: past a limit, the plugin is now refused with an error
- Fixed macOS's dialog for installing the developer tools opening when a mod runs git on a Mac that doesn't have them
- Improved Claude apps gateway logs: fewer warnings when Postgres or an upstream is down, none when a client disconnects before the reply starts, and the model in some refused requests' audit rows
- Improved the account email check: it now also refuses your git email as a client's identity, and runs with an API key, Bedrock or Google Cloud's Agent Platform; disable the Privacy plugin to stop it
- Improved the Claude apps gateway to warn at startup when a managed MCP server holds a `${...}` placeholder that Claude Code would send as written
- Improved adding a GitHub event to a cloud scheduled task: Claude now knows the request's fields and events, so fewer attempts fail
- Changed auto-compact's per-model auto setting to near 400K on most current 1M models, `-p` and SDK runs too (rolling out; on now with third-party providers or telemetry off); see `/autocompact`
- Changed Grep to apply fewer ignore files in some sessions, so it can show files that they used to hide
- Changed managed `PostToolUse` hooks so that when a tool can't use a rewrite, Claude gets an error that says so; return the tool's own output shape to keep the rewrite
- Changed `--system-prompt` with a `__SYSTEM_PROMPT_DYNAMIC_BOUNDARY__` line on Bedrock, Agent Platform, Foundry, gateways or with experimental betas off: the text above it gets its own cache breakpoint
- Changed the survey's question on sharing the session transcript: Yes is now y then Tab
- Changed `/design-sync` to say why when a session can't publish your design system to Claude, and to publish with telemetry off too
- [VSCode] Added an "Open diff" link to edit and write permission cards in chats opened from the session list, except in the new look
- [VSCode] Added Remove, Edit and Send now for queued messages in the new look
- [VSCode] Added a Try again button under replies that failed on a server error, overload or lost connection, in the new look
- [VSCode] Added Quote and Side question for text selected in a reply, as buttons, in the right-click menu and in the Command Palette, in the new look
- [VSCode] Added a button in the new look that jumps back to the bottom of the conversation after scrolling up
- [VSCode] Added a count of changed lines in the chat header and a "Review Session Changes" command that open the files Claude edited in a session in one diff tab
- [VSCode] Added Mermaid diagrams in Claude's replies in the new look, with Show source to read their text and a button that opens them in an editor tab
- [VSCode] Added a box at the start of each scheduled task round in the new look, with its time and prompt
- [VSCode] Added "Turn off new look…" to the command menu of the new look
- [VSCode] Added Ctrl+Shift+Enter (Cmd+Shift+Enter on macOS) for the "allow more" answer of a permission prompt where it asked for a click, and made its ignored-key notices reach VoiceOver sooner
- [VSCode] Added a row in the new look that shows when Claude is still writing a file, an edit or a command
- [VSCode] Added a dot on the Session history button and a "Needs input" label in the history, in the new look, for a session you switched away from that is waiting for you
- [VSCode] Fixed the sign-in screen briefly appearing over a working sign-in after a settings change
- [VSCode] Fixed display in the new look: plugin bars and pictures cut off in short panels and wide tabs, the chat jumping under plugin rows, and long chats looking empty while they open
- [VSCode] Fixed the diff tab for a proposed edit opening over a chat in an editor tab
- [VSCode] Fixed a session's automatic title replacing the name being typed while renaming it in the session list
- [VSCode] Fixed an agent's transcript showing text meant for Claude around its subagent's report in auto mode
- [VSCode] Fixed plugin drawings: links lost keyboard focus and clicks at each redraw, and drawings did not show on `/compact` output or a canceled compaction in the new look
- [VSCode] Fixed messages looking sent while they waited behind a plugin's question in the new look; they now show as queued and can be edited or removed
- [VSCode] Fixed the extension's background helper process counting as a session in the `claude_code.session.count` metric and admins' usage analytics
- [VSCode] Fixed "Open Claude in Terminal" missing screen reader mode when showing the updated terms, and screen readers stopping on the separator dots of banners in the new look
- [VSCode] Fixed "Edit prompt and retry" on a paused response replacing the text in the message box
- [VSCode] Fixed Accept and Reject Proposed Changes doing nothing from the command palette with more than one window
- [VSCode] Fixed raw `<pasted_content>` tags showing in prompts after forking or rewinding a session
- [VSCode] Fixed the mode button in the new look saying "Manual" during a slow start when the session then ran in another mode
- [VSCode] Fixed charts staying hidden for a minute when a long session opens on a slow computer, and Shift+click or drag selection failing after Select All just after a chart was drawn
- [VSCode] Fixed Yes on a permission request ignoring clicks until the mouse moved in the new look
- [VSCode] Fixed Cmd/Ctrl+Esc doing nothing on the Welcome page, in an empty window, or while signed out
- [VSCode] Fixed typing being interrupted when a request for more usage is answered late
- [VSCode] Fixed Windows paths in replies and plans losing the backslash before folders such as `.claude` or `__tests__` in the new look
- [VSCode] Fixed the session list closing after a window reload
- [VSCode] Fixed the extension not starting when a floating editor window was slow to reopen
- [VSCode] Fixed diffs in the new look: blank at first and closed by a second click, removed lines faint in some themes, string colors below a docstring, and code wrapping inside `->` or `--force`
- [VSCode] Fixed `chat.editor.fontSize` values of 12 and 14 in the user settings.json being ignored in the new look
- [VSCode] Fixed the limit-reached banner in the panel calling the weekly limit "weekly Sonnet limit" on Pro and Enterprise plans
- [VSCode] Fixed Yes on a file edit in the new look dropping changes made in a read-only diff tab by Replace All or by another extension
- [VSCode] Fixed failed tests, builds, type checks and linters piped through commands such as `head` or `tail` showing as passed in the new look
- [VSCode] Fixed chats losing your shell's `OTEL_EXPORTER_OTLP_ENDPOINT` when a window reopens on a Claude Code chat with GitHub Copilot Chat on and its OpenTelemetry export off
- [VSCode] Fixed unanswered Consumer Terms showing as a crash: the panel now says what to do and how to answer them
- [VSCode] Fixed the Learn Claude Code checklist asking people in Auto mode to switch to Edit automatically, and renamed that step
- [VSCode] Fixed the usage limit banner in the new look still saying the limit was hit after it had reset, and added a note to its warning when usage credits are on
- [VSCode] Improved how failures show in the new look: failed slash commands, edits, reads and MCP calls, blocked tool calls and crashes now say plainly what went wrong, and steps that never ran say so
- [VSCode] Improved the working line in the new look: it shows the elapsed time and says when Claude is thinking, Claude Code is starting, a slow Stop hook runs or the server is overloaded or silent
- [VSCode] Improved agents in the new look: rows name the agent and its task, the agent map shows each working one's latest step and folds earlier ones, and a finished agent's card shows its report
- [VSCode] Improved permission cards for commands in the new look: many now say why a command can't be checked or needs care
- [VSCode] Improved the model menu in the new look on Bedrock: application inference profile ARNs show as a model family or a short ID, with the full ARN in the tooltip
- [VSCode] Improved how fast long conversations finish loading in remote windows (SSH, WSL, containers) on Pro and Max plans with no mods installed
- [VSCode] Improved the permission card in the new look: the row above it takes less room, so more of Claude's reason shows
- [VSCode] Improved reading in the new look: the `/` menu shows what each command does, links show where they lead, and code in your messages and in Claude's questions shows as code
- [VSCode] Improved MCP results in the new look: one or two pictures now show first instead of behind a long text
- [VSCode] Improved tool rows in the new look: JSON lists of records show as tables, plans show their titles, Claude in Chrome steps take one line, and `git diff` wraps changed lines
- [VSCode] Improved the speed of opening chats with very long turns, of replies with many code blocks, tables or formulas, and of copying long chats with a dark theme in the new look
- [VSCode] Improved your messages in the new look: deeply nested @-mentioned files show by name, and prompts from plugins, `/loop` or a scheduled task name their sender
- [VSCode] Improved command rows in the new look: changed files in `git status`, the failing line of a Python traceback, file names in PowerShell lists and commands after an inline script stay in view
- [VSCode] Improved command answers in the new look: `/code-review` findings get a row each with a file link, plain confirmations read as notes, and `/skill-doctor` columns stay lined up
- [VSCode] Improved lists in the new look: older models fold under "More models", claude.ai connectors you never connected fold behind one row, and low, wide panels and questions show more rows
- [VSCode] Improved the mode menu's descriptions of Manual, Edit automatically and Auto
- [VSCode] Improved background work in the new look: a Show output link opens live output and Stop, rows name the command, and monitor events show the line caught
- [VSCode] Changed the limit on grouped sessions from 1,000 to 10,000 per project, and added a notice when adding to a group would exceed it
- [VSCode] Changed diffs to open beside the conversation when Claude is alone in a local window of its own that is 800 px or wider, so that they no longer hide the request
- [VSCode] Changed usage reset times to follow VS Code's display language when the time format setting is left at its default
- [VSCode] Changed the MCP servers dialog to offer Reconnect before Authenticate for a server that failed to connect
- [VSCode] Changed the panel to say "session" instead of "conversation" or "chat" in menus, dialogs and notices, and the "New Conversation" command to "New Session"
- [VSCode] Changed the open file's path to go with your next message right after VS Code starts or reloads, not only after a click in it; `claudeCode.attachOpenFile` turns it off
- [Claude Code on the web] Added a Git providers setting, off by default, that lets Team and Enterprise Owners limit which GitHub organizations and personal accounts can be linked to their organization
- [Claude Code on the web] Added One-time and Custom to the frequency menu in the New scheduled task dialog, so a cloud Claude Code task can run once or on a cron schedule
- [Claude Code on the web] Added a confirmation before Rewind in a cloud session, where there's no Undo, with a "Don't show again" option
- [Claude Code on the web] Added the environment and machine names and IDs to `/status` in your sessions on self-hosted environments, with a copy button for each ID
- [Claude Code on the web] Added a confirmation before regenerating or deleting a scheduled task's API token
- [Claude Code on the web] Added a warning in a self-hosted environment's admin details when some runners are too old for a model; it names the model and the minimum Claude Code version
- [Claude Code on the web] Fixed the Files pane saying "No matching files" when a running cloud session didn't answer the search in time; it now says the search failed and offers Try again
- [Claude Code on the web] Fixed a new cloud session sometimes starting without environment variables or a setup script you saved after you began typing your first message
- [Claude Code on the web] Fixed typing a new date for a one-time scheduled task clearing the whole date as soon as you started on the year
- [Claude Code on the web] Fixed scheduled tasks sometimes skipping a run when a saved GitHub token expired just as the run was due; the token is now renewed and checked again
- [Claude Code on the web] Fixed API calls that use a network secret failing with a 502 error when the API took over 30 seconds to start responding; it now has up to 5 minutes
- [Claude Code on the web] Fixed cloud environment variable values that run into an unquoted #, such as COLOR=#fff, being silently cut on save; Save now stops and tells you which line to fix
- [Claude Code on the web] Fixed the branch list for a new cloud session: Enter now picks what you typed or the only match, and your pick stays across Anthropic-hosted environments on one repository
- [Claude Code on the web] Fixed the Archived tab of your sessions sometimes listing only the cloud session you had just archived, with your older archived sessions missing
- [Claude Code on the web] Fixed the browser's Back button opening a not-found page after you delete a scheduled task from its own page
- [Claude Code on the web] Fixed the browser's Back button dropping unsaved changes in the scheduled task dialog without asking; for Claude Code tasks it now asks first
- [Claude Code on the web] Fixed most cases of an open cloud or Remote Control session switching back to the model picked there after the model was changed on another device
- [Claude Code on the web] Fixed images, very large diffs and files only renamed sometimes missing from a cloud session's Changes pane; they are now listed without a diff
- [Claude Code on the web] Fixed paused self-hosted sessions left open in the browser not resuming when you click or type in the message box, and Rewind to here failing in some of them
- [Claude Code on the web] Fixed choosing Private for a session showing an error when you had already stopped sharing it, such as in another tab
- [Claude Code on the web] Fixed scheduled tasks: Save grayed out while typing GitHub filter names, a one-time task's name or instructions not saving after it ran, and some notifications opening Home
- [Claude Code on the web] Fixed a message to a cloud session being sent without an attached file when its upload failed; the message and file now stay in the box so you can try again
- [Claude Code on the web] Fixed `gh api --paginate` failing after the first page of a github.com repository's list, such as its issues, in cloud sessions
- [Claude Code on the web] Fixed the new session page switching to an Anthropic-hosted environment after your organization's default self-hosted one was deleted; it now asks you to choose
- [Claude Code on the web] Fixed some crashes and failed starts in a self-hosted environment showing as an API or sign-in error; the card now says Claude Code stopped or couldn't start
- [Claude Code on the web] Fixed the settings button on a cloud environment's row in the environment menu being hidden from screen readers
- [Claude Code on the web] Fixed a one-time scheduled task's time resetting to 9:00 AM when you edit it to repeat daily or weekly; the form now starts from the task's saved time
- [Claude Code on the web] Fixed an open cloud session sometimes looking idle with no Stop button after a message from another device, or being marked read while you were away
- [Claude Code on the web] Fixed Add repository in a cloud session saying no repositories were found when GitHub isn't connected; it now asks you to connect GitHub
- [Claude Code on the web] Fixed some cloud sessions started from an uploaded local repository resuming outside it after another repository was added; they now resume in the uploaded one
- [Claude Code on the web] Fixed cloud sessions watching a GitHub pull request often getting a second update with nothing new in it after a reviewer left inline comments without a summary
- [Claude Code on the web] Fixed connectors failing to connect in some older cloud sessions when you reopen them
- [Claude Code on the web] Fixed a false HTTP 403 error sometimes appearing in cloud sessions when git rejected a push because the remote branch had newer commits
- [Claude Code on the web] Fixed the Enable notifications prompt opening while you type in a session, which could lose some of your words; it now waits until you pause with the message box empty
- [Claude Code on the web] Fixed a scheduled task losing the GitHub trigger you had just added when saved with a blank filter condition; Save now stops at the blank condition
- [Claude Code on the web] Fixed some cloud sessions not offering Create PR for commits pushed after their pull request merged
- [Claude Code on the web] Fixed some background tasks in a self-hosted session still counting as running after the session lost its runner; most now show "Not connected"
- [Claude Code on the web] Fixed some new cloud sessions failing to start because the branch you last picked had since been deleted on GitHub; they now start from the repository's default branch
- [Claude Code on the web] Fixed clicking the X or Edit on a waiting message in a cloud session being refused when the message box already had a draft; the message's text now usually joins the draft
- [Claude Code on the web] Fixed Free accounts being sent to the plans page on the web when opening a session someone shared by link; they can now usually read it
- [Claude Code on the web] Fixed archiving a cloud session sometimes stopping its background tasks without asking; Archive now usually asks first when one is still running
- [Claude Code on the web] Improved scheduled task status: the list can say a cloud task's last run failed, didn't run or needs input, and History can say why a run failed
- [Claude Code on the web] Improved the Allowed domains box in cloud environment settings: it grows to show more of your list instead of scrolling after a few lines
- [Claude Code on the web] Improved a self-hosted environment's admin details: any session's row opens to show its ID and any runner, and runner IDs now wrap instead of being cut off
- [Claude Code on the web] Improved revoking a self-hosted session's or runner's token in admin settings: a message now says that the token was revoked
- [Claude Code on the web] Improved the Default environment list in admin settings: environments are grouped under Anthropic-hosted and Self-hosted headings
- [Claude Code on the web] Improved cloud sessions with several repositories: the Changes pane names the repository and can switch it, and diff comments now usually tell Claude which one
- [Claude Code on the web] Improved the scheduled task dialog: templates on the Scheduled tasks page usually open it filled in, and the repository usually sits below Trigger, not in Advanced settings
- [Claude Code on the web] Improved scheduled tasks: most cloud runs link back to their task, and a task's page labels a connector that needs connecting or was removed
- [Claude Code on the web] Improved asking Claude in a cloud session which repositories you can add: the list can now include GitHub Enterprise Server ones once you've connected your account there
- [Claude Code on the web] Improved opening files in a cloud session that isn't running: file links in the chat and Open file in the Changes pane can now start the session, then open the file
- [Claude Code on the web] Changed unlinking a GitHub account to no longer turn off members' own scheduled tasks on its repositories; those run under Claude's agent identity are still turned off
- [Claude Code on the web] Changed renaming a cloud run of a scheduled task to rename only that run; before, it could rename the scheduled task too
- [Claude Code on the web] Changed cloud scheduled tasks you set up manually on claude.ai/code without a repository: most new ones are now Claude Code tasks that open there, not Chat tasks
- [Claude Code on the web] Changed new cloud sessions on a repository to start without waiting for a descriptive branch name; if none is ready, the branch gets a random-word name
- [Remote Control] Fixed Send now on a waiting message ending background subagents in sessions started with `claude remote-control` (v2.1.321 or later); they now keep running
- [Remote Control] Fixed the Stop button coming back in some sessions, with nothing running, after you press Stop at claude.ai/code while Claude is replying
- [Remote Control] Fixed some files in a session's Changes pane failing to open, or opening the wrong file, when Claude Code was started in a subfolder; requires Claude Code v2.1.292 or later
- [Remote Control] Fixed some sessions on a default branch other than main being compared with main, which could list changes the session never made and offer Create PR
- [Remote Control] Changed archiving a working, connected session from its menu to ask first; the question says the session may keep running on your computer
- [Claude Tag] Added a read-only list of GitHub repositories to a Slack channel's Configure page for people who can't edit the list there
- [Claude Tag] Added a Connected apps section at the top of Claude Tag admin settings that shows your Slack connection, with a button to manage it
- [Claude Tag] Added "Copy settings to…" to the menu on Slack workspace and channel pages in Claude Tag admin settings, to share access bundles attached there with other workspaces and channels
- [Claude Tag] Fixed a channel's or workspace's Environment setting naming your organization's default when the workspace or Slack page sets another; it now says where it's inherited from
- [Claude Tag] Fixed the Configure page not offering channel managers a way to create the channel's own access bundle when another bundle was already attached to the channel
- [Claude Tag] Fixed `MCP_TOOL_TIMEOUT` set in a cloud environment's variables being ignored in nearly all sessions Anthropic hosts
- [Claude Tag] Fixed a custom connector's page in Claude Tag admin settings showing "This connector isn't connected any more" after you changed its hosts; it now opens at its new host
- [Claude Tag] Fixed bundle summaries in Add a channel rule and Auto-join channels leaving out connectors and domains; they now count a bundle's connectors, repositories and allowed domains
- [Claude Tag] Fixed typing a date in the Hour field on the Network events tab of Claude Tag's Activity page; each keystroke was rewritten and could leave the wrong date
- [Claude Tag] Fixed limit boxes on Claude Tag's spend limits page dropping a typed comma, so 62,50 became 6250; 62,50 now shows an error and can't be saved
- [Claude Tag] Fixed headings in a Slack message from Claude sometimes turning into plain text when Claude edited that message later
- [Claude Tag] Fixed Stop in a Slack channel thread sometimes stopping Claude's other work in the channel when pressed while Claude was still starting
- [Claude Tag] Fixed lost edits: leaving the spend limits page with an unsaved organization-wide or default limit asks first, and holding Backspace to clear text keeps saved Blocked channel patterns
- [Claude Tag] Fixed a Slack thread sometimes staying silent when Claude starts a task there from the channel and fails right at the start; Claude now posts a failure notice
- [Claude Tag] Fixed untagged replies in a channel thread sometimes never reaching Claude while its session was restarting after a self-hosted runner failed; they now reach the next runner
- [Claude Tag] Fixed Claude's Slack notice that its environment isn't available linking to a page without that setting; it now links Claude Tag settings
- [Claude Tag] Fixed Slack still showing "Working…" and Stop after a thread's first message was deleted, and the Home tab's model menu listing some models by raw ID
- [Claude Tag] Fixed OAuth client-credentials and JWT-bearer connections failing when the provider's token response gives the token's lifetime as text instead of a number
- [Claude Tag] Improved adding plugins and skills to a Slack channel or workspace in admin settings: Owners and some admins can now search the rest of the organization's library there
- [Claude Tag] Improved Claude's "Your Claude connection expired" message in Slack: pressing Reconnect Claude account after its link expired can now also get you a private reply with a new link
- [Claude Tag] Changed Personal connectors in Claude Tag admin settings from a row with an Edit dialog to a tab of their own under Claude's access
- [Claude Tag] Removed the earlier Claude in Slack app's remaining answers in workspaces not connected to Claude Tag, Pro and Max accounts included; most people now get a notice instead
- [Code Review] Fixed Code Review's Add a repository dialog letting you select a repository already on your list when its GitHub name has capital letters; it's now checked and grayed out
- [Code Review] Improved the Repositories table in Code Review settings: it shows the review level for repositories reviewed through their GitHub organization, and opens to repositories you add

## 2.1.333

- Added REVIEW.md support to `/code-review`: local reviews now follow the root REVIEW.md on your repository's default branch
- Added the ability for Claude to stop one running agent of a workflow while the others continue
- Gateway: Added `error.details.error_code: spend_limit_reached` to the 429 for a user's reached spend limit
- Added `CLAUDE_CODE_DISABLE_POWERSHELL_PARSER_OVERLAP=1` to stop a slow PowerShell parser before its retry starts, so the two don't run together
- Added a notice when a held message from another session expires unanswered
- Self-hosted runner: Added a one-time notice to a subagent resumed by a new Claude Code process, on any runner, that earlier unpushed file changes may be gone
- Added a `Runs` list to `claude plugin validate` for the commands and servers that a plugin's or marketplace's own files name
- Added a Built-in tab to `/plugin` that lists built-in plugins by group with plain names, and shows the ones your organization's settings lock on or off
- Added the ability for any mod to send its own records to your OpenTelemetry collector, as `claude_code.plugin_event`
- Added the names a mod registers to `claude plugin validate --json`, with a mark on calls that may register other names
- Added `consent` to `$.prompt.submit` and `next.origin.isByPerson` for mods: a prompt sent in answer to your press, typed command or answer counts as a turn you started
- Added `wait: false` to `$.prompt.submit` for mods: the prompt enters the running turn at its next step instead of waiting for the turn to end
- Added `CommandRow` so mods can draw a command's slash menu label
- Added `session.end` for mods when Claude Code restarts itself (as on /tui) and, with the new reason `unload`, when the mod's plugin is turned off or uninstalled
- Added `lasts: "transcript"` to `$.state.set`, so a mod's value comes back on resume and fork, follows a rewind and survives compaction
- Added drawing for the rows a mod names: the terminal raises `ui.render` at the row's name and shows one dim line of its text where no mod draws it
- Added `name` and `data` to the rows a mod appends with `$.session.append`, read back with `$.session.messages({ name })`; a named row may have no content
- Added `$.ui.render` so a mod can draw a component that other mods wrap, restyle or replace
- Added `terminal` and `sandbox` options to `$.process` for mods
- Added `$.http.stream` for mods to read a response body as it arrives, `{ base64 }` request bodies on `$.http.fetch`, and `timeoutMs` (up to ten minutes) and `redirect: "manual"` on `$.http.fetch`
- Added `dispose()` to what a mod's `$.command.register`, `$.tool.register` and `$.agent.register` calls return
- Added reading another saved session of the project with `$.session.messages({ id })`, for mods in terminal sessions
- Added `$.session.messages({ id })` for mods to read the running session's rows since its last compaction, each with a handle
- Added an `Ask` render site so a mod can explain a tool's permission prompt by drawing above it, and `tool_use_id` in the `AskUserQuestion` render props
- Added `$.session.load` for mods to resume, clear, branch or rewind the conversation between turns
- Added a `session.load` event for `/resume`, `/clear`, `/branch` and `/rewind` that a mod can veto; hooks on `*` or `session.*` now hear it
- Added a `session.state` event for mods (busy, waiting, idle), with `state` on `$.session.info()`; existing `*` and `session.*` hooks start hearing it
- Added punctuation characters such as "/" or "?" as a mod Button's hotkey
- Added the `ui.key` mod event: in the terminal, a hook that names it can pass on or take a key pressed at the prompt, in a pane or above the prompt, or swap it for an editing or moving action
- Added compare-and-set for files in mods: `$.fs.stat` returns a `version`, and `$.fs.write` and `$.fs.remove` accept `ifVersion`
- Added `$.fs.remove`, `$.fs.rename`, `$.fs.copy` and byte writes on `$.fs.write` for mods
- Added compare-and-set to a mod's `$.store`: read a key with its version, then `set` or `delete` with `ifVersion` to act only while the key stands at that version
- Added traits for tools a mod registers with `$.tool.register`: read-only, concurrency-safe, destructive, runs code, a search hint, a when-to-use line and a display title
- Added `content` and `isEnd` to a mod's `tool.run` answer, to give Claude text and image blocks for a tool call and to end the turn after it
- Added a `Placeholder` render site so a mod can set the empty prompt's dim example line, and an "Example prompts" switch in `/plugin` to turn the "Try …" examples off
- Added `promptCache` to a mod's `$.session.usage()` and `session.measure`: whether the prompt cache is warm, when it expires and why it last missed
- Added `$.model.stream` for mods: a model completion read piece by piece as it is written
- Added `schema` and `thinking` to a mod's `$.model.complete` call, for JSON replies and extended thinking; results now name the model that answered
- Added `$.session.waitUntil` for mods, so `claude -p` and SDK runs wait up to 30 seconds at exit for work a mod registers
- Added `pluginId`, and `isOfficial` where it applies, to `next.origin` on a mod's own `$` calls; mod tests that compare that origin exactly need the new fields
- Added read-only `$.state` values for mods under `plugin: "engine"`: the permission mode and rules, MCP servers and terminal focus
- Added a read-only `$.state` value for mods under `plugin: "engine"`: the loaded plugins
- Added `place`, `key` and `priority` options to `$.ui.toast`, so a mod can keep, replace and remove one line on the notification bar
- Added `wait` to `$.ui.open` for mods: the call resolves when the pane closes, with the `value` passed to `$.ui.close`
- Added streaming methods to the nouns mods provide: write one as `async function*`; a second parameter with no default is handed `{ signal }`
- Added `agentId` and `tool_use_id` to `next.origin` on a mod noun's events, so a hook can tell which subagent or tool call asked
- Added a `Used by` row to `/plugin`, listing the mods that call a noun a mod provides
- Fixed `claude -p` on macOS and Linux losing the end of a successful run's piped output when the reader lagged; it now waits up to 30 seconds and warns if any is unread
- Fixed the first prompt, subagents and `-p` waiting up to 10 minutes when `git status` is very slow or stalls; Claude now continues after 30 seconds
- Fixed reading a larger file, large MCP results, `@` mentions and `/context` hanging for 10 minutes or more when the token count request got no answer
- Fixed tool calls to HTTP MCP servers that offer no GET stream hanging for up to 5 minutes after the server or a proxy closed the response stream without an answer
- Fixed memory growing by gigabytes and CPU staying at 100% on Linux while a build or other command creates and removes many files in the repository
- Fixed background sessions failing with a model error after `/background` or a wake, when `--model default` or a blocked `--model sonnet` had resolved to a model the account lacks
- Fixed a turn hanging on a plugin's language server that exits or stays silent while starting: an exit now fails the call at once, and a silent server's call gives up after 60 seconds by default
- Fixed `!` commands in cloud and headless sessions hanging for ten minutes when the command reads standard input
- Fixed an `asyncRewake` hook that keeps exiting quickly with code 2 waking Claude in an endless loop; wakes now stop after 8 in a row (`CLAUDE_CODE_STOP_HOOK_BLOCK_CAP` changes it)
- Fixed Claude Code exiting with no message in fullscreen mode, and background sessions showing no reason, when `sandbox.failIfUnavailable` is set and the sandbox can't start
- Fixed a stopped reply sometimes running again when a remote session restarted with a background notice queued after the Stop, and Claude not seeing a message you stopped during a restart
- Fixed pull requests opened with `gh api` being left out of the pull request count and session link when the command was multi-line, quoted its path, or used `--input`
- Fixed subagents reporting the main conversation's effort level to hooks and shell commands after a model fallback
- Fixed a subagent's own MCP server getting the tool descriptions of another MCP server with the same name
- Fixed a renewed or newly added mTLS client certificate not reaching model requests when a server answers with an HTTP 400 certificate page; certificate errors now say what to check
- Fixed `/model` and SDK model switches failing at the first "overloaded" answer from the API: the model check now retries for up to 2.5 seconds
- Fixed `CLAUDE_CODE_RESUME_INTERRUPTED_TURN` sending Claude a request that nobody asked for in a session with no stored prompt or reply
- Fixed an `awsAuthRefresh` or `gcpAuthRefresh` login that was stopped at its time limit, on cancel or at exit sometimes being treated as a completed sign-in
- Fixed `/rewind` deleting a file that was missing when an edit of it failed and was later put back
- Fixed a Code tab session going back to a worktree it had been moved out of after a restart
- Fixed SessionEnd hooks of plugins loaded from a zip file failing at exit with "Plugin directory does not exist"
- Fixed a queued message being sent without the interrupted tool's result when pressing Esc while a tool was running
- Fixed plugin marketplace adds and updates failing, removing the marketplace or leaving it incomplete when two sessions download it at once
- Fixed the prompt staying on "Pasting…" and ignoring Enter on WSL and Windows when the clipboard never answered
- Windows: Fixed an idle session using a full CPU core after a folder it watched was deleted
- Windows: Fixed tool calls being refused at the root of some network and virtual drives
- Fixed Claude Desktop's read-only side chats (for example in WSL sessions) ignoring the language setting
- Remote Control: Fixed high CPU use when the event stream kept rejecting fresh credentials, and a Stop from another device applying a second time after a running session reconnected
- Fixed lines going missing from terminal scrollback outside fullscreen mode in long sessions, and above a tall permission prompt on Windows or with reduced motion
- Fixed subagents in Claude Desktop's Code tab being offered task list and wrap-up tools that the app refuses
- Fixed @-mentions in the desktop app's Code tab attaching the wrong file, or none, after Claude changed folder in a command
- Fixed the plan going missing after Rewind in plan mode in the desktop app's Code tab
- Fixed `FileChanged` hooks firing for only one file when several watched files in the same folder did not exist at startup
- Fixed slow typing in the agents view when listed sessions were started with very long prompts
- Fixed high CPU use from file watching: an idle session when files could not be looked at, and `FileChanged` hooks on a folder created after startup or a missing path in a busy folder
- Fixed voice dictation in the agents view redrawing the input line continuously in screen reader mode
- Fixed high CPU use when a `--plugin-dir` mod's folder held many build files that aren't code or JSON
- Fixed memory growing without bound while a hook in `claude -p`, an MCP server or a language server keeps printing large output or notifications without pause
- Fixed agent team inboxes that can't be read or written: messages being lost during a write, and a teammate repeating turns without end
- Fixed `claude mcp add-from-claude-desktop` on WSL finding no servers, or outdated ones, with the packaged Claude Desktop for Windows
- Fixed a workflow script that logs in a tight loop using gigabytes of memory
- Fixed memory growing by gigabytes in long sessions with OpenTelemetry content logging on, most of all while the collector is slow or down
- Fixed memory growth and a freeze at the next turn when a language server republishes diagnostics while the session is idle or running a long command
- Fixed a freeze and high memory use when opening the transcript with Ctrl+O after edits to a file with thousands of IDE diagnostics
- Fixed dictation sometimes not starting, sending the prompt or losing your words when the CLI paused briefly or Space was pressed during transcription
- Fixed tap-mode and auto-submit dictation in `!` mode running your words as a shell command as soon as they were transcribed
- Fixed the model retirement warning being cut off in narrow terminals, and the top of the fullscreen view staying blank after repeated Ctrl+O on tall terminals
- Fixed `claude remote-control` crashing and leaving the computer shown as online when its terminal or output pipe went away while it ran in the background
- Fixed cloud sessions losing their last status and one-line summary after `/compact`
- Fixed rules, skills, commands, agents and output styles with Windows line endings ignoring their header (paths, name) when it held an unquoted colon or glob (anthropics/claude-code#80890)
- Fixed Edit silently dropping the last byte of a UTF-16LE file with an odd byte count: Edit and NotebookEdit now refuse such a file (anthropics/claude-code#105747)
- Fixed the spinner staying on "Running SessionStart hooks…" until the turn ended after a mod's `session.compact` hook replaced an auto-compaction (anthropics/claude-code#106462)
- Fixed a teammate's view going blank while it ran a long command or MCP call
- Fixed deleted tasks coming back when many linked tasks were deleted at once
- Fixed a remote MCP tool running twice when you move a session to the background while a background subagent waits for its task, on servers without custom headers
- Fixed the desktop app and other SDK hosts not being told when some "Always allow" rules could not be saved to their settings file
- Fixed macOS asking to find devices on local networks when a Claude Desktop session on Google Cloud's Agent Platform has no credentials; a server named in `GCE_METADATA_HOST` is still used
- Fixed Claude reporting that a read-only MCP tool returned nothing when its call was skipped after a late permission answer in cloud sessions
- Fixed high memory use when several very large images were read at the same time
- Fixed most prompts typed while Claude was working being lost from history when Claude Code exited before sending them
- Fixed messaging a running workflow agent starting a second copy of it outside the workflow
- Windows: Fixed `/desktop` and `claude --desktop` sometimes starting Claude Desktop without showing its window
- Fixed SendMessage misleading Claude about agent teams: a busy teammate or lead reads a message when its turn ends, and a lead with no teammate needs it sent to `main`
- Fixed some cloud sessions being listed as offline Remote Control sessions when messaging between sessions
- Fixed some messages sent to a cloud or Remote Control session failing during a short service pause: Claude Code now waits up to a minute and tries again
- Fixed streamed responses ending in a decompression error behind some proxies
- Fixed a crash on Windows on machines running some security software
- Fixed requests on Google Cloud's Agent Platform hanging when a Google Cloud credential's executable is missing or is killed
- Fixed Claude asking more questions, like which design system to use, after you answered questions for a new artifact
- Fixed cloud sessions warning that a plugin marketplace couldn't be fetched when no plugin you have enabled from it is missing
- Fixed a freeze when Grep matched many files while Read deny rules were set
- Fixed a freeze when a gateway's 400 error about an image or PDF quoted the whole request back
- Fixed the desktop app's Code tab looking idle after `/goal` in local, SSH and WSL sessions
- Fixed Claude Desktop's Code tab showing no notice until a reload when a background command or agent finished while Claude was idle
- Fixed git summaries naming a flag value or punctuation as the merged branch, and reporting a pull request as merged or closed when it already was
- Fixed background requests such as prompt suggestions, `/btw` and `/recap` sometimes consulting the advisor on Opus 4.8, Sonnet 5.5 and later models
- Fixed cloud Cowork sessions reporting a saved file when Write, Edit or NotebookEdit named a connected folder by its mount path
- Fixed Bash edit diffs on Linux missing changes in a folder that a command removed and re-created
- Fixed `/autofix-pr` messages that said to stop a cloud session: they now say to archive it, and Esc while one starts says it may have started anyway
- Fixed the terminal freezing on Linux when a command removed, moved or created many folders in a large git repository
- Fixed a doubled pause after sandboxed commands on Linux in large git repositories
- Fixed `/reload-plugins`, `plugin marketplace add` and most background updates installing only one of a plugin's optional dependencies in the first session on a new machine
- Fixed a plugin skill name running a different skill from one session to the next when two skill folders get the same name, and added a `/plugin` warning that names the folders
- Fixed tool descriptions sent to the model (like Bash's auto mode wording) staying stale after a mode or settings change; they now refresh when the main conversation compacts and on `/clear`
- Fixed high memory use in Code Mode when its code made many calls with large MCP results or command output, while it ran and after it ended
- Fixed internal text showing in apps after a restart with several background commands, after a failed turn, and when a skill starts over Remote Control
- Fixed Bedrock sessions signed in with `aws login` running `awsAuthRefresh` again or reporting an expired session after a token refresh
- Self-hosted runner: Fixed `git fetch` and `git push` in a long-running process failing after a session token refresh; a wrapper must expose the token file's folder, not a copy or single-file mount
- Fixed a bare `@` hiding file suggestions after `/code-review` or another named subagent had run; type a first letter to complete a subagent's name
- Fixed ctrl+r history search missing text with decomposed accents, kana or Hangul, such as macOS file names
- Fixed a crash in fullscreen mode when many long tool results collapsed at once, such as after turning verbose output off
- Fixed ctrl+x tab switching to a hidden panel instead of focusing the one on screen when several panels are open
- Fixed `claude remote-control` showing nothing in its terminal when a session holds, releases or drops a message from another session or a script
- Fixed an SDK host's settings save overwriting a fresh edit of the same settings file when the host's own ConfigChange hook allowed that edit
- Fixed high CPU use in idle sessions when a settings file links into a very large, busy folder, such as `/nix/store` under Nix or home-manager
- Fixed a shell stuck in your start-up files staying behind on macOS and Linux after Claude Code exited, often on a full CPU core
- Fixed idle background sessions woken by a finished task never being retired, which left their processes running for days
- Fixed `claude remote-control` writing its whole status block every second to a log file or the systemd journal when nothing had changed
- Fixed a crash or freeze when a mod drew a `Code` block in a row beside long text or another `Code` block
- Fixed flashes when a mod draws and answers in time (100 ms; 16 ms for prompt text): blank rows, spinner or turn summary, a finished tool row shown as running, and prompt text shown without its colors
- Fixed a `$BROWSER` that stays in the foreground being closed after ten minutes or when Claude Code exits
- Fixed a mod's `CodeBlock` drawing being lost to scrollback, or a sent prompt staying hidden, when a reply has more blocks after the code fence
- Fixed `cwd` on a mod's `$.agent.spawn` being ignored: the subagent now runs in that folder, or the spawn is refused with a reason
- Improved how long Bash commands wait for the Bash edit diff in very large git repositories; after 8 failed tries with no quick success it stops trying there for the session
- Improved the error when macOS refuses to start Claude Code's sandbox with `sandbox_apply: Operation not permitted`: it now names the likely cause, another sandbox
- Improved memory use in terminal sessions, in sessions that load a mod, and in `/usage` on machines with many recent sessions
- Improved showing very long diffs in screen reader mode and with syntax highlighting off, which could freeze for seconds and use a lot of memory
- Windows: Improved the wait before a PowerShell command runs on slow machines, and how fast most command hooks start under Git Bash
- Improved input responsiveness during tool calls in long sessions with many hooks configured
- Windows: Improved the speed of image paste
- Improved background session start-up failures: `daemon.log` now shows the start of the error on macOS and Linux, and a macOS folder refusal points to Privacy & Security
- Improved how fast keys, Esc and Ctrl+C respond on slow disks while a Bash command that writes many files is checked for permission, in auto mode too
- Improved the speed of computing file diffs, most of all for large rewrites
- Improved recovery when the API refuses images for their size and lists them: only those images are removed, and they stay removed on later turns
- Windows: Improved adding and updating git plugin marketplaces: they now retry when another program is using the freshly downloaded files
- Improved Artifact tool asset uploads to accept files of up to 32 MiB, up from 20 MiB
- Improved the Amazon Bedrock "model identifier is invalid" error: when Claude Code can't confirm a region prefix such as `eu.`, it now says so and how to fix it
- Improved `claude plugin validate` to list the names a mod spells at its `$.command.register`, `$.tool.register` and `$.agent.register` calls
- Improved `/diff` to say when its ask button doesn't attach a file
- Improved speed with mods loaded: a hook whose matcher doesn't match no longer slows down the calls, rows and requests it doesn't apply to
- Improved typing speed with mods loaded: a `prompt.edit` or `prompt.autocomplete` hook whose matcher doesn't match no longer slows down the keys it doesn't apply to
- Improved how quickly mods load at start-up and in `claude plugin validate`
- Improved type-check speed for mods with many `tool.call` matchers, in `claude plugin validate` and in editors
- Improved `claude plugin validate`: it now lists mods whose `ui.key` hook may take Enter in the prompt box
- Improved `$.session.authorize()` in mods: a handle for a saved claude.ai sign-in now keeps working after the sign-in refreshes
- Improved `ui.offer`: a mod can now also decline the "Your issue has been closed" notice
- Changed SDK sessions to end background commands, monitors and wakeups once the host is gone and no subagent runs; `CLAUDE_CODE_PRINT_BG_WAIT_CEILING_MS=0` opts out; stream-json adds `keep_alive` lines
- Changed `--allowedTools` and `--tools` to stop the launch on some lists given as several values; put the list in one value, such as `--allowedTools "Read,Edit,Write"`
- Changed compaction so that uploaded files, downloads and saved tool results are no longer re-attached afterwards; Claude can read them again when it needs them
- Changed Code Mode to be available in sessions that have OpenTelemetry tracing on; each tool call that its code makes now gets its own spans
- Changed `/team-onboarding` on Team and Enterprise plans to offer team sharing only in a session on your claude.ai login
- Changed the You should know plugin: a topic from an earlier session can come up again in different words, though exact repeats are still dropped
- Self-hosted runner: Changed a `SessionEnd` hook that passes its time limit on some Linux hosts to also end background programs it started; finish in time, or use the post-session hook
- macOS: Changed Claude's `find` and `grep`, and Grep and Glob in the desktop app's Code tab, to skip `~/Library/Containers` and `~/Library/Group Containers` when searching from above them
- Changed `claude mcp add-from-claude-desktop` on WSL to skip and name servers with values that look like Windows paths or use unset variables, and to say which config file it imports from
- Changed the terminal progress bar, now following the tab's busy status, `/radio`, spinner tips and the tab title's busy mark into built-in plugins you can turn off in `/plugin`
- Changed `/stickers`, `/radio`, shipped spinner tips and words, example prompts and the tab title's mark to need their built-in plugins running; `spinnerTipsOverride` tips and `spinnerVerbs` still show
- Changed the message for a command whose built-in plugin is off or not running to name the plugin as `/plugin` lists it
- Changed what `/compact` prints to reach `session.append` by door `compaction`; this breaks mods that match `/compact`'s output on door `command`
- Changed `prompt.attachment` hooks so a resume reuses a hook's rewrite or leave-out of an attachment without asking again, unless a new mod hooks it or `$.ui.invalidate('prompt.attachment')` is called
- Changed the spinner and turn-end words into a built-in mod you can turn off in `/plugin`
- Changed the built-in verbs mod to also run in `-p`, the SDK, Desktop and IDE extensions; turning it off now applies to conversations exported from VS Code
- Changed command answers to name only the plugin that wrote them
- [VSCode] Added the `claudeCode.newLook` setting to try a new look for the panel; it applies after a reload
- [VSCode] Added a note in the conversation when a fallback model answers
- [VSCode] Added a note to the diff tab and the permission prompt when Claude writes over a file that the editor can't show
- [VSCode] Added a notice when an MCP server asks for input that the panel cannot show, which was declined silently
- [VSCode] Added Deny, Deliver and Always deliver buttons for held messages from other sessions
- [VSCode] Added a Sign in link to the error shown when the Claude apps gateway no longer accepts your session
- [VSCode] Fixed "Resolve in Terminal": for screen reader users it opens Claude Code in screen reader mode with the keyboard in the terminal, and open notifications no longer cover its choices
- [VSCode] Fixed "Sign in again" opening the sign-in screen while the logout was still running, which could remove a new sign-in
- [VSCode] Fixed an agent's transcript showing nothing when its file is gone, and losing tool calls and results when the agent made several calls in one reply
- [VSCode] Fixed the panel staying unstyled after the editor was closed while the panel was first loading
- [VSCode] Fixed a click beside a dialog dropping typed text, Escape in a diff dialog's Find box or menu closing it all, and paste, or undo before typing, changing the message draft behind most dialogs
- [VSCode] Fixed "rule not found" when removing a hand-written permission rule such as `Bash(*)`
- [VSCode] Fixed the MCP servers dialog missing claude.ai connectors when opened right as Claude starts, and taking the keyboard from the editor after a slow load
- [VSCode] Fixed command rows giving no sign when you, a hook or a plugin changed the call before it ran
- [VSCode] Fixed Account & Usage showing "Anthropic Console" for an auth token
- [VSCode] Fixed the plan card asking "Accept this plan?" when Claude wrote no plan
- [VSCode] Fixed bookmarks being lost when you rewind or fork a session
- [VSCode] Fixed `@terminal` mentions of a background terminal sending no output in remote windows
- [VSCode] Fixed the browser banner saying "Browser connected" after turning on Claude in Chrome with no browser open
- [VSCode] Fixed the conversation moving or stopping short of its end, behind the message box or a permission prompt, after zooming, opening a menu, answering No or opening folded tool calls
- [VSCode] Fixed a feedback report being lost when sending fails, and the sandbox pattern being cleared when saving fails
- [VSCode] Fixed the sign-in screen's start error blinking, showing twice and staying after the sign-in, and made its errors announced to screen readers
- [VSCode] Fixed `/focus` answering that it isn't available, and the slash command list showing an internal command and ranking `/usage-credits` before `/usage`
- [VSCode] Fixed the diff tab of a pending edit staying as an error page after reloading the window
- [VSCode] Fixed tool calls with a wrong-typed input showing "Something went wrong" in place of a failed row, and crashing the panel from an agent's card
- [VSCode] Fixed plugin panes and pop-ups: status lines changing places at each update, a new pane opening behind one whose pressed control went away, and tall pop-ups opening past their title
- [VSCode] Fixed the message box: the microphone button ignoring Enter and Space, a command's argument hint going away after Tab, and empty files being left out without a notice
- [VSCode] Fixed the Orca screen reader on Linux staying silent for replies and errors longer than 1,000 characters
- [VSCode] Fixed the agent map: cards showing an earlier run's report as a stop reason, raw JSON or a raw tag, and rows reordering while open; added Claude Code's notes on a sub-agent's report
- [VSCode] Fixed a cloud session opened in VS Code repeating earlier API errors to Claude as its own replies
- [VSCode] Fixed the message box not taking keyboard focus after switching back to a Claude tab in a remote window
- [VSCode] Fixed one cause of being signed out after opening a window on a slow connection: the login renewal now gets up to 25 seconds to finish
- [VSCode] Fixed a background agent's message in auto mode opening with text meant for Claude instead of its report
- [VSCode] Fixed Yes on an edit's permission prompt dropping changes made in the diff tab when the editor took between 10 and 30 seconds to respond
- [VSCode] Fixed a `/loop` with no interval ending silently when its session stopped or restarted with the window open: the chat now says so, and how to start it again
- [VSCode] Fixed copying an svn or diff -u patch from a code block with no language dropping its last newline, which made git apply refuse it
- [VSCode] Fixed the banner that suggests switching to the terminal showing while the Use Terminal setting is already on
- [VSCode] Fixed key bindings for Accept and Reject Proposed Changes doing nothing when they have an empty `args` field
- [VSCode] Fixed chat rows showing wrong words: Grep and Glob counts, "Thinking..." after a stop, "No response requested." on reopening, whole paths on Windows, and color codes in slash command output
- [VSCode] Fixed the panel showing "Something went wrong" when `model` in settings.json is not a string
- [VSCode] Fixed the MCP servers dialog staying on "Connecting…" until reopened when a server connected or failed within about a minute
- [VSCode] Fixed `/plugin` running the `/plugin-authoring` skill instead of opening Manage plugins
- [VSCode] Fixed the Modes menu and the auto mode card being cut off in a narrow or short panel, and long questions from Claude opening scrolled past their first lines
- [VSCode] Fixed chat links opening a similarly named file when the exact name exists, and multi-line edit links opening at the top of files with CRLF line endings
- [VSCode] Fixed the chat panel freezing for about 5 seconds on each large edit, in most chats; a very large diff can now show whole lines as changed
- [VSCode] Fixed the first message running on the first model when two were picked in a row while Claude was still starting
- [VSCode] Fixed replies that finish while the VS Code window is in the background getting no unread mark
- [VSCode] Fixed the session list missing sessions started in Claude Desktop or a terminal until the window was reloaded
- [VSCode] Fixed Claude tabs that share a chat title not reopening after Restart Extensions; this works from the next update on
- [VSCode] Fixed the Learn Claude Code checklist missing after signing in from the panel, its pop-up being cut off in a narrow side bar, and some of its steps only ticking after a window reload
- [VSCode] Fixed Option+Enter (Alt+Enter) sending your message instead of adding a new line
- [VSCode] Fixed teleported sessions: a cancelled teleport offering no branch, the branch notice returning after a checkout or a manual switch, lost titles, and file links not opening the local file
- [VSCode] Fixed a message with `@browser` being lost when Claude in Chrome could not connect or its install notice was left unanswered
- [VSCode] Fixed the restart notice disappearing after closing Manage plugins when plugin options were saved
- [VSCode] Fixed Claude Code restarting and re-running SessionStart hooks in a new chat with GitHub Copilot Chat on and OpenTelemetry export off, or when an extension sets a variable to the same value
- [VSCode] Fixed some newly opened panels ignoring early clicks on permission prompts and updating only once a second
- [VSCode] Fixed `/model` closing the model picker without a word while Claude is working
- [VSCode] Fixed a repeat click replacing or removing something: a second plugin uninstalled, an MCP server disabled, a code rewind or removal confirmed, or a style file replaced
- [VSCode] Fixed the model button showing the old model again after switching models during a reply
- [VSCode] Fixed the last letter or paste at four or more cursors being lost when saving a proposed diff right away
- [VSCode] Fixed Select All and Copy in the chat copying nothing
- [VSCode] Fixed typing being lost, or stopping the running turn, after a click on the Send or Stop button
- [VSCode] Fixed a voice dictation error staying above the message box after typing or sending, and not being announced to screen readers
- [VSCode] Fixed shell output and tool errors spelling out the invisible characters that Persian, Urdu, Hindi, Bengali, Sinhala, Khmer, Lao and other languages need to shape or separate words
- [VSCode] Fixed a prompt disappearing from the chat when it was sent while the chat was still loading
- [VSCode] Fixed part of a reply missing from the chat after moving the panel, moving its tab to a new window, or running Reload Webviews while Claude was still replying
- [VSCode] Improved typing speed in the Slash commands filter when many skills and commands are installed
- [VSCode] Improved the speed of opening and searching Manage plugins when many plugins are available
- [VSCode] Improved performance of long conversations while a plugin redraws
- [VSCode] Improved the speed of copying a long conversation that contains math
- [VSCode] Improved screen reader support across the panel: permission cards, session lists, attachments, plugins, the agent map, dialogs and menus now have names, headings and announcements
- [VSCode] Improved opening sessions from the Cloud tab: Remote Control sessions are labelled, a refused open says why, and a failed open links to claude.ai
- [VSCode] Improved the time to open the first chat where a slow shell profile held up a recent chat: the profile now runs at window start, even if you don't open Claude
- [VSCode] Improved speed and memory use: a session reopened in a git repository answers sooner, typing and selecting stay smooth with several chats open, and closed diffs are freed
- [VSCode] Improved memory use when restoring very long sessions with many compactions, which could run the extension host out of memory
- [VSCode] Changed the Cloud session list to keep hiding a newly teleported session for as long as its local copy exists
- [VSCode] Changed `vscode://anthropic.claude-code/open` links to refuse prompts over 5,000 characters
- [VSCode] Changed the output log to show Claude Code's debug lines after start-up only at log level Debug

## 2.1.332

- Added skills from MCP servers (beta). They show as `server:skill` in the `/` menu; other skills keep their names
- Added a `PreSkillShellCommand` hook event that can refuse a skill or command's inline shell commands as it loads; on 2.1.331 and older, a settings file naming it opens a dialog at start
- Added "Always deliver" to the prompt for held messages from other sessions
- Added a footer line that stays while a flagged message has your session on a different model, until you pick one with `/model`
- Added an OpenTelemetry `assistant_response` event for text Claude sends through SendUserMessage or Cowork's message tool, when response logging is on
- Added a warning in VS Code and Desktop's Code tab when part of a session couldn't be saved, saying how to save it with `/compact`
- Added a notice in VS Code and Desktop's Code tab when a resumed session's earlier messages weren't loaded, as the terminal already shows
- Added your Cyber Verification Program access tier to the startup header, beside the model name when your tier applies to that model and you're signed in with a claude.ai account
- Fixed `claude auth login` reporting `Login successful.` when a claude.ai login could not be saved: it now exits 1 and says what to check, such as a leftover lock file or a full disk
- Fixed Read, @-mentions and compaction hanging on a named pipe that nothing writes to, such as a `.env` mounted by a locked secrets manager; the read now fails after 20 seconds
- Fixed turns ending in "Prompt is too long" after repeated auto-compaction failures when one more compaction at the context limit could have kept them going
- Fixed compaction failing when a summary kept running past the output limit: after three cut-off replies, the last try now asks for a shorter summary
- Fixed a freeze when a permission rule or hook condition with several wildcards was checked against a long command
- Fixed freezes and runaway memory use in most cases while a hook prints output without end
- Fixed a freeze and context overflow when a hook blocks or fails during a turn, or after `/compact`, with a very large log; text over about 50,000 characters is now shortened
- Fixed the terminal freezing, and ignoring Ctrl+C, while a local MCP server floods its standard output
- Fixed a freeze when a prompt or piped input holds an `@` followed by a very long unbroken string, such as minified CSS with an embedded font
- Fixed a long freeze when opening a rewind point after a large tracked file was rewritten
- Fixed SSE MCP servers hanging or refusing every tool call after their event stream was cut and came back on a new endpoint or not at all, until reconnected by hand
- Fixed Remote Control showing a session in the desktop app, VS Code or the Agent SDK as running while it waited there on a dialog or an MCP server's question
- Fixed a usage limit being reported as reached to Remote Control, IDE and SDK clients after it had already reset
- Fixed CLAUDE.md and rules files being sent to the model a second time, in most cases, after a session moves into a worktree under `.claude/worktrees` with EnterWorktree or is resumed there
- Fixed tool calls that never ran being counted as done in a claude.ai chat's summary line after you declined a permission prompt in a session that had restarted
- Linux: Fixed the Bash edit diff showing an unchanged symlink as edited after Claude had read the file through it
- Fixed resuming a session and `/stats` freezing for seconds when a transcript holds many damaged lines
- Fixed a family name such as `sonnet` in `--fallback-model` being dropped when `availableModels` allows only an older version of it
- Fixed keys lagging for seconds while `/stats` reads large session transcripts, also after the dialog is closed, and with debug logging on while a language server floods its stderr
- Fixed a session failing when the cloud refused its default model and an `availableModels` list that isn't enforced named neither it nor an older model of that family
- Fixed an enforced list of older models failing on Google Cloud's Agent Platform and Foundry when the first is refused: it now steps down to the next in that family, if listed newest first
- Fixed `opus` failing on Bedrock, Google Cloud's Agent Platform and Foundry behind a gateway that refuses a model in its own words: it now steps down to an older model that answers
- Fixed the start-up model upgrade offer on Bedrock and Google Cloud's Agent Platform naming a model that your `availableModels` list leaves out
- Fixed Bedrock sub-agents failing when your account lists no profile for their model in the parent's region: they now use the model's own profile, which can be outside that region
- Fixed Foundry sessions leaving a model family when an admin's list blocks the version `sonnet`, `opus` or `haiku` points to: they now use its newest allowed version under a built-in or mapped name
- Fixed the `sonnet` alias on Bedrock Mantle resolving to Haiku 4.5: it now means Sonnet 5, not Sonnet 5.5, and an account without Sonnet 5 gets an error, so enable it first
- Fixed Ctrl+C at the prompt starting a new turn, and a double Ctrl+C not exiting, when a background agent it stopped had an unread subagent report
- Fixed `/install-github-app` ticking a workflow again after going back with Esc
- Fixed dictated text past 10,000 characters being lost
- Fixed raw "JSON Parse error" and "The operation was aborted." API errors when the non-streaming retry got a broken response or was interrupted
- Fixed Esc not stopping computer use between actions on macOS when Claude Code's window or an app you allowed is in front; an Esc meant for that app's popup now stops computer use instead
- Fixed a rare hang when a helper command, such as an API key helper, ran past its time limit
- Fixed selecting text in fullscreen pushing the footer's right-hand label onto a second row, which moved the text under the mouse and could copy the wrong line
- Fixed a PreToolUse hook's reason for asking not showing on terminal Read, Grep, Glob, Edit and Write prompts (anthropics/claude-code#102892, anthropics/claude-code#105343)
- Fixed `temp_*` folders piling up in `~/.claude/plugins/cache` when a downloaded plugin couldn't be copied into place
- Fixed `--effort` being ignored when starting an interactive session with `--environment` while `CLAUDE_CODE_EFFORT_LEVEL` is set to the same level
- Fixed headless and cloud sessions reporting a foreground fork's Agent call as finished the moment the fork started
- Fixed local MCP servers seeing a new session ID after a Remote Control session's process restarts
- Fixed idle compaction being skipped for subscribers still well under their weekly limit
- Fixed an @-mentioned text file with an extension being silently dropped when even its first 2,000 lines exceed the read limit; Claude is now told its size and how to read it
- Fixed the plugin "not cached" error pointing to `/plugin` instead of `/reload-plugins`, the command that reloads plugins
- Fixed self-hosted runner sessions failing their first clone under Anthropic-managed git when the machine's git config has an `includeIf "gitdir:"` or (git 2.44 to 2.46) `"onbranch:"` section
- Fixed replies that start with phrases like "You've used" or "You've hit your" showing as a red usage limit error
- Fixed a resumed conversation sometimes missing its last messages after a crash or kill on Bedrock, Google Cloud's Agent Platform, Foundry and other third-party providers
- Fixed NotebookEdit saving an invalid notebook when an edit changes a cell's type; turning a cell with attachments into code is now refused
- Fixed a long README in a design system moved from standalone Claude Design losing its list of files to load when Claude starts a deck or design
- Fixed MCP tool calls failing with "malformed task handle" when the server's task ID is longer than 128 characters; IDs of up to 1,024 characters now work
- Self-hosted runner: Fixed `--configure-git` sometimes reporting a hung `git --version` as a git that isn't on PATH
- Fixed task ids being reused and deleted tasks coming back when several tasks were deleted or updated at once, and TaskGet listing completed tasks as blockers
- Fixed stale and repeated rows in the fullscreen Ctrl+R history picker when prompts share a timestamp
- Fixed Code Mode silently skipping a tool call whose input has a list of over 4,096 items, and freezing on a very large typed array in a tool's input, which is now refused
- Fixed Code Mode leaving a message unanswered when it was typed during a command and Esc was pressed before Claude replied; the message now starts a new turn, which a second Esc stops
- Fixed Code Mode not telling Claude when a slow command moved to the background and left its script with empty output, or of the time limit on background commands in `claude -p` and the Agent SDK
- Fixed Code Mode sometimes waiting for minutes on a command that had already been stopped
- Fixed a typed slash command's inline shell commands not running in Code Mode after a background script's output arrived
- Fixed Code Mode sessions in the Agent SDK and `claude -p` sometimes losing Claude's last reply on resume after being stopped while a script was running
- Remote Control: Fixed sessions hosted by the desktop app or VS Code showing as idle while /compact runs
- Fixed a session sometimes losing its "needs input" status after a background task's report in Claude Desktop
- Fixed Grep: -o missing an empty match at the end of a file with no last newline, -o with multiline adding an empty line or misnumbering lines in non-UTF-8 files, and -A and -B ignored beside a zero -C
- Fixed unbinding a chord in `keybindings.json` still leaving its first key waiting for a second when it was spelled `meta` and bound as `alt`, or the reverse
- Fixed moving an empty session to the background sometimes failing with "Couldn't load transcript from file"
- Fixed OpenTelemetry reporting a failed `mcp_server_connection` event at each start for a built-in server that isn't turned on for the account
- Fixed Esc not stopping a Bash command while it waited for its file diff in large or slow git repositories, which held the next message
- Fixed pasted links and relative paths ending in an image file name appearing late and swallowing an Enter pressed right after
- Fixed `/mcp reconnect all` and `/mcp disable all` counting a built-in server that isn't turned on for the account
- Fixed interrupting a turn while a mod's `turn.step` hook was waiting showing "user-cancel" as an error instead of "Interrupted"
- Fixed `~/.claude.json` being reported as corrupted when another session was in the middle of saving it
- Fixed web searches failing with an API error when Claude's list of allowed or blocked domains was empty or had duplicates
- Fixed resuming a paused workflow in Code Mode waiting for minutes while other background work was running
- Fixed subagents in Code Mode failing with "Agent stalled" and losing their command when a script ran for more than 10 minutes
- Improved `claude plugin marketplace add` on Windows to wait and try again in some cases when another program, such as a virus scanner, briefly holds the downloaded files
- Windows: Improved stability on some company PCs, where Claude Code could exit with no output shortly after start
- Improved computer use setup: the Screen Recording permission prompt can now restart Claude Code and resume the chat
- Improved computer use to take less context until Claude uses it
- Improved the error when a proxy or gateway cuts or damages a compressed response: a turn now ends in plain words instead of raw "ZlibError fetching" text
- Improved `/context`: shorter output in fullscreen, so the total is less likely to scroll off in a short window, and the legend names its unit once
- Improved peak memory use and speed of `/usage` on machines with many recent sessions
- Improved `/permissions` to refuse a rule that would be skipped at the next start, such as `rm -rf` with no tool name, and to show the reason
- Improved resuming a session in Code Mode: Claude is now told up front that its earlier script variables are gone
- Improved Claude in Code Mode to confirm before discarding worktree changes, to read artifact files before publishing them, and to update an existing artifact instead of creating a second one
- Improved Code Mode's tool search to show long MCP tool descriptions whole where they fit, as a cut description could lead to wrong calls
- Linux: Improved the Ctrl+V message to name the package to install (`wl-clipboard` or `xclip`) when images can't be read from the clipboard
- Improved recovery for long conversations behind a proxy or gateway with a request size limit, where every message and `/compact` failed with a 413
- Improved Glob speed in large local folders on Windows machines with 6 or more CPUs: folders are walked in parallel, and a search stopped at its time limit now lists what it found
- Improved memory use when resuming a long conversation
- Improved memory use at startup with MCP servers that list many tools
- Improved memory use of `claude -p` and SDK-hosted sessions at the start of a conversation
- Updated computer use on macOS to newer safety rules, so some actions are refused and typing can be slower
- Changed terminal and VS Code sessions moved to Sonnet 5 or 5.5 on Bedrock Mantle, Agent Platform and Foundry to start in auto mode if no mode is set; set `disableAutoMode` to `"disable"` to stop it
- Changed the `sonnet` model alias on Google Cloud's Agent Platform and Microsoft Foundry to Sonnet 5.5, and Foundry's `opus` alias to Opus 5.5; `sonnet` on Amazon Bedrock stays at Sonnet 4.5
- Changed the default model on Microsoft Foundry to Sonnet 5.5: deploy `claude-sonnet-5-5`, or set `ANTHROPIC_DEFAULT_SONNET_MODEL` to a model you have deployed
- Changed `sonnet` and background requests on Google Cloud's Agent Platform to read `VERTEX_REGION_CLAUDE_5_5_SONNET`; with only the `4_5` variable set they go to `CLOUD_ML_REGION` or `us-east5`
- Changed `--model default` and a Default pick to move to an older model when that model isn't available, instead of stopping with an error; in auto mode, only to a model auto mode accepts
- Changed Microsoft Foundry: Claude Sonnet 4, Opus 4 and Opus 4.1 now count as retired, so step-downs stop above them and a pin to one warns that it was retired
- Changed the Claude apps gateway's built-in model list: Sonnet 5.5 replaces Sonnet 4.5 as its second model, and Claude Desktop starts on it where a policy allows no Opus 4.6
- Changed SDK and `claude -p` mid-turn messages to count as the user's where feature flags aren't fetched, as on clouds or with telemetry off, from Opus 4.8 on; mark relayed text `isSynthetic: true`
- Changed `computer-use` to a reserved skill name on Macs with computer use on: your own skill or command of that name stops loading, and a start-up notice says to rename it
- Changed the default OpenTelemetry `service.name` of desktop Code tab sessions to `claude-code-desktop`; update filters keyed on `claude-code`, or set `OTEL_SERVICE_NAME` to keep the old name
- Changed OpenTelemetry `tool_input` to show only the length of text sent through SendUserMessage or Cowork's message tool, unless response logging is on (`OTEL_LOG_ASSISTANT_RESPONSES=1`)
- Self-hosted runner: Changed `CLAUDE_CODE_OAUTH_TOKEN`: its prefix can now end in `oat02-` as well as `oat01-`. Update proxy rules and log scrubbers that match `oat01-`, and mask the whole value
- Changed `claude self-hosted-runner setup` with no arguments on macOS and Linux to ask for the environment key in the terminal before Claude starts, and to hide it as you paste
- Changed Claude Desktop's Code tab on Anthropic's API to ignore default, side-request, alias and subagent model ids not starting with `claude` in your own settings beside a gateway address
- Changed Claude Desktop's Code tab on Anthropic's API to ignore a `CLAUDE_CODE_AUTO_COMPACT_WINDOW` under 200K in your own settings beside a gateway address; use `/autocompact` instead
- Changed plan mode in the desktop app's Code tab and VS Code to ask for approval instead of refusing when no auto mode safety check can judge a command, for plans entered from Manual or Accept edits
- Changed PgUp and Home to go to No on destructive questions, such as `/clear` from an agent's view
- Changed `/feedback` drafts in the terminal to open on Not now, above separate rows to send the report alone or with the transcript
- Changed tap-mode voice dictation to keep the microphone on until 60 seconds without new words or 10 minutes, up from 15 seconds and 2 minutes, then keep the text unsent; the next tap adds to it
- Changed tap-mode voice dictation to stop when you send the prompt, and to stop and say why when you edit it, a panel covers it, or the connection or a separate recorder program is lost
- Changed `/schedule`, permission prompts and `/loop`'s cloud offer to say "cloud scheduled task" instead of "routine" or "cloud schedule"; `/routines` still works
- Changed model switches from the Claude mobile app or claude.ai to keep the effort level you saved for the previous model when none is saved for the new one
- Changed the `hint` a mod's `PromptHint` hook receives to leave out the hint for selected text when the fullscreen footer has a label on its right
- Changed `awsCredentialExport` to time out after 10 minutes instead of waiting forever
- [VSCode] Added a notification in more cases when closing a proposed diff leaves the edit unapplied, and stopped the diff notifications on a split copy of an answered diff
- [VSCode] Added a warning when restoring a conversation with `/rewind` in the side bar stops a self-paced `/loop`
- [VSCode] Added the installed version to the rows of Manage plugins
- [VSCode] Fixed Rewind staying on "Checking code changes…" while Claude's process hung at its start
- [VSCode] Fixed the model picker's arrow keys starting from the wrong row right after it opens, and screen readers not announcing its highlighted model when opened with `/model` or the command menu
- [VSCode] Fixed the diff view's "Copy deleted line" and "Copy changed line" copying a different line than they name, and a double-click near the bottom copying unasked
- [VSCode] Fixed the blocked microphone's tooltip being cut off, long addresses running out of Web Fetch rows, usage bars looking full in High Contrast, and a Thinking row jumping away when clicked
- [VSCode] Fixed a second Logout in the same window reporting success while the first was still running, and added a Show logs button to the error when logout fails
- [VSCode] Fixed the chat showing no notice when a background command, agent, workflow or monitor finished while Claude was idle
- [VSCode] Fixed forking a conversation, opening and saving memories, and creating project output styles failing on NTFS drives in VS Code 1.101 and 1.102 on Windows 11 24H2 and later
- [VSCode] Fixed Web Fetch showing "Fetched from" with a success dot when the site returned an error or a redirect that wasn't followed
- [VSCode] Fixed the compaction summary showing as your own prompt, and in Rewind and prompt history, after reloading, resuming or forking a compacted conversation
- [VSCode] Fixed `spinnerVerbs` from Claude Code user and managed settings being ignored
- [VSCode] Fixed right-to-left text from mods showing its punctuation on the wrong side, and a mod's band or pane filling only part of its width when the panel font has no box-drawing characters
- [VSCode] Fixed an empty, locked editor pane staying beside the next file or Claude tab after the last Claude tab was closed
- [VSCode] Fixed a session rename that cannot be saved reverting silently, and screen readers not hearing a session's status, which session is open or which groups are collapsed
- [VSCode] Fixed a hidden panel's notice not naming the waiting session, Hebrew and Arabic questions reading out of order, and a question cut off when Claude's process ended showing only a red dot
- [VSCode] Fixed a sign-in that failed with no error message returning to the sign-in screen with nothing shown, and an authentication error still looking current after you signed in again in that tab
- [VSCode] Fixed the chat moving when a menu opened over some banners, and an agent's tool call count shrinking in long sessions; it now shows how many of the calls are listed
- [VSCode] Fixed most links to files without an extension, to folders, and with a line and column doing nothing
- [VSCode] Fixed queued messages and attached files showing in reverse order after a conversation was reopened
- [VSCode] Fixed a question that ended in an error showing "Something went wrong" when its stored result had no text
- [VSCode] Fixed redacted thinking showing as "Unsupported content type"
- [VSCode] Fixed the message box not underlining the word that an input method (IME) is composing
- [VSCode] Fixed a held Up key replacing an unsent message with an earlier prompt, and Down not bringing the message back after the recalled prompt got a new line or was cleared
- [VSCode] Fixed `/model` completed with Tab sometimes switching the model, and closing the model picker right away when nothing is running
- [VSCode] Improved the time it takes to open the Claude panel and long sessions, performance while long replies stream, and the speed of reading diagnostics in very large workspaces
- [VSCode] Improved commands and one-line output opened in a plain text tab: they now wrap
- [VSCode] Changed voice dictation to stop by itself after 60 seconds without recognized speech or 10 minutes, up from 15 seconds and 2 minutes, so the microphone can stay on longer
- [VSCode] Changed voice dictation to stop, and say why, when the microphone stops sending audio or the panel stays hidden

## 2.1.331

- Added Code Mode support in terminal sessions on Amazon Bedrock, Google Cloud's Agent Platform, Microsoft Foundry and Claude Platform on AWS
- Added `oidc.groups_jsonpath` to the Claude apps gateway, to read groups from the matching entries of a list of objects with a small subset of JSONPath (RFC 9535)
- Added an API connectivity section to `claude doctor` that reports whether the API can be reached, with the HTTP status or the error, or says why it wasn't tested
- Added a notice when tap-mode voice dictation stops by itself, after 15 seconds without recognized speech or at its 2-minute limit
- Added `CLAUDE_CODE_DISABLE_RESPONSE_COMPRESSION` to ask for uncompressed model responses behind a proxy that cuts compressed ones off; not advised yet for self-hosted runners or Remote Control
- Added `CLAUDE_GATEWAY_IDP_CONNECT_BY_HOSTNAME=1` for Claude apps gateways: with `oidc.use_proxy: true`, sign-in requests hand the proxy an `https` IdP's hostname even with `NO_PROXY` set
- Added `gen_ai.usage.*`, `gen_ai.response.model` and `gen_ai.operation.name` to `claude_code.llm_request` trace spans; `gen_ai.usage.input_tokens` includes prompt cache tokens
- Added `optionalDependencies` to plugin manifests: plugins that install with the plugin listing them and can be disabled or uninstalled on their own
- Fixed MCP tool calls hanging for up to 30 minutes on some malformed replies from a local or WebSocket server
- Fixed PushNotification telling a headless run, such as a scheduled one, that the terminal was active in its first minute, instead of saying whether a mobile push was requested
- Fixed `/install-github-app` skipping the repository step after setup warnings when no repository was found, and Esc not going back from its workflow list and sign-in steps
- Fixed one-line tool results cut with no ellipsis in narrow windows, Markdown stars in the Auto mode tab of /permissions, and a hook's reason to stop a forked skill showing twice
- Fixed `/diff` hiding its key hints and not selecting files in windows of 24 to 26 rows, and leaving out files added with `git add -N` in a repository with no commits
- Fixed the first-run theme list showing too few themes in short windows, and /usage and other tall screens coming out garbled there
- Fixed `/bug` in fullscreen hiding its Yes and No answers behind a long report, and Yes staying out of view in very short windows
- Fixed /compact and auto-compact sometimes losing part of the conversation summary when the summary quoted certain XML tags
- Fixed Claude not being told when permission rules on the Agent tool dropped its queued message to a subagent that had already ended
- Fixed a Remote Control message sometimes showing above the reply that was finishing when it was sent
- Fixed Stop hooks that read the transcript missing the last reply in Claude Desktop; SubagentStop hooks now wait for it too
- Fixed turns and subagents failing in cloud sessions, or timing out on long replies elsewhere, when a reply went silent while Claude was still thinking; Claude Code now tries the request once more
- Fixed Esc and Stop waiting about a minute or more when the contents of a cloud or network file that Claude is reading stall
- Fixed Code Mode sessions resumed with `--resume` or `--continue` in another permission mode losing thinking and the prompt cache; one begun in a mode that asks keeps that mode's limits on scripts
- Fixed Code Mode sending a request about every second when a `!` or slash command was typed while a script was running
- Fixed an interrupted or failed plugin update leaving a partial plugin folder that later loaded with skills or other components missing (anthropics/claude-code#102186)
- Windows: Fixed file writes on FAT32 and exFAT drives asking for permission every time in some plugin sessions
- Fixed Claude failing to read a notebook that has a null output or an error output with no traceback
- Fixed a rewind deleting files after a restore had failed
- Fixed auto mode sometimes refusing Claude's call to stop a /loop, which left the next wake-up to fire
- Fixed a Workflow agent's background shells and MCP servers sometimes being left running after it handed back its report
- Windows: Fixed `/desktop` downloading the older Claude Desktop installer, and asking for an update when an older install's folder was left behind
- Fixed `claude plugin install`, `marketplace add` and similar commands hanging with no output when managed settings needed an approval that could not be asked for
- Fixed a permission rule on a subagent's model, such as `Agent(model:*)`, blocking Claude's follow-up message to a subagent started on this version with no model named
- Fixed PermissionRequest hooks not saving `Skill(name:*)` allow rules outside local settings
- Fixed "Ask your admin" asking to raise your own limit when your team's pooled group budget blocked you, and saying "Request sent" when an admin had approved your request in the last few minutes
- Fixed Code Mode losing the middle of a long script output; Claude now gets a path to the uncut text (anthropics/claude-code#111373)
- Fixed hold-to-talk dictation stopping early and losing words when Claude Code was busy
- Fixed Code Mode with `--bare` not telling Claude what its scripts can call
- Fixed a crash when a custom API endpoint returned a tool call with no tool name; the call now fails with an error and the session continues
- Windows: Fixed a possible crash when the machine is almost out of memory
- Fixed the CLI freezing on some replies, and quoted text sometimes going missing or showing twice
- Windows: Fixed Claude Code refusing to start when managed settings in the registry contain non-ASCII characters such as Japanese (anthropics/claude-code#93280)
- Windows: Fixed Remote Control clients showing no steps for a new subagent
- Fixed @-mentions written as `@file#10-12` attaching the whole file instead of those lines
- Fixed Claude misreading a pasted artifact invitation link; it now asks you to accept the invitation and paste the artifact's own link
- Fixed sandboxed Bash commands sometimes failing to start on a full temp disk, for sandboxes whose file rules keep commands out of the temp directory
- Improved typing speed in screen reader mode, most of all in long sessions
- Improved start-up time: a session started soon after another no longer waits for the model list, and one outside a git repository without `.claude/settings.local.json` no longer waits on git
- Windows: Improved the speed of the first Bash command in a session on machines with no custom shell start-up files
- Improved the plugin auto-update notice to name plugins it newly installs as dependencies, separately from updated plugins
- Improved Code Mode tool search to show more of an MCP tool's description, with its limits, formats and defaults
- Improved the Console sign-in link shown by /login and `claude auth login --console`: it is now much shorter
- Improved Claude's list of your artifacts: it now marks web pages, so Claude is less likely to try opening one with the Claude Docs connector
- Improved the folder trust prompts in short terminals: fullscreen `/cd` and `/add-dir` show their choices in fewer rows, and the prompt at launch keeps the folder path in view when it has many warnings
- Changed the questions for stopping auto-connect in `/ide` and for `/clear`, `/compact` or `/rewind` in a subagent's view to list Yes first; they still start on No, so Down then Enter now answers No
- Changed what a `PermissionDenied` hook's `retry: true` tells Claude: make the refused call again only if you asked for that call
- Changed in a future release, on or after November 30, 2026: plugin marketplaces in managed `extraKnownMarketplaces` will auto-update by default. To opt one out, set `"autoUpdate": false` on its entry
- Windows: Changed start-up with managed settings in the registry: check them before upgrading, as an `HKLM` policy outranks `managed-settings.json` and a broken value can stop the start
- [VSCode] Added a warning and a link to the revoke page when you log out and the request to revoke your claude.ai login isn't confirmed
- [VSCode] Added a notice before sending a very large selection or attached text file, and advice under "Prompt is too long" that names the large part and what to do next
- [VSCode] Added "Add Cell to Chat" to the notebook cell menu, which attaches a cell with its outputs or error
- [VSCode] Added "Fix with Claude Code" as a quick fix for errors and warnings and to failed tests in the test peek and the Test Results view, which puts the problem into the chat box
- [VSCode] Added "Add to Chat" to the right-click menu of changed files in the Source Control view
- [VSCode] Added "Resolve Merge Conflicts" to the editor title of a file with merge conflicts and to the Merge Changes group in Source Control
- [VSCode] Fixed raw tags for selected code under a reworded prompt, the mode button flashing Manual, the slash menu hiding its highlighted row, a broken sign-in image, and a blinking Accept/Reject bar
- [VSCode] Fixed a forked conversation overwriting the original conversation's plan file; a fork or rewind that can't copy the plan now shows a warning
- [VSCode] Fixed voice dictation saying no speech was recognized when its connection closed or never opened; it now says the connection was lost or couldn't connect
- [VSCode] Fixed an unsent side question being lost when its panel closes
- [VSCode] Fixed Escape stopping Claude after renaming a session, and typing going nowhere after closing the session history with Escape
- [VSCode] Fixed Rename, Mark as Unread and Add to Group saying "still connecting" on a tab that resumed a session from its history
- [VSCode] Fixed wide tables and long paths cut off, long errors hiding their close button, errors out of view in the Add MCP server form and Chrome dialog, and plugin pictures ignoring the editor theme
- [VSCode] Fixed later prompts and the message box covering the Rewind code dialog, and focus jumping from "Never mind" to "Rewind" when it finishes checking files
- [VSCode] Fixed the command menu keeping an earlier match highlighted while you type more in its filter, so Enter could run the wrong row
- [VSCode] Fixed the @ menu showing "No files found" before its first search results arrived, or when it couldn't search all files of a very large workspace, which it now says
- [VSCode] Fixed Escape stopping Claude at a Remove or Delete confirmation in MCP, Hooks and Memory dialogs, on a side question panel's button or link, and on the Bookmarks button with its panel open
- [VSCode] Fixed empty boxes showing instead of the + and − signs in diffs (anthropics/claude-code#73069)
- [VSCode] Fixed the chat no longer following Claude's reply after the panel was resized, or hidden and shown again
- [VSCode] Fixed a chat left in bypass permissions mode reopening in Auto mode instead of your initial permission mode when settings disable bypass
- [VSCode] Fixed the chat panel freezing on some CSS code blocks and diffs
- [VSCode] Fixed the context usage indicator disappearing after an API error, "Prompt is too long", or a slash command
- [VSCode] Fixed a message queued behind a queued /clear being lost
- [VSCode] Fixed Manage Plugins losing its search box or showing no message when a search has no match, and not saying that the list of available plugins failed to load
- [VSCode] Fixed proposed changes to notebooks and files with a custom editor opening in a tab with no Accept or Reject that stayed open after the answer
- [VSCode] Fixed the spend limit message telling Team and Enterprise members to run `/usage-credits`, which can't send a request to their admin from the panel
- [VSCode] Fixed a written message being wiped by Tab on a command in the "/" button's menu or by a click on an onboarding suggestion
- [VSCode] Fixed Claude continuing to edit files after you rewind code while it is working
- [VSCode] Fixed typed text being lost after /tasks, /copy, /export, a skipped /feedback, or /plan while already in plan mode
- [VSCode] Fixed the question card dropping a typed "Other" answer on Ctrl/Cmd+Enter, and sending the word "Other" when nothing was typed
- [VSCode] Fixed the panel showing "Something went wrong" for a conversation in which a gateway sent a tool call with no name
- [VSCode] Fixed unsaved changes being missed, and Claude's edit being overwritten by the next save, in a folder opened through a symlink
- [VSCode] Fixed @-mentions attaching nothing, or another file of the same name, after Claude changed folders with `cd`
- [VSCode] Fixed the arrow keys replacing typed text with an old prompt while selecting, and dropping edits to a recalled prompt
- [VSCode] Fixed an @-mention added while a permission prompt was open being lost
- [VSCode] Fixed shortcuts such as Ctrl+1, Alt+1 or Ctrl+Space answering an open dialog, which could restore files in the rewind confirmation or switch the git branch
- [VSCode] Fixed prompts that start with a file path or code comment being sent without the selected code and having no fork or rewind menu
- [VSCode] Fixed file links in the chat ignoring your editor associations for files in the workspace, except notebooks (anthropics/claude-code#81482)
- [VSCode] Fixed selected lines staying attached to your next message after their file's tab was closed
- [VSCode] Fixed new sessions starting in Edit automatically after pressing Shift+Tab through it to reach Plan mode
- [VSCode] Fixed an edited command on the permission prompt running without the line breaks that were typed or pasted into it
- [VSCode] Fixed a newly opened Claude tab not focusing its message box, or taking the keyboard late from the terminal or command palette and sending the typed text as a prompt
- [VSCode] Fixed Alt+K line ranges such as `@app.ts#5-10` sending the whole file, or its first 2,000 lines, instead of the selected lines
- [VSCode] Fixed diff tabs opening out of order when several subagents wait for approval, and a later edit to the same file cancelling an earlier one
- [VSCode] Fixed Enter rewriting a message or running a menu action when a `/word` such as the path `/api` stands beside other text, and running a typed slash command without its arguments
- [VSCode] Fixed Electron apps and extension tests failing to start from Claude, a hook or an MCP server; a wrapper, hook or server that runs VS Code as Node must now set `ELECTRON_RUN_AS_NODE=1`
- [VSCode] Fixed Claude not being told when you reject part of a proposed edit or change it in the diff view before accepting
- [VSCode] Fixed Escape on a permission prompt sending a half-typed instruction to Claude instead of cancelling
- [VSCode] Fixed Ctrl+J and Ctrl+O in the chat also opening VS Code's terminal or Open File dialog on Windows and Linux
- [VSCode] Fixed the @ menu inserting the wrong file on a quick Tab or Enter, and Enter not sending a prompt that ends in an @word with no matching file
- [VSCode] Fixed new Claude tabs staying blank and the side bar failing to load after closing a tab while Claude was still starting
- [VSCode] Fixed a quick double click in the panel pressing a button or row that appeared after the first click, or starting a second compaction from the context usage circle
- [VSCode] Fixed switching models failing with "Settings file is not valid JSON" when settings.json is empty or starts with a byte order mark
- [VSCode] Fixed memory growing with each fork or rewind of a long conversation until the window was reloaded
- [VSCode] Fixed plan comments not showing on the plan approval card in Focus view
- [VSCode] Fixed file links without a line number moving the cursor of an open file to line 1
- [VSCode] Fixed a missing notification when a conversation running behind another one in the same panel needs a permission or an answer
- [VSCode] Fixed Manage Plugins not loading when Claude Code is slow to start or fails to start, so a plugin that blocks startup can be turned off
- [VSCode] Fixed proposed diffs showing and saving garbled non-ASCII text when `files.encoding` is not UTF-8
- [VSCode] Fixed approved edits and writes saving right-to-left marks as literal `\u200F` escapes on lines with Hebrew, Arabic or Persian text
- [VSCode] Fixed a model pick being ignored for the next message when Claude's process had ended or was still starting
- [VSCode] Fixed Rewind showing "No active session" after Claude's process had ended
- [VSCode] Fixed typing @ leaving a helper process running per tab when no browser is connected, except when Claude in Chrome's service can't be reached
- [VSCode] Fixed the session list opening every transcript at once, which stalled the editor's extensions and could leave sessions out in projects with many sessions
- [VSCode] Improved the time to the first reply in a new folder when the Python extension is installed and the folder has no Python
- [VSCode] Improved the sign-in screen to say when it opened because a request was refused
- [VSCode] Improved the speed of opening, restoring and switching back to long conversations, most of all with many file edits or where git is slow
- [VSCode] Improved responsiveness in long chats: smooth typing and large file writes while a reply streams, faster permission prompts, and far less freezing on send with accessibility support on
- [VSCode] Improved startup and memory use: the panel and new chat tabs open faster, a first message in a new tab is answered sooner, and on Pro and Max plans the folder trust dialog comes up sooner
- [VSCode] Improved speed in remote windows (SSH, WSL, containers): the panel starts, replies appear and sessions reopen faster
- [VSCode] Improved the time to a response for the first message after a chat has been idle for a few minutes on a machine that is low on memory
- [VSCode] Improved how fast chats start, open from history and come back after a restart on slow or antivirus-scanned disks
- [VSCode] Improved how fast diffs appear in reopened conversations, and removed diff menu entries that did not work
- [VSCode] Improved the @ file menu to list the files of open editor tabs first, the most recently used on top
- [VSCode] Changed saving a proposed diff to accept it only after you click or type in its proposed (right) side; a notification says when a save is refused or a close with Save applies nothing
- [VSCode] Changed diffs from a terminal session to open without moving keyboard focus, and beside a file with unsaved changes; to answer, click Accept or use the terminal
- [VSCode] Changed permission cards to show only Yes and No when `allowManagedPermissionRulesOnly` is set and the card would offer an allow rule; key 2 on those cards now answers No
- [VSCode] Changed a Claude tab to ignore Enter and show a notice when its Find box has lost the keyboard

## 2.1.330

- Added sign-in to organizations managed in Anthropic's Enterprise Admin Console: after `claude auth login`, Claude Code applies the organization's settings and uses its cloud provider or gateway
- Added easel, a built-in mod that draws charts when asked and under MCP metrics results, on Pro, Max and, where available, Team and Enterprise on macOS and Linux; turn automatic charts off in `/config`
- Added `CLAUDE_CODE_FULL_SIGN_IN_LINK=1` to print the full sign-in link, if the short one shows an error or a script reads values from it
- Self-hosted runner: Added `--start-dir` / `SELF_HOSTED_RUNNER_START_DIR` to have Claude start its work in a folder of a repository, while settings and hooks load as without it
- Added a notice in cloud and self-hosted runner sessions when a plugin marketplace can't be fetched because its repository isn't one of the session's
- Self-hosted runner: Added a notice when Anthropic-managed git refuses a plugin's own repository, naming the plugin and what to do
- Added `commandPrinted` to `claude plugin install --json` results, true when the plugin's install command wrote to stderr, and `commandFailed` when it exited with an error, was killed or timed out
- Added `claude_code_self_hosted_runner_order_to_registered_seconds` to the self-hosted runner's `/metrics`: seconds from work order issued to registration accepted, on orchestrator-spawned runners
- Added `claude_code_self_hosted_runner_order_to_first_session_seconds` to the self-hosted runner's `/metrics`: seconds from work order to first session handed over, on runners started for a session
- Fixed Claude Code freezing for up to several minutes right after compacting a very long conversation
- Fixed WebFetch freezing the session for minutes on some pages, and returning an empty result for some others
- Fixed `ExitWorktree` and the worktree exit dialog deleting a worktree that another running Claude Code session was working in
- Fixed changes to user settings being lost when several Claude Code processes saved them at the same time
- Fixed `--continue` and `--resume` opening an empty session or failing when the last saved message had a missing or invalid timestamp
- Fixed the first prompt after a sleep of two minutes or more waiting three minutes on a connection that had died, on Linux and WSL
- Fixed turns failing with "JSON schema is invalid", and session files growing by many megabytes, when many MCP tools have an input schema that the API refuses
- Linux: Fixed Bash commands waiting seconds and showing no file diff for the rest of a session in slow repositories with large ignored folders such as `node_modules`
- Windows: Fixed Bash commands running slower for the rest of a session after Git Bash took 10 to 60 seconds to start, on machines with no custom start-up files
- Fixed `/rewind` sometimes restoring an older version of a file when two queued prompts, or stacked skills, ran together right after a turn that changed it
- Fixed text and images added when approving a permission prompt being dropped when the approved command or tool then failed
- Fixed MCP resources from claude.ai connectors and plugin servers not being attached when @-mentioned in the terminal's prompt box
- Fixed an MCP server that subagents declare being shut down when one of them finished, while other subagents or the session were still using it
- Fixed Claude in Chrome staying "not connected" after a brief connection problem, even though Chrome was open and signed in
- Fixed terminal sessions on Amazon Bedrock (Mantle) started with no model selected ignoring a pinned Opus model, and still calling an unavailable default model after announcing a fallback
- Fixed the rest of what you were typing being lost when a plan arrived in fullscreen mode
- Fixed claude.ai connectors with different names being dropped when they share a server URL (anthropics/claude-code#101856)
- Fixed plugins going missing from the installed list when several `claude plugin` commands ran at the same time
- Fixed task dependencies and metadata being lost when several task updates ran at the same time
- Fixed incomplete backups of `~/.claude.json` being kept, and displacing good ones, when the disk was full
- Fixed a long pause in Code Mode after code that read hundreds of files in projects with path-scoped rules or Read deny rules
- Fixed the built-in chart tool failing when Claude called it in Code Mode
- Fixed Code Mode ignoring an MCP tool's request to end the turn from a script in auto and bypass permissions modes
- Fixed Code Mode in auto mode dropping earlier thinking and rewriting the prompt cache when a mod added a note after a script loaded a skill
- Fixed Code Mode not restoring a file that a script had read after Esc and `/compact`
- Fixed `/context` undercounting system tools in Code Mode before Claude's first reply
- Fixed a stopped background subagent sometimes not staying stopped
- Fixed Claude still waiting for a background agent that was stopped just as it finished, in sessions run by an app or the SDK
- Fixed background sessions sometimes waking in their previous permission mode after approving a plan
- Remote Control: Fixed the note about background agents ended by a Stop from a phone or the web showing in the terminal as if you had typed it
- Remote Control: Fixed the mobile apps hiding the Diff and pull request buttons, or showing a stopped session as working, after turning it on mid-conversation
- Fixed environment variables written by a SessionStart hook being lost with `claude -p --continue`
- Fixed `claude -p` exiting 0 with no message when its output went to a file on a full disk: it now prints an error and exits 1, though a full NFS export may go unnoticed
- Fixed the system prompt keeping the earlier model's instructions when the model was changed after `/context` but before the first message
- Fixed Claude sometimes replying to its commit attribution reminder and ending the turn early after the model changed mid-turn; it can still happen where managed settings set the PR attribution line
- Fixed Esc not ending an LSP tool call that was waiting for a slow or stuck language server
- Fixed LSP tool calls and diagnostics failing when several calls or edits arrived while a language server was still starting
- Fixed `/mcp` listing plugin servers as built-in: they now stand under "Plugin MCPs", `--mcp-config` and built-in servers under "Other MCPs", and a server's page names its plugin
- Fixed an "MCP server blocked by enterprise policy: easel" warning showing at every start when an MCP allowlist or denylist excludes the built-in chart tool, which stays blocked
- Fixed `/stats` counting new activity in UTC days instead of your local time zone
- Fixed `/ultrareview` failing or reviewing the wrong code after the shell moved into another repository: it now stops and names both folders
- Fixed Grep reporting no matches when the pattern held a line break without multiline mode; it now reports the rejected pattern
- Fixed Jupyter notebooks saved with a byte order mark being reported as invalid JSON by the Read and NotebookEdit tools
- Fixed link reference definitions being dropped from CLAUDE.md and memory files that contain an HTML comment
- Fixed running Monitors keeping the earlier conversation in memory until they end
- Fixed some Claude Desktop sessions on third-party providers, other than scheduled tasks, ending a turn with "Prompt is too long" when a PDF larger than the context window followed a long conversation
- Fixed the choice between two user or project agent files declaring the same name depending on the order the file search listed them
- Fixed `claude daemon logs` never exiting inside a git repository when there is no log file
- Fixed markdown hiding a character or two after bold or italic text when a backslash came before an emoji later in the paragraph
- Fixed Edit refusing some valid hook commands in Claude settings files
- Fixed `Read` with a page range showing both halves of a scanned two-page spread on each of its pages
- Fixed line breaks and class stereotypes missing from Mermaid diagrams in HTML artifacts
- Fixed the Project instructions picker in `/config` showing only one of its four choices in a 24-row fullscreen window
- Fixed a subagent's own subagents and forks running on the plan-mode model in plan mode under `opusplan` or `haiku`
- Fixed WebFetch page summaries ignoring the `/effort` level when a gateway refuses the small fast model
- Fixed `claude -p` on Google Cloud's Agent Platform ignoring `--settings '{"fastMode":true}'` when the model comes from `ANTHROPIC_MODEL` or a settings file; such runs now bill at the fast mode price
- Fixed startup under `forceLoginOrgUUID` being refused after one temporary server error or dropped connection
- Fixed `claude mcp remove` giving no way forward for a claude.ai connector: it now says to turn it off in /mcp or remove it on claude.ai
- Fixed the /mcp "Connect on claude.ai" check saying "not connected" when claude.ai has a connector at the server's URL without its query
- Fixed `/install-github-app` and `/design-login` showing a generic failure for an account on hold instead of the on-hold notice and appeal link
- Fixed a running MCP task being reported as stopped when you move a session to the background; the background session can now follow the task, but not if its server uses stdio or sets headers
- Fixed self-hosted runners ignoring a session until they exited, after its failure report was lost or the session was given back to the same runner
- Fixed self-hosted sessions losing the prompt cache and earlier thinking when the list of repositories a restart couldn't prepare changed
- Self-hosted runner: Fixed tool calls behind a permission prompt vanishing with no result when a new runner took over the prompt, in sessions with telemetry off
- Fixed resumed self-hosted runner sessions starting without their pushed work in large repositories when `--push-outcome-on-release` is set
- Fixed self-hosted runner sessions being shown as working when Claude Code hangs at every start and `--startup-timeout-min` is from 2 to about 6
- Fixed `pkill -f` in self-hosted runner sessions on Linux ending its own shell with exit code 144, or the runner (needs a `pkill` with `--ignore-ancestors`)
- Fixed scheduled tasks on self-hosted runners having no tool to notify their owner when telemetry is off or a third-party provider is used
- Self-hosted runner: Fixed one slow `spawn-runner` hook keeping the orchestrator from claiming sessions for its free slots; it now polls every 4 to 6 seconds while a slot is free
- Self-hosted runner: Fixed a 403, such as an IP allowlist's, logged as a bad secret or token: most such lines now lead with the server's reason, so update log alerts that match the old words
- Fixed self-hosted runners' warn mode for repository settings stopping at the first finding of most kinds: it now goes on, up to 50 for a session, and says if it stops early
- Self-hosted runner: Fixed runners that start on a full disk taking sessions and failing them; they now wait for room and exit 1 after a minute with no session, unless started from a work order
- Self-hosted runner: Fixed a failed start suggesting a retry when the runner's machine had no git credentials; the error now says whom to ask and what to do if the repository is wrong
- Fixed the self-hosted runner's `last_poll_age_seconds` reading 0 while the runner had never polled successfully
- Fixed the notice about a skipped scheduled task that names no organization: it now says to start Claude Code with `--resume`, because `/resume` inside a running session doesn't run the task
- Fixed `claude plugin validate` wrongly warning that a mod's `AbovePrompt` or `AbovePromptList` hook never runs in VS Code
- Fixed `/design-sync` deleting a file it had just uploaded when Claude Design stored that file under a changed name
- Reverted 2.1.329's removal of the automatic retry when `max_tokens` exceeds a model's or gateway's limit
- Improved the claude.ai sign-in link shown by /login, `claude auth login` and `claude setup-token`: it is now much shorter
- Windows: Improved Grep and Glob speed by no longer starting a console host for each built-in ripgrep search on a local path
- Improved the speed of file diffs
- Improved `/config` search: most settings whose name starts with what you type come first, "effort" finds Model, and "dark" or "light" finds Theme
- Improved `/resume`: sessions where you only opened a screen such as `/model` and left are no longer listed
- Improved Reconnect in `/mcp` and `/plugin`: a server's page now stays open, with the cause in view, when the server still fails or needs sign-in
- Improved the error on macOS when sandbox deny lists are too long: it now names the long lists and how to shorten them
- Improved `/plugin` in fullscreen mode: the page of a plugin with errors now starts with those errors
- Improved `/ultrareview`'s cost confirmation on Team and Enterprise plans: it now says how much of your monthly spend limit is left when that is less than a review usually costs
- Improved self-hosted runner sessions on Amazon Bedrock or Google Cloud's Agent Platform to say so when they start on another default model because your account refused the first
- Windows: Improved the error when a session's folder is on a drive Claude Code can't verify: it says why, and whether retrying can help
- Improved Code Mode: Claude is now told how to look at images and PDFs
- Improved Code Mode: after Esc, "Interrupted" now shows under the stopped command in place of a red error
- Improved Code Mode: the terminal freezes for far less time after a subagent's script makes thousands of tool calls
- Changed recurring scheduled tasks and `/loop` to run up to 30 days instead of 7 while their session keeps running, and say when they end; tasks made before this release still end at 7 days
- Changed more `rm` commands aimed at the root, home, a top-level folder or the working folder to ask for approval; where nobody can answer, they're refused
- Changed `deniedMcpServers` name entries to hide only the named claude.ai connector, not others at its URL; to block them all, deny its exact URL
- Changed `claude --teleport` in some setups to print the git commands for switching branch instead of running them; with `-p` it exits 1 until you switch
- Changed unrecognized model names containing "sonnet" or "haiku" to use the shorter system prompt, like other unrecognized names; `CLAUDE_CODE_SIMPLE_SYSTEM_PROMPT=0` gives every model the full one
- Changed skills that Claude runs with a `model` setting, other than `context: fork` skills, to leave subagents, forks, compaction and `/recap` on the session's model
- Changed a subagent's model fallback to carry over: agents with no model and forks it then starts run on the fallback, and the agents they start use its Bedrock region
- Self-hosted runner: Changed `spawn-runner` hooks to start while earlier ones still run, up to `--hook-concurrency` per orchestrator (4 by default); set it to 1 if yours can't run beside another
- Self-hosted runner: Changed Bash commands to skip the file diff when nothing needs it, so transcripts can lack it; set `bashEditDiffEnabled` to true in managed settings to get every diff
- Changed self-hosted runners to stop a session's start at once, without trying other runners, when a checkout hook exits with status 108
- Changed prompt hooks to accept model aliases such as `haiku` or `sonnet` in their `model` field
- Changed `/design-sync`'s fallback build of the reference Storybook to use only a Storybook installed in the project
- Changed subagent progress summaries in terminal sessions signed in to a Claude apps gateway to be written from short notes instead of the whole conversation, using far fewer tokens
- [VSCode] Added `/fork` to fork a conversation after its last reply (anthropics/claude-code#69272)
- [VSCode] Added `/workflows`, which opens the agent map with running workflows
- [VSCode] Added the `claudeCode.escapeStopsClaude` setting; turn it off so Escape does not stop Claude (anthropics/claude-code#91536)
- [VSCode] Added the `claudeCode.pinPrompt` setting to let your message scroll away instead of staying pinned
- [VSCode] Added the `claudeCode.contextUsageThreshold` setting for when the context indicator shows (anthropics/claude-code#93036)
- [VSCode] Added a `prompt` argument to the "Open in Side Bar" command for keybindings and extensions
- [VSCode] Added Move up and Move down to a session group's menu (anthropics/claude-code#98654)
- [VSCode] Fixed VS Code opening and focusing its terminal on every prompt of a connected terminal session
- [VSCode] Fixed copying a code block adding a trailing newline that ran the command on paste (anthropics/claude-code#96976)
- [VSCode] Fixed holding Enter on `/rewind` restoring files, and a double click on Remove or Delete removing a memory, MCP server or plugin marketplace, without confirmation
- [VSCode] Fixed Enter on a question card sending your earlier answer instead of picking the focused one, and arrow keys not working after an "Other" answer; answered questions reopen on your pick
- [VSCode] Fixed a held-down Enter key sending a half-written message or running a typed slash command
- [VSCode] Fixed Cmd+A, C, V, X and Z not working in the rename box and dialogs on macOS
- [VSCode] Fixed Ctrl+F and Ctrl+P not moving the caret in the message box on macOS
- [VSCode] Fixed the Accept and Reject buttons doing nothing on a proposed diff moved to a new window
- [VSCode] Fixed Accept and Reject Proposed Changes showing over the chat, the terminal tab and other files; they now show only on the proposed diff
- [VSCode] Fixed a slow-starting Claude tab taking the keyboard away from the file you had gone on typing in
- [VSCode] Fixed unsaved changes and new problems being missed on macOS and Linux for files whose path contains `#`, `?` or `%20`, such as a `C#` folder
- [VSCode] Fixed whole-line selections counting one line too many in the selection chip, in @-mentions and in what Claude is told, and file links leaving out the last line of a range
- [VSCode] Fixed a conversation forked in the panel re-running an old, unanswered prompt by itself after a window reload
- [VSCode] Fixed a forked conversation running the original conversation's `/loop` schedules a second time
- [VSCode] Fixed /clear giving no sign that the session still runs without a newly trusted folder's CLAUDE.md and settings
- [VSCode] Fixed dialogs closing, and losing typed text, when a text selection was dragged past their edge
- [VSCode] Fixed advisor calls showing as "Unsupported content type" (anthropics/claude-code#73499, anthropics/claude-code#64158, anthropics/claude-code#90471, anthropics/claude-code#73637)
- [VSCode] Fixed the session list showing no status for the sidebar chat's session (anthropics/claude-code#93898)
- [VSCode] Fixed the plan preview's Add Comment button vanishing after a fast double click on a word
- [VSCode] Fixed long lines cut off in the Edit Notebook Cell row, permission rules squeezed in a narrow panel, hard-to-see question card marks, and menus moving the chat after a declined trust prompt
- [VSCode] Fixed signing in to an account on hold showing a generic failure instead of the on-hold notice and appeal link

## 2.1.329

- Added a trust dialog warning that says where a folder's hooks are declared
- Added a warning in the conversation, in Claude Desktop and other non-interactive hosts, when hooks in managed settings fail to load
- Added this session's scheduled tasks, `/loop` wakeups, the goal and this conversation's forks to `/tasks`; x stops one after asking
- Added a "Server message" row to a server's page in `/mcp` that shows the JSON-RPC error message of a remote HTTP MCP server that refuses the connection
- Added a "Marketplace auto-update" row to `/status` that names managed marketplaces that get no automatic updates, and why
- Added support for turning on Code Mode while OpenTelemetry events and metrics are enabled; each tool call the code makes sends its events; tracing still keeps it off
- Fixed `~/.claude.json` sometimes being reset to defaults when a network stall or file lock made it unreadable and cleared during a save
- Fixed repeated sign-outs on macOS when Claude Code could read the Keychain but not save to it. That session now stops at expiry and says why, and other sessions stay signed in
- Fixed `/terminal-setup` corrupting VS Code settings or keybindings files around block comments, and reporting success while losing the Shift+Enter binding where keybindings.json has an unclosed string
- Fixed files accepted through the IDE diff being saved without their last newline, and losing their byte order mark (BOM) when an edit was accepted by saving the diff in VS Code
- Fixed picking a cloud session in `/teleport` replacing your open conversation: the pick now starts a new session, as `/clear` does, and `/resume` brings the old one back
- Fixed `/usage-credits` asking Pro and Max users to log in again after opening the browser, and the link disappearing after 8 seconds if the browser doesn't open and a task stops for usage credits
- Fixed `/usage` saying usage credits are off when they had run out or reached the monthly limit, and `/model` not telling Pro and Max users when that limit blocks a model that runs on usage credits
- Fixed the spend limit menu showing your spend as your monthly limit and wrapping its rows under the pointer in narrow windows
- Fixed a status line script that prints without end freezing the prompt and using gigabytes of memory
- Fixed an empty, frozen screen after approving managed settings while the --resume picker, the trust dialog or another set-up screen was waiting
- Fixed choosing Default in `/model` replacing your saved model with your organization's default when the Default row already showed your saved model
- Fixed an MCP server being signed in again after you cleared its authentication while a token refresh was running
- Fixed background MCP tasks that stalled after a slow reconnect: Claude Code now reconnects most HTTP MCP servers by itself when one is left on an older protocol version
- Fixed PDFs, images and `.docx`, `.xlsx` or `.pptx` files that MCP servers or websites send as `application/octet-stream` being saved as .bin, which kept Claude from reading the PDFs and images
- Fixed `/code-review <pr number>` sometimes reviewing the checked-out branch instead of the pull request without saying so: it now reads the pull request with `gh pr diff`, or says when it can't
- Fixed `/code-review` stopping at a permission prompt, on most models, to look for a `~/.claude/CLAUDE.md` that doesn't exist
- Self-hosted runner: Fixed `--push-outcome-on-release` sometimes deleting a session's branch on the git host
- Fixed Code Mode hiding a script's finished edits and the stopped command after Esc, and losing them on exit
- Fixed a runaway loop in Code Mode filling the machine's memory; it is now stopped at a limit
- Fixed a background agent running on when it was stopped while it was being resumed
- Fixed background shell commands using memory for the earlier conversation until they exit
- Fixed Remote Control using memory for the earlier conversation after a compaction or `/clear` in sessions run by Claude Desktop, IDEs or the SDK
- Fixed Stop not ending a request in Claude Desktop sessions on Bedrock while it waits on a hung AWS credential_process or sign-in call
- Fixed Claude sometimes failing to send you a file on its first try on Opus 4.8 and Opus 5
- Fixed Claude not being told that a connected MCP server's tools could not be loaded, and taking it for a server with no tools, in sessions with tool search
- Fixed `claude mcp login` and `/mcp` saying a service doesn't accept sign-ins from Claude Code when the service's client registration had been retired (HTTP 410 Gone)
- Fixed another case of claude.ai-synced plugin hooks failing with "Plugin directory does not exist" while a session was still running on macOS
- Fixed auto mode asking for manual approval to `rm` a symlink that points outside the working directory or at itself
- Fixed `/sandbox` on Linux listing `allowUnixSockets` entries as allowed: they don't open those sockets there, and `/sandbox` now says so
- Fixed pressing Esc twice to clear a mistyped code ending the sign-in in `/install-github-app`
- Remote Control: Fixed sessions going back to their first effort level after a restart while the app still showed the level you picked (not yet for sessions that start in Ultracode)
- Fixed a removed plugin's MCP server staying connected in headless sessions after `reload_plugins` or when the account's plugin list drops it
- Fixed the Claude Docs connector's tools going missing when a plugin or MCP server at the same address failed to connect, and its error wrongly suggesting `/login`
- Fixed a new skills, commands or agents folder being missed when `--add-dir` names the working directory or Claude Code starts in the home folder
- Fixed sessions started from a pre-warmed process ignoring the `autoCompactWindow` setting in the project's `.claude/settings.json`
- Fixed `CLAUDE_AUTOCOMPACT_PCT_OVERRIDE` staying in effect in a running session after it is removed from settings.json
- Fixed the Agent tool's `effort` parameter being ignored for named teammates in agent teams
- Fixed `/auto-mode-setup` ignoring recent auto mode denials when it scans a project for rules to suggest; it may now offer allow rules from them, and you review each before it's saved
- Fixed a false "Couldn't save this change" warning after adding a permission rule or directory in a subfolder or worktree whose own `.claude/settings.local.json` is unreadable or malformed
- Fixed cloud sessions telling Claude to run a network proxy check after a failed request, which auto mode then blocked
- Fixed headless rewind and fork going ahead while a message sent right after a model change still waited on it
- Fixed Claude not being told when a background task was stopped while a cloud session was restarting
- Fixed `/team-onboarding` reporting a guide as shared on Team and Enterprise plans when the server refused the upload
- Fixed panels and questions being cut off at the prompt in fullscreen, `/help`, history search and the background tasks list losing rows or titles in short windows, and tables wrapping in dialogs
- Fixed resumed sessions showing "Rejected" or "Declined" for edits, questions and plans that were cut off when the session ended
- Fixed `/passes` showing the wrong number of passes after a server error, and offering usage credits for sharing when no guest passes are left
- Fixed `claude --help` output being cut short when piped to another program
- Fixed `/terminal-setup` turning on "Use Option as Meta key" in Terminal.app on macOS 27, and tips there suggesting Option+Enter instead of Shift+Enter
- Self-hosted runner: Fixed setup failing on Git LFS repositories cloned through Anthropic-managed git; sessions now start on pointer files, and `git lfs pull` fetches the content
- Fixed sessions on self-hosted environments not starting from a git remote with an SSH host alias, GitHub SSH certificates or a GHE.com SSH user; an unresolved alias's error gives two git commands
- Fixed remote MCP servers in self-hosted runner sessions staying without tools, or (over https) disconnected, after a timeout or network error
- Fixed self-hosted runner sessions being shown as having stopped responding while Claude Code was still starting
- Fixed Code Mode keeping in memory every large text file that code read, and memory growing each time a background subagent was woken
- Fixed Code Mode stopping a script at its ten-minute limit while an MCP form, an MCP link prompt or a prompt that always asks was waiting for an answer
- Fixed Code Mode scripts receiving a "moved to the background" message as data from most MCP calls over two minutes: the script now waits up to ten minutes, then gets an error
- Fixed mods that list only some tools silently turning Code Mode off; such a mod no longer keeps it off, so use managed settings for that
- Fixed Code Mode ignoring an MCP tool's request to end the turn when the tool was called from a script that Claude waits for
- Fixed a Code Mode script's `let x;` keeping the value that an earlier script gave `x`
- Fixed a Code Mode script's call with no argument failing with a missing-parameter error on tools that need none
- Fixed Code Mode scripts losing access to tools through `tools` in sessions with more than 4,096 tools
- Fixed the `/code-review` findings card often showing "high" for a review that ran at medium, on most models
- Fixed key hints in permission prompts, questions, `/model` and `/rewind` ignoring `keybindings.json`
- Fixed auto-scroll, the PR status badge, the auto-compact warning and the ultracode tag not following the `/config` switches that control them in a running session
- Fixed a custom cancel key not working in `/add-dir`, `/tui` feedback and the save-workflow form
- Fixed arrow keys in the save-workflow form moving the selection in the workflow view behind it
- Fixed `/config` saying nothing, or "dismissed", after changing many settings
- Fixed Read and @-mentions showing one line too many for files that end in a newline
- Fixed `/status` not naming the model that opusplan and haiku use in plan mode
- Fixed `claude doctor` advising a Keychain unlock inside a macOS sandbox, where unlocking can't help
- Fixed the "Jump to bottom" pill staying hidden after copying text and scrolling away, the row under it going blank when its label changed, and quick PageUp presses scrolling too far in fullscreen
- Fixed a screen update sometimes being skipped when memory is low
- Fixed long code blocks losing a blank line and repeating another in scrollback
- Fixed prompt suggestions sometimes showing placeholder text such as `_(no suggestion)_`
- Fixed the line about earlier messages on resume blaming a damaged file when the file was intact
- Fixed characters disappearing from the prompt when its text held a color code that sets several styles and a keyword or command was highlighted
- Fixed `/rename` and `UserPromptSubmit` hook titles in `claude remote-control` sessions not showing on claude.ai and mobile
- Fixed the Remote Control diff listing a file twice when the branch renamed it and it was then edited
- Improved the automatic clean-up of old sessions on computers with managed settings
- Improved `/tui` and other in-place restarts to wait briefly for a login refresh, so they are less likely to sign you out
- Improved memory use in long sessions that edit many files, and in long Claude Desktop sessions on macOS and Linux with many large MCP tool results
- Windows: Improved start-up and the first search on PCs where Claude Code's search program starts slowly
- Improved auto mode's handling of a short reply such as "yes" to Claude's question when telemetry is off, behind a gateway to the Anthropic API, or on Microsoft Foundry
- Improved memory use of idle Claude Desktop and SDK sessions after a long turn, and after `--resume` or `--continue` of a session that holds screenshots or large tool results
- Improved how fast a Claude Desktop Code session with Remote Control on is ready for the next message after an answer
- Improved cloud sessions to retry plugins that failed to download at startup
- Improved Code Mode: the terminal freezes for far less time after a script makes thousands of tool calls
- Improved Code Mode: after starting a subagent, Claude now gets the same guidance on waiting as outside Code Mode
- Updated computer use on macOS to newer safety rules, so some actions are refused and some apps have less access
- Changed saved scheduled tasks: in new signed-in sessions, most saved by earlier versions need scheduling again, though `--resume` of their own session still runs them
- Changed `/code-review` with no target on most models to review the whole branch against the default branch, and fixed it losing the diff on multi-commit branches
- Changed auto mode to run `git status` less often so most requests wait less in large repositories; a git command that discards changes may be blocked until the working tree is checked
- Changed `/code-review <pr number> --fix`, and `/code-review` given a pull request URL, to stop without reviewing when `gh pr diff` is refused or fails
- Changed 'Exit and stop tasks' to end this session's scheduled tasks so they don't run again on resume, unless you exit while Claude is responding
- Changed some teammate panes to start through /bin/sh, so they may not read shell start-up files
- Changed computer use on macOS to give up on an app launch that has not finished after 30 seconds
- Gateway: Changed the start-up warning shown while `access_control.allow_cidrs` is empty to a notice at every start, boxed in text logs: never expose the gateway to the public internet
- Self-hosted runner: Changed a second host name's clone of the same owner/name to go under `_repos/clones/<host>/` in the base folder; no clone moves
- Self-hosted runner: Changed repositories with unusual characters in their address path to clone anew in a new folder; rules and volumes naming the old one stop applying, and the old clone stays put
- Self-hosted runner: Changed `--repository-folder` to take most folders in the base folder at `--capacity 1` (above 1, one there stops start-up); another repository's session overlapping one is refused
- Changed Code Mode so a PreToolUse hook that errors no longer refuses a script's tool call, as outside Code Mode; set `"onFailure": "block"` on a command, HTTP or MCP tool hook that must refuse
- Changed Code Mode to refuse a script's read of a line range over 256 MiB, which could use gigabytes of memory, and fixed reads of very long lines timing out
- Changed Code Mode to also start when telemetry, nonessential traffic or feature flags are turned off; an administrator can keep it off in managed settings
- Changed Code Mode to run a script that declares its own `log`, `preview` or `sleep`, which it used to refuse
- Changed macOS login renewal to test the Keychain with a `Claude Code-write-check` item
- Changed the `/tasks` header and the footer's background count to one number covering shells, monitors, MCP calls, agents, workflows and scheduled tasks
- Changed Stop and SubagentStop hooks to list a Monitor's script as `monitor`, not `shell`, in `background_tasks`
- Removed 2.1.326's automatic retry at the limit named in a `max_tokens` error; behind a gateway whose model takes fewer output tokens, set `CLAUDE_CODE_MAX_OUTPUT_TOKENS` to that limit
- [VSCode] Added a line above the message box after you decline the trust prompt, with Review trust to bring the prompt back without reloading the window
- [VSCode] Fixed being signed out of Claude Code in every window and terminal when the sign-in server took 10 to 30 seconds to answer the extension's token refresh
- [VSCode] Fixed keys pressed while an input method (IME) is composing moving focus on or declining a permission prompt, running menu rows and closing dialogs (anthropics/claude-code#106358)
- [VSCode] Fixed the permission prompt for Bash, Edit, Write and other built-in tools not showing why a safety check asks
- [VSCode] Fixed a half-written plan comment being lost or moved to another passage, and an input method's Enter sending the comment, ending a session rename or picking an @-mentioned file
- [VSCode] Fixed the limit banner not saying when usage credits are in use, and the session survey covering that banner and the usage credits card
- [VSCode] Fixed screen readers not announcing a permission request that arrived while the Account & Usage dialog was open until that dialog was closed
- [VSCode] Fixed a proposed-edit diff tab staying open, with an Accept button that did nothing, after its terminal Claude Code session disconnected
- [VSCode] Fixed short tool inputs and outputs cut off at the panel's edge with no way to read the rest (they now open in an editor tab), and dragging to select text also opening one
- [VSCode] Fixed the Up key putting an earlier message over text that an input method (IME) is composing in the message box (anthropics/claude-code#101294)
- [VSCode] Fixed dropping an Explorer folder onto the chat inserting nothing on VS Code 1.103 to 1.139 or in a floating chat window, and the drop highlight vanishing with a false "Hold Shift" hint
- [VSCode] Fixed a permission prompt moving keyboard focus away from the details you were scrolling as its buttons switched on
- [VSCode] Fixed file links in a Claude tab opening in another editor group when `claudeCode.lockEditorGroups` is off (anthropics/claude-code#108884)
- [VSCode] Fixed ranges written with a single tilde (`3~5 … 7~10`) losing their tildes and showing struck-through text between them; only `~~text~~` is struck through now
- [VSCode] Fixed dictation errors wrapping into a narrow column, the spinner turning while a question card waits, and a NUL symbol after each letter in the output of a failed UTF-16 command
- [VSCode] Changed Down to stop at the last item of a permission prompt instead of wrapping to Yes
- [VSCode] Changed command output to show hidden characters and control sequences other than plain colors as symbols, so Persian, Khmer, Lao, Sinhala and Malayalam text can look broken or out of order

## 2.1.328

- Added auto mode for Claude Opus 4.6 and Sonnet 4.6 on Amazon Bedrock, Google Cloud's Agent Platform, Microsoft Foundry and Claude apps gateway; interactive sessions with no permission mode start in it
- Added `"onFailure": "block"` for `mcp_tool` hooks, as for command and HTTP hooks: a hook whose call fails blocks the action
- Added a warning when a message from a session that skips permission prompts may be held and dropped by a cloud session
- Added a notice in `/status` and `claude doctor` when an OpenTelemetry exporter has no endpoint and its data would likely be lost
- Added `CLAUDE_CODE_DISABLE_DEFERRED_TOOL_RESUME`, which lets a host stop `claude -p --resume` and `--continue` from running a tool call that a hook deferred
- Added support for apps that embed Claude Code to switch on the policy plugin's `allowManagedModsOnly` option; an admin's managed settings still win
- Added a startup warning to the Claude apps gateway when a policy's `maxEffortLevel` is not a valid effort level
- Self-hosted runner: Added `--repository-folder` to name the folder that sessions use for a repository at `--capacity 1`, in place of its path under the base folder, which can't be a symbolic link
- Self-hosted runner: Added a start-up warning when the host's settings.json sets a default permission mode that sessions ignore
- Self-hosted runner: Added `--hook-label` to `claude self-hosted-runner orchestrator`, to hand chosen session labels to the `spawn-runner` hook
- Self-hosted runner: Added `--metadata key=value` to `claude --environment`, to label a session for the `spawn-runner` hook
- Self-hosted runner: Added `claude_code_self_hosted_orchestrator_session_queue_wait_by_reason_seconds` to the orchestrator's `/metrics`, so a re-opened session's wait can be told from a new one's
- Self-hosted runner: Added an orchestrator metric, `claude_code_self_hosted_orchestrator_sessions_given_up_total`, that counts by cause how often Anthropic gave up starting a runner for a session
- Fixed Bash commands in zsh stopping with a "not found" error at a word that starts with `=`, such as `echo ====` or `[ a == b ]`; `=cmd` no longer expands to a command's path
- Fixed automatic compaction reusing the session's earlier system prompt instead of rebuilding it the way `/compact` does
- Fixed markdown rendering freezing on some very long or malformed input
- Fixed rare screen freezes
- Fixed Esc often being lost at a permission prompt or question when you typed straight after it; in terminals that send Alt as Esc and a key, an unused Alt or Option key now declines there
- Fixed a paste or a terminal's reply being typed into the prompt when a slow connection cut it in two
- Fixed saving a scheduled task erasing the project's other saved tasks when the scheduled tasks file can't be read, on third-party providers or with telemetry or feature flags turned off
- Fixed a scheduled task with a typo in the project's scheduled tasks file being deleted the next time that file was saved
- Fixed a case where a resumed cloud session could lose its compaction summary or recent messages when a message was saved late
- Fixed the token counts on the spinner and for subagents counting a retried reply twice, missing replies that were not streamed, and standing still while Claude thinks
- Fixed the error shown when usage credits run out mid-response, which named a rate limit
- Fixed auto mode failing every turn outside Claude Desktop with `CLAUDE_CODE_DISABLE_EXPERIMENTAL_BETAS` set behind a gateway rejecting betas, on Bedrock, Agent Platform, Foundry or Claude apps gateway
- Fixed `CLAUDE_STREAM_IDLE_TIMEOUT_MS` not lengthening the 5-minute connection limit on gateways, custom base URLs and cloud providers
- Fixed some Claude Desktop sessions on third-party providers, other than scheduled tasks, ending for good with "Prompt is too long" after large tool results; the largest are now left out
- Fixed MCP tools whose input schema starts with `anyOf`, `oneOf` or `allOf` going missing on third-party providers or with telemetry or feature flags turned off
- Fixed an MCP tool with an invalid input schema failing requests on third-party providers or with telemetry or feature flags turned off; the tool is now left out and Claude is told why
- Fixed effort being turned off for a subagent's model for the session if Bedrock, Google Cloud's Agent Platform or Foundry refused its progress summary's effort setting (regression in 2.1.327)
- Fixed Code Mode stopping a script when a permission prompt outside auto or bypass mode, a plan approval or a question stayed open for ten minutes
- Fixed Code Mode scripts in auto and bypass-permissions modes failing to call an MCP server that had connected while the previous script was running
- Fixed Code Mode scripts not running in the background in auto or bypass permissions mode in a session chosen in the `claude --resume` picker
- Fixed Code Mode losing a loaded skill, hook context or a note typed with a permission approval when resuming a session in which one reply ran several scripts
- Fixed Claude not being told that a Code Mode script was cut off when the session was resumed from the picker or in a mode that asks for permission
- Fixed Code Mode silently using `undefined` for top-level variables that an earlier failed script never set
- Fixed Code Mode scripts not being told when a failing command's long output was cut
- Fixed Code Mode refusing valid scripts that start with a `{` block
- Fixed Code Mode refusing scripts that use both a top-level `await` and a top-level `return`
- Fixed an @-mentioned small file not being attached in Code Mode after a script had read or written it
- Fixed Code Mode offering `write()` and `edit()` to read-only subagents that can't call them
- Fixed Claude starting a turn by itself in Code Mode when Esc was followed by a command such as `/model`
- Fixed Claude in Code Mode not being told to run workflows only when you ask, or the workflow size you set in `/config`
- Fixed Remote Control repeating the same disconnect message, and telling you to retry a session that can't reconnect
- Fixed a waiting permission prompt being lost, and its answer ignored, when a remote session restarted while the service was slow
- Fixed cloud sessions resuming a cleared conversation after a rewind followed by `/clear`
- Fixed a remote session losing a turn's tool calls and results when its runner or worker was lost after a dropped model stream had been retried
- Fixed cloud and Remote Control sessions that just started, or have an @ in their title, being unreachable in cross-session messaging from a session with Remote Control on
- Fixed Claude being told that cloud sessions can never reply; it now learns when a reply can come and how else to get the result
- Fixed `/diff`, the Changes pane of Remote Control sessions and the diff beside an edit leaving out committed work after a command moved into another repository
- Fixed Remote Control not showing a running workflow's agents when a session run by an IDE extension or other SDK app is opened over an hour after the workflow last made progress
- Remote Control: Fixed an idle Desktop or VS Code session showing as running after Remote Control is turned on
- Fixed the model saying background agents were still running after an SDK interrupt had stopped them
- Fixed Send now in the desktop app and SDK hosts telling Claude that a stopped web search found no results
- Fixed Cmd+letter being typed into the prompt in terminals that report Cmd
- Fixed Ctrl+click opening a link twice in GNOME Terminal, side mouse buttons acting as clicks, and the first wheel notch in the other direction being ignored after a pause, in fullscreen mode
- Fixed Shift+Enter in Konsole outside tmux and ssh, and Alt shortcuts on non-Latin keyboard layouts in terminals that speak the kitty keyboard protocol
- Linux: Fixed pasting in other apps freezing while Claude Code is suspended with Ctrl+Z, when `xclip` or `wl-copy` is installed
- Linux: Fixed Ctrl+V missing the clipboard image, pasting an old one or hanging
- Fixed text copied in fullscreen mode including the quote bar, losing spaces at line wraps when a drag scrolled upward, or missing words under the "Jump to bottom" pill
- Fixed an image path pasted into a `!` command becoming an attachment
- Fixed Ctrl+C showing no exit warning while the `?` shortcuts list is open
- Fixed Ctrl+R search in fullscreen mode and the `/theme` color editor picking the wrong row when keys arrive together, and keys being dropped there and in the search of `/config` and `/plugin`
- Fixed wrong or missing colors inside GNU screen
- Fixed many background notifications cutting into the top border of open dialogs in fullscreen mode
- Fixed a message to a background agent showing a long file path in place of a pasted image
- Fixed `/goal` removing a skill's Stop hook, or ending early on another hook's result, when both had the same wording
- Fixed `/bug` saying cancelled after the report was sent
- Fixed Esc not dismissing the transcript share question for Pro and Max users
- Fixed `/hooks` losing your place when going back
- Fixed `/export` writing a file named `.txt` when the name was left empty
- Fixed `/terminal-setup` in Zed replacing a symlinked `keymap.json` with a plain file
- Fixed `/install-github-app` adding a code review workflow when asked to update the existing workflow file
- Fixed `/plugin` reopening a skill, or closing the open page, when a slow save or removal finished after you went back
- Fixed `/plugin` asking to uninstall the wrong plugin, or ignoring Esc, after leaving a plugin while a change was still running
- Fixed typing and arrow keys not working on the `/plugin` Installed tab after a search with no results or a click on the tab row
- Fixed holding Enter in `/plugin` turning off several installed plugins
- Fixed the `/usage` plugin total stopping at 2,000 tokens on 1M context models, and low token estimates in `/usage` and `/plugin` when no model is picked
- Fixed Esc on the Bedrock access keys step closing `/login` instead of going back
- Fixed `/exit` and Ctrl+D describing running work differently, and `/exit` warning about a workflow that had stopped
- Fixed Claude calling an artifact private after reading one in a shared folder or publishing to another organization's, and saying only named people can open one when its folder's people can too
- Fixed a plugin's toast sometimes showing another plugin's text
- Fixed a mod saved just after a turn began sometimes reloading mid-turn instead of at the turn's end
- Fixed one malformed `OTEL_RESOURCE_ATTRIBUTES` entry dropping the variable's other labels from metric points, events, and spans. Now only that entry is left off
- Fixed agent hooks running past their timeout while compacting after a request was refused as too large
- Fixed a crash at startup when `FORCE_COLOR` is set to a negative number
- Fixed a crash in secret masking when the machine is almost out of memory
- Fixed the Bash sandbox on Linux renaming `.git/HEAD` after each command when the branch name is not valid UTF-8
- Self-hosted runner: Fixed all running sessions being stopped when a proxy or web filter answered a poll with HTTP 200 and a body such as `{}`; the runner now retries such a poll
- Self-hosted runner: Fixed deletion of a kept clone's objects or refs, and of commits that existed only there, after a temporary disk error; that start now fails instead
- Fixed self-hosted runners stopping when their token ran out on a host whose clock is slow or was set back
- Self-hosted runner: Fixed sessions with Anthropic-managed git losing git access to GitHub after a script or hook in the session ran `claude` again
- Fixed self-hosted runners with Anthropic-managed git being unable to fetch or push where the machine's git config sets `http.proactiveAuth`
- Self-hosted runner: Fixed a runner that exited without telling the server when setup failed after it had registered; it now deregisters with a reason, and an on-demand runner reports the failed start
- Self-hosted runner: Fixed archiving or requeueing a session not taking effect while it waited for another session to prepare the same repository (`--capacity` above 1)
- Self-hosted runner: Fixed a session with a damaged `.claude.json` failing every later start under `--trust-workspace false`; it now starts on defaults, with MCP servers turned off there on again
- Self-hosted runner: Fixed a failed start's message losing the words that say what failed when a checkout hook or git printed a lot
- Fixed the self-hosted runner skipping its post-session hook when a disk stalled for a few seconds; on a dead disk a session's end can take 25 seconds longer by default
- Fixed self-hosted runners: a session that resumes in a new Claude config directory no longer loses its task list
- Fixed Claude not being told when a self-hosted session starts without one of its repositories, and why
- Self-hosted runner: Fixed `--correlation-id` of `claude --environment` not reaching the `spawn-runner` hook
- Fixed the self-hosted runner setup wizard's key rotation advice, which now warns that revoking a key stops the sessions running under it
- Improved `claude -p` and SDK sessions to fetch managed-settings plugins that have their own git repository, in the background, for a later session
- Improved how soon managed-settings plugins from a git marketplace load on a fresh machine in `claude -p`, SDK and Claude Desktop sessions; a short run may exit up to 30 seconds later
- Improved the time to resume large sessions
- Improved memory use when resuming a session with many images
- Improved memory use and response time in long SDK and desktop sessions that run slow commands or tools
- Improved Code Mode's speed in auto and bypass-permissions modes by removing a 0.75 second pause after most scripts
- Improved prompt caching for new Code Mode sessions that have MCP servers, and Claude is now told when a server is still connecting and when the list of servers changes
- Improved Code Mode's token use with shorter tool descriptions
- Improved Code Mode to show the command a script is running, and its output, while it runs
- Improved Code Mode edits: an edit that changes nothing no longer stops a script, and Claude is told where a failed edit matches or comes closest
- Improved Code Mode: Claude is now told which tool calls were still running when a script failed
- Improved how Claude starts dev servers in Code Mode's auto and bypass modes: Claude is told to run them as background tasks that show in `/tasks`
- Windows: Improved Code Mode by telling Claude that scripts' shell commands run in Git Bash and that PowerShell aliases run instead of functions with the same name
- Improved starting several in-process teammates at once: far fewer now fail with "Lock file is already being held"
- Improved the computer use approval dialog: it now shows each app's level of access and plainer warnings
- Improved cross-session messaging: Claude now explains that Remote Control is off when a cloud session or another computer is not listed
- Improved `claude -p` text output to say on stderr when a message from another session is held or dropped, and how to allow it
- Improved Claude's answers on who can open an artifact it published: Claude is now told to check the artifact again instead of repeating the last publish's answer
- Improved resumed self-hosted runner sessions: Claude now checks whether its earlier work is still there, and says what is missing
- Changed plan mode and Bash prompts for Opus 4.6 and Sonnet 4.6 on third-party providers to use and offer auto mode, as on newer models; `disableAutoMode` turns both off
- Changed Code Mode to no longer run UserPromptSubmit hooks, managed ones included, on scripts' output; to redact that output, use a PostToolUse hook with `updatedToolOutput`
- Changed `/code-review` on most models to report only bugs and CLAUDE.md violations; run `/simplify` for reuse, simplification and efficiency cleanups
- Changed `/code-review` to mark each finding Important, Pre-existing or Nit on most models, and to end each summary with a suggested fix; a clean review's list now reads "Code review found no issues."
- Changed `deniedMcpServers` entries of the form `claude.ai <name>` to apply to that connector in cloud and self-hosted runner sessions too
- Changed managed `PostToolUse` hooks to no longer fire for calls refused before they ran: no log entry, rewrite, block or stop there; `PostToolBatch` gets most, not marked as refused
- Changed `/bug` to ask Yes or No before sending, so repeated Enters no longer send a report or open GitHub
- Changed subagents in `claude -p`, the Agent SDK, desktop and VS Code to wait for their own subagents by default when `CLAUDE_CODE_FORK_SUBAGENT=0` is set
- Changed `claude -p` with `CLAUDE_CODE_FORK_SUBAGENT=0` to count a background subagent and those it waits for against one 10-minute wait; raise `CLAUDE_CODE_PRINT_BG_WAIT_CEILING_MS` for longer chains
- Changed a shell command rewritten by a PermissionRequest hook to a sandbox-excluded command to run outside the sandbox
- Changed the Claude in Chrome welcome screen and `/chrome` to say that Claude Code asks before Claude acts on a site, unless your permission mode or a rule in `/permissions` answers
- Changed Claude Desktop and Agent SDK sessions on third-party providers or with telemetry or feature flags off to end the turn when closed with a question open, instead of continuing without an answer
- Changed pasted text to be marked for Claude as pasted, on third-party providers or with telemetry or feature flags turned off
- Changed subagent progress summaries in terminal sessions on the Anthropic API to be written by the default small fast model from short notes, also with telemetry off, using far fewer tokens
- Changed how a sandbox that can't start is reported, unless `sandbox.failIfUnavailable` is set: the next sandboxed Bash command is refused and says that the sandbox is off for the session
- Changed `/list-agents` to show its list to you alone; Claude lists sessions itself when needed
- Self-hosted runner: Changed the built-in `gh api` to be off by default where settings guard Claude's GitHub tools by name; `--use-anthropic-gh true` turns it on
- Self-hosted runner: Changed a `claude` that a wrapper script runs before the session's own `claude` is up, or after it has ended, to have no Anthropic-managed git
- Self-hosted runner: Changed `CLAUDE_RUNNER_SESSION_UUID` and `CLAUDE_CODE_REMOTE_SESSION_UUID` to both be set for the session and its `checkout`, `post-session` and `spawn-runner` hooks
- Changed self-hosted runners at `--capacity 1` to refuse a session earlier when the path of a repository it pushes to is a symbolic link
- [VSCode] Added a notice when a message from another session is held, with a link to the settings file that can allow it
- [VSCode] Fixed the permission prompt cutting off its No button, reply field or title when the panel is low or a command, URL or description is long
- [VSCode] Fixed failed or blocked tool calls showing no reason or a reason cut short, and Glob and Grep counting an error as results

## 2.1.327

- Added a confirmation before `/install-github-app` changes a repository
- Added `claude mcp add-json <name> -` to read the server's JSON from stdin, so tokens can stay off the command line; not available inside a Claude Code session
- Added a line when a resumed session's earlier messages can't be loaded
- Added a list in `/status` of broken agent, skill, command and output style files, keybinding errors, an unavailable sandbox, ignored permission settings and hook matchers that never match
- Added a note in `/config` when other settings override a row
- Added `x-claude-code-managed-settings-checksum` to the gateway hint headers; sent where managed settings set `CLAUDE_CODE_GATEWAY_HINT_HEADERS=1`, including where they already do
- Added support for naming a session's billing group with the `attributionProject` setting, for Claude apps gateways that set `admin.billing_group_tag`
- Added `/tui classic` as the name for the non-fullscreen renderer; `/tui default` still works
- Remote Control: Fixed stopping the server in worktree mode deleting a running session's git-ignored files, such as `.env`
- Fixed self-hosted runners with `--use-anthropic-git-proxy` deleting a non-empty directory named by `GIT_CONFIG_GLOBAL` at startup: the runner now keeps it, ignores the variable and warns
- Fixed `claude mcp add` and `claude mcp remove` with project scope deleting other top-level keys from `.mcp.json`, such as `$schema` or another tool's `servers`
- Fixed `/export` overwriting an existing file without asking: the dialog now asks, and `/export <name>` keeps the file and says to run `/export`
- Fixed a command you had allowed still running after you pressed Stop, when the approval arrived after a restart, in cloud and self-hosted runner sessions with no feature flags loaded
- Fixed Enter closing `/teleport`'s load error screen
- Fixed a click followed by Enter in `/plugin` installing or disabling a plugin
- Fixed a half-typed `!` command running on an extra Enter after the usage limit menu
- Fixed some `--disallowedTools` rules with parentheses in their content
- Fixed auto mode ignoring some wildcard PowerShell allow rules that name a script with `.\`, such as `PowerShell(.\scripts\build.ps1 *)`
- Fixed a running Code Mode script in auto mode getting permission prompts and denials once Claude started a second script that auto mode also allowed
- Changed some pre-started background sessions to be discarded after an account change
- Changed a workflow paused at a usage limit in the terminal to stay paused after a login, until the earlier login returns or you type a prompt
- Fixed a nested `claude` with its own token being refused by `forceLoginOrgUUID`: commands that don't get the session's token no longer get its `CLAUDE_CODE_OAUTH_SCOPES`; set it on any that need it
- Fixed headless sessions losing stored messages on resume when a message was sent again with the same UUID after the process was killed
- Fixed cases where a session resumed after an empty reply or a killed command lost an answer, or brought back a rewound prompt, after another crash or a move to the background
- Fixed a remote session forgetting messages sent after Stop was pressed during a restart, if Claude Code then crashed
- Fixed tasks created after `/clear` being lost, and cleared tasks coming back, when a cloud or self-hosted runner session with no feature flags loaded resumed later
- Fixed a compaction right after a reply cut at the output token limit losing that reply's tool call and its result
- Fixed a settings change from `/config` and similar commands failing to save with no warning; a line under the prompt now says so
- Fixed `/rewind` closing without a word when some files could not be restored
- Fixed pasted images being dropped when the prompt starts with a file path such as `/tmp/a.txt`
- Fixed agents passed with `--agents` being lost once plugins loaded or reloaded
- Fixed a plugin's agent being dropped when resuming a session from the `--resume` picker
- Fixed Claude Code refusing to start when `https_proxy` or `HTTPS_PROXY` is a bare `host:port` and neither its input nor its output is a terminal (the desktop app, an SDK, cron)
- Fixed Claude Code on Linux sometimes returning to the shell while restarting itself at startup, such as after the first sign-in to a Claude apps gateway or when turning on Code Mode
- Fixed `claude -p` hanging before its first request when the fetch of a model's settings stalled, such as at a proxy; it now goes on without them after 10 seconds
- Fixed the screen staying blank or frozen after a brief out-of-memory error
- Fixed a rare display fault that could freeze the screen or end the session
- Fixed cloud sessions breaking when a program left thousands of connections open to the session's network proxy
- Fixed a turn hanging when a mod's `$.model.complete` or `$.model.classify` call met a usage limit: the call now gets the API's error at once; mods should handle that error
- Fixed stalls on a compaction reply with thousands of unclosed tags and on some very long WebFetch URLs; WebFetch now refuses a URL over 2,000 characters before any permission prompt
- Fixed a message with thousands of `@` mentions stalling before Claude replies; only the first 100 mentions are now looked up as files
- Fixed the prompt freezing after rejecting a write to a very large file; a rejected write now shows a short preview
- Fixed a crash when a burst of keys reached the search box in `/plugin`
- Fixed a false crash report and exit code when a suspended session resumes, or at exit, where a Linux security policy blocks a process from signalling itself
- Fixed remote MCP servers staying disconnected after a longer outage such as a VPN drop: most servers on other machines reached by hostname over https are now retried in the background for about a day
- Fixed Edit refusing with "File has not been read yet" after a compaction on unchanged files outside the project that Claude had already read in full
- Fixed Grep repeating or skipping results when paging with `head_limit` and `offset`; content and count results are now sorted by file path
- Fixed Read failing on Jupyter notebooks that contain an output of an unknown type
- Fixed NotebookEdit removing the notebook file's final newline
- Fixed the Read tool reporting 512KB instead of the real size when a file of 10 MB or more is too large to read at once
- Fixed the Bash tool's diff of changed files not naming files that are binary, too large or too many to show
- Fixed artifact publishes failing with "the source file changed between approval and publish" when a synced or remote-backed folder had only changed the file's timestamp
- Fixed a new artifact that you approved being refused in a cloud scheduled task's session, in organizations that require approval of each new artifact
- Fixed a new artifact being refused after an app built on the Agent SDK approved it, in organizations that require approval of each new artifact
- Fixed `/artifacts` showing part of your list, or "No artifacts yet", when a request for more of the list failed: it now tries again, then warns if it can't load the whole list
- Fixed in-process agent teammates on a different model from the lead compacting at the lead's context limit and on the wrong model; they now use their own limit and model, at that model's rate
- Fixed a finished subagent resuming on the model and effort of a sibling subagent that messaged it
- Fixed the main conversation not being told a background agent had finished when the subagent that started it ended by itself without reading the result, outside auto mode
- Fixed Claude reporting a background agent as still running when it had waited 30 seconds or more on a permission prompt in the desktop app, on the web and in the SDK
- Fixed Claude not being told in auto mode when a background agent's reply to a follow-up message was dropped, and reduced repeat wake-ups there from agents waiting on background commands
- Fixed the desktop app, Claude Code on the web and VS Code showing a raw task notification as a subagent's prompt after its background task woke it
- Fixed messages sent from another session with "later" priority joining the running turn, instead of waiting for it to end, in Remote Control and Claude Desktop sessions
- Fixed messages to cloud and Remote Control sessions being reported as failed with a stale address after a timeout or rate limit; Claude now says when a message may have arrived
- Fixed cloud sessions giving no error when a `UserPromptSubmit` hook blocks a message sent while Claude works
- Fixed failing hooks showing nothing: SubagentStop in background agents, SessionEnd at `/clear` and `/resume`, and CwdChanged and FileChanged in fullscreen
- Fixed a Stop hook that failed to run being shown as having reported a problem
- Fixed focus view keeping a finished reply hidden while a Stop hook was running
- Fixed Claude getting a long managed PostToolUse hook output twice when a mod added context to the tool call
- Fixed `/model` listing the wrong models in some terminal sessions when a project's `.claude/settings.json` sets `ANTHROPIC_BASE_URL` to an LLM gateway
- Fixed `/statusline` writing to `~/.claude/settings.json` when `CLAUDE_CONFIG_DIR` points to another folder
- Fixed `claudeMdExcludes` patterns on Windows not matching a path whose drive letter is written in the other case
- Fixed `claude agents` and `claude rm` refusing to remove a fully pushed session ("The worktree has unpushed commits") when its worktree has a file or folder named `HEAD` at the top level
- Fixed long ListAgents results hiding most sessions on accounts with many cloud or Remote Control sessions: long lists now come in pages
- Fixed slow turns in resumed sessions for organizations with tens of thousands of connector tool permissions
- Self-hosted runner: Fixed `claude -p` started by a session's script or hook waiting out rate limits, because it inherited the session's own retry setting
- Fixed the spend limit menu reporting a changed limit when the server refused it
- Fixed a second `x` on a task's details in `/tasks` stopping the next task too
- Fixed Esc being ignored on a permission prompt that had just appeared
- Fixed lists that load their rows late sometimes ignoring Enter and the arrow keys
- Fixed `/autofix-pr` holding the keyboard after Esc while it stopped the cloud session; the dialog now closes at once, and a stop that fails is reported afterwards with a link
- Fixed a blank screen and stray mouse codes in the shell after quitting with ctrl+c just after ← opens the agents view
- Fixed Ctrl+C right after the trust question leaving the terminal in fullscreen
- Fixed the shell flashing on screen when ← opens the agents view in fullscreen mode
- Fixed terminal display faults: most scrambled scrollback in Ghostty on resize, link addresses hidden in Windows Terminal under old tmux and in VTE 0.50.0, and no selection highlight with 16 colors
- Fixed some garbled rows in tmux with `allow-passthrough` on inside kitty, Ghostty or iTerm2
- Fixed `/mcp` saying no servers were configured after one was added during a session or declined; it now says what to do
- Fixed `/hooks` leaving out hooks given by `--settings`
- Fixed the `/` menu listing a row for each skill of the same name, though every row ran the first
- Fixed `/teleport` showing no message when the chosen session failed to resume
- Fixed n and N in transcript search skipping matches
- Fixed cancelling a transcript search (ctrl+o, then /) in a long session landing far from where the search started
- Fixed up and down losing the cursor's column over a short or blank line
- Fixed Tab in shell mode filling in a file name after `&&`, `;` or `|`, where a command goes
- Fixed the selected session leaving the screen in `claude --resume` and `/resume` when branch names or folder paths are long
- Fixed the MCP tool list in `/mcp` and `/plugin` losing your place when going back from a tool
- Fixed `/resume` listing one session fewer than the window has room for, and a 'Resend your message' hint after most spend caps, where resending can't help
- Fixed an MCP server's long question being cut off after one row, text fields hiding long pastes with no sign, and a doubled divider line in `/plugin`'s options and `/login`'s Bedrock and Vertex steps
- Fixed the "+N lines" count being too high for command output with links or colors, and the transcript's `?` help hiding how to exit in a short window
- Fixed Ctrl+C twice not closing `/chrome` from its browser list
- Fixed a number and Enter typed too early at an agent's plan approval in screen reader mode causing the next number to be dropped too
- Fixed Claude trying to read design system token files that do not exist when starting a deck or design
- Fixed exit not saying that a worktree was kept
- Fixed `/hooks` help naming input fields that do not exist
- Fixed question dialogs naming ctrl+g after the external editor key was rebound
- Fixed two sign-in error messages that pointed to the Claude subscription option on computers where `forceLoginMethod` is set to `console`
- Fixed `/config` saying the dialog was dismissed instead of "Set theme to …" after changing the theme
- Bug fixes and reliability improvements
- Improved the speed of a session's first Bash command: shell start-up files may now run before it's approved, even if it's refused; set `CLAUDE_CODE_DISABLE_SHELL_HEAD_START=1` to turn this off
- Improved commits on newer models and in PowerShell: Claude is now told not to commit files that likely contain secrets
- Improved sandboxed shell commands: Claude now sees when a command exempt from the sandbox stayed in it because its permission check relied on the sandbox
- Improved the refusal for shell commands with no `rm` that the dangerous `rm` check can't parse, so Claude can resend harmless ones in plain syntax instead of giving up
- Improved resuming very long sessions: a transcript read that ends early is now retried once, so messages are lost less often
- Improved subagent answers that hit the output token limit twice: they now more often come back whole or say up front that they are partial
- Improved long replies on unrecognized models: a reply cut at 32,000 output tokens now continues with a limit of 128,000
- Improved the reminder about a completed subagent after compaction: if Claude can't read the agent's output file, it is now told to ask the agent with `SendMessage`
- Improved the warning shown when an API key and an Anthropic profile are both set: it now says which one is in use and how to switch to the profile
- Improved `/plugin`: the question before removing a marketplace now says that its plugins' settings and saved data are deleted, and a marketplace's page no longer shows another marketplace's error
- Windows: Improved start-up time with no Git Bash and no `pwsh` on PATH by checking PowerShell's standard install locations at once; System32's `powershell.exe` now wins over one earlier on PATH
- Improved startup time on Windows when PATH points to Git for Windows' bin folder, by starting git.exe directly instead of through its launcher
- Windows: Improved PowerShell tool speed by up to about half a second per command
- Improved how soon the Bash tool's diff of changed files is ready in auto and bypass permissions modes
- Improved speed of the Bash permission check on very deeply nested missing paths on macOS and Linux, and of secret masking on very long text with a URL
- Improved transcript search to find text in edits and written files
- Improved speed of reading large PNG images, and the quality of the JPEG sent in their place
- Improved the Artifact tool to read an uploaded file by the address the artifact's page shows; other forms still fail, most with a message that says to read uploads one per call, by id
- Improved the Artifact tool to ignore `prompt`, `limit` and `label` on some calls that do not use them instead of failing the call
- Improved MCP server pages in `/mcp`: local, remote and agent servers share one layout, menus end in Back, and actions are no longer numbered outside screen reader mode; use the arrow keys and Enter
- Improved narrow terminals: `/status`, forms and detail screens lay out better, `/model` and `/effort` fit at about 40 columns, and key hints such as `←/→ to adjust` stay
- Improved `/install-github-app`: the repository, secret and API key steps use the standard list and keys, with shorter messages, a spinner and clearer errors
- Improved `/desktop`: the download question is a standard list instead of y/n
- Changed `ExitWorktree` to ask before removing a worktree that may hold unsaved work; refused in don't-ask mode or with nobody to answer, unless an allow rule, auto or bypass permissions mode allows it
- Changed `claude mcp add --scope project` to stop, instead of overwriting the file, when `.mcp.json` lists its servers at the top level with no `mcpServers` key
- Changed the arrow keys on most permission prompts to stop at No instead of wrapping around; a number past the last answer moves to No
- Changed path checks to refuse some symbolic links
- Changed what counts as inside a working directory, so some paths now ask for permission
- Changed `permissions.blockReadsOutsideWorkingDirectories` to ask about more Bash commands in bypass and auto modes, and to deny some in auto mode
- Changed `permissions.blockReadsOutsideWorkingDirectories` to refuse more Bash commands that name a path under a Read or Edit deny rule, where it used to ask
- Changed auto mode's notice about falling back to billed classifier requests to say that an upcoming release removes the fallback; each action it would have checked will be asked about or denied
- Changed auto mode to ignore more allow rules that run any package, like `Bash(pnpm dlx *)`, and path or version forms of ones it already ignored (`/usr/bin/npm run:*`); the safety check decides those
- Changed `/sandbox` and most `/config` value lists to be unnumbered outside screen reader mode; use the arrow keys and Enter
- Changed Bash commands whose variables expand to very long text to be denied, with a message that says to use shorter values or a file
- Changed the PowerShell tool to ask before one more command, even under a rule naming it; if nothing answers, it's refused unless a whole-tool rule, auto mode or bypass permissions mode allows it
- Changed a subagent resumed by a sibling's message to follow the session's permission settings; it may now ask, or be refused where nobody can answer
- Changed `--worktree` with a relative `--add-dir` beside the launch folder to give the Bash sandbox that folder, not one beside the worktree
- Changed some `--worktree` starts with a relative `--add-dir` above the launch folder, such as `..`, to give the Bash sandbox, and a `--bg` session, only the worktree
- Changed Claude in Chrome to refuse uploading some credential files; attach those to the page yourself
- Changed artifact approval in organizations that require it for each new artifact: an artifact that only a plugin created or allowed can be refused
- Changed sessions with nobody to ask to refuse a new artifact at once, with no permission prompt, in organizations that require approval of each one
- Changed the Artifact tool to refuse calls once settings turn Artifacts off, in sessions already running too
- Changed the Artifact publish prompt to stop offering "don't ask again" in subagents and after a background task result, someone else's message or a compaction
- Changed `claude plugin eval` to keep its deny rules over a plugin's permission hook, and to flag calls the hook let through
- Changed MCP server logs to record the mode, action, and field names of elicitation requests and hook answers, not their full contents
- Changed most prompts to ignore answers other than Esc for a moment after resuming with `fg`
- Changed Code Mode to no longer refuse to start when an installed mod hooks tool calls; an administrator can still keep Code Mode off in managed settings
- Changed subagents launched without a model to stay on the model they started on when resumed, including after `/model`
- Changed the first subagent on a model to wait up to 1.5 seconds (10 in `claude -p`) for that model's settings from Anthropic, instead of starting without them
- Changed restarted background subagents, and turns that start by themselves, to wait for plugins to load
- Changed prompt history to leave out most launch prompts of sessions that another Claude Code session started, such as `claude --bg` run by Claude
- Changed subagent progress summaries in terminal sessions on Amazon Bedrock, Google Vertex AI and Microsoft Foundry to be written from short notes, not the whole conversation, using far fewer tokens
- Changed non-interactive (`-p`) mode to run fewer git commands before the first request
- Changed first-run setup to skip terminal setup in remote VS Code, Cursor and Devin Desktop sessions, where it cannot change settings
- Changed fullscreen text selection to leave out the glyph of system, thinking and inbound message lines
- Changed Anthropic-hosted cloud sessions to ignore more of a repository's flag and plugin delivery settings; its `CLAUDE_CODE_DISABLE_NONESSENTIAL_TRAFFIC` now acts at most as `DISABLE_TELEMETRY`
- [VSCode] Added "Claude Code: Add to Chat" to the Explorer's right-click menu, which @-mentions the selected files and folders in the chat
- [VSCode] Fixed the permission prompt not showing the reason that a PreToolUse hook gives when it asks for confirmation (anthropics/claude-code#85950)
- [VSCode] Fixed long tool and file names being cut off in a permission prompt's title
- [VSCode] Fixed a terminal session's diff showing the previous proposed edit after you typed in it and Claude edited the same file again
- [VSCode] Fixed Escape also stopping Claude's response when it closes the feedback or "Build a custom style" dialog, the @-mention menu, the model, mode or "+" menu, or another popup
- [VSCode] Improved speed when Claude makes several edits in a row: queued edits share one wait for new problems; a problem may be reported with a later edit
- [VSCode] Improved @-mention file search speed in large workspaces when `rg` is on your `PATH`; results now rank much as in the terminal, with less tolerance for typos
- [VSCode] Improved startup: the model picker is ready at once in folders opened for the first time, empty windows and worktrees, except on third-party providers
- [VSCode] Changed a chat edit's diff to stay open and keep asking for approval when a terminal session in the same window sends a prompt
- [VSCode] Removed unused tools from the IDE connection (openFile, saveDocument, getOpenEditors and related)

## 2.1.326

- Added support for turning on Code Mode while agent teams are enabled; if you already turned it on, sessions with teams on now start in Code Mode
- Added a startup warning when an `--allowedTools`, `--disallowedTools` or `--tools` value has an entry that doesn't look like a complete rule
- Added a message explaining why MCP servers stop loading when an administrator adds `managed-mcp.json` during a session
- Added a row to `/status` that says when your provider or an environment variable such as `DISABLE_TELEMETRY` turns features off
- Added a note in `/plugin` and `claude plugin list` when a malformed `plugin.json` field such as `author` or `homepage` is ignored
- Added Ctrl+O to show hidden startup notices
- Added a hint in the empty prompt that says what to do after a request fails
- Added an `esc to stop` footer hint in a subagent's view where Esc would stop it
- Added `OTEL_RESOURCE_INCLUDE_HOST` to include `host.name` and `host.id` in OpenTelemetry resource attributes (off by default)
- Added `overflowX="scroll"` on a mod's `Box`, and `maxLines` and `wrap="clip"` on its `Text`
- Fixed `cp` of a file being refused when only its source was covered by an `Edit` deny rule
- Fixed Bash commands that delete or overwrite files (`find -delete`, `cat a > b`, `sort -o`) being summed up in the transcript as a search or a read
- Fixed a misleading "Dangerous rm operation" warning in the Bash permission prompt on some commands with no rm that Claude Code can't read reliably
- Fixed background sessions losing the LLM gateway your shell exported after a crash, after a reopen from another folder, or when the background service lacks it: they now stop before any model request
- Fixed the background service ending your own processes, such as an SSH login, when a process number on its list had been reused by another user's process
- Fixed rules added in `/permissions` or at a main-conversation tool prompt, and `/add-dir` folders, looking saved when the settings file couldn't be written; the terminal now warns and names it
- Fixed a failed MCP `headersHelper`, or one not run in an untrusted folder, making other sessions start without that server, for most servers with no stored OAuth refresh token
- Fixed managed settings with certain key names stopping Claude Code from starting or affecting other managed files
- Fixed settings files with values nested thousands of levels deep crashing Claude Code or applying only some of the time; values past 64 levels are now dropped with a warning
- Fixed a settings file saved with an error mid-session being skipped silently; a warning now names the file
- Fixed the subagent model set in managed settings not applying in Claude Desktop's Code tab; it now overrides your own, as in a terminal, unless those settings also pick a provider or gateway
- Fixed sandboxed commands failing to start on Linux when the home or config directory is reached through a symlink into `/net` and sandbox settings deny reads of it
- Fixed empty placeholder files, including `.git/config.lock`, sometimes being left in the project on Linux when Claude Code was stopped during a sandboxed command
- Fixed Up then Enter answering Yes at the folder trust prompt shown under an already trusted parent folder
- Fixed an extra Enter at the end of setup accepting the offer to make auto mode the default
- Fixed a message typed over the startup auto mode offer being lost, and its Enter accepting the offer
- Fixed a note typed on a permission prompt being sent to Claude after Tab had hidden it
- Fixed PreToolUse hooks in managed settings leaving no OpenTelemetry `tool_decision` event or `permission_denials` entry when they refused a direct tool call
- Fixed letters typed over `/sandbox` or a delete question in `/permissions` moving the selection
- Fixed resumed sessions losing recent turns after a crash when the previous turn ended with an empty reply
- Fixed resumed sessions losing earlier conversation history when Claude Code ran low on memory
- Fixed a re-sent file overwriting Claude's changed copy in Remote Control and cloud sessions on Linux with no feature flags loaded: the copy moves to a `.kept-` folder, or the new file isn't saved
- Fixed a background session being killed and its request lost when you opened, stopped or removed the older session whose conversation it had resumed
- Fixed `claude purge` hiding its prompts when stdout is redirected, where one unseen Enter could delete a project's data; they now show on the terminal
- Fixed the spend limit menu removing the monthly limit without asking when Backspace and Enter were pressed as it opened
- Fixed `/rewind` restoring only some files after running `/branch` twice while a slow backup copy was still running
- Fixed `/rewind` saying "No code changes" when a shell command changed files it can't restore; a turn whose changes weren't tracked now reads "Code changes unknown"
- Fixed `/rewind`: Esc now cancels its summary, its list shows more than one past prompt in fullscreen, and a long prompt no longer hides its warning about losing later file changes
- Fixed Ctrl+C or Ctrl+D twice in `/skills` quitting Claude Code and dropping changes; it now saves and closes the panel
- Fixed the usage limit menu erasing your draft and opening while you were typing
- Fixed pasted text and images being dropped when ↑ recalls a draft cleared with Esc Esc
- Fixed an edited typed answer to Claude's question sending the old text when you moved on without pressing Enter
- Fixed going back to a question you answered from its list putting the cursor on the first option, where Enter replaced your answer
- Fixed `/feedback` and `/bug` sending the report when you typed a space on the confirmation screen, and losing the typed report after Ctrl+O or Ctrl+Z
- Fixed a prompt typed after `--add-dir`, `--allowedTools` or another list option being dropped without a message
- Fixed `/plan <description>` ignoring the description when plan mode was already on
- Fixed valid PDFs being dropped from the conversation after the API rejected a different PDF read in the same batch
- Fixed a session ending after a single failed memory allocation while drawing the screen
- Fixed compaction on Bedrock, Vertex and Foundry, and with telemetry turned off, sometimes replying to one of your messages instead of summarizing, or leaving Claude's last reply out of the summary
- Fixed image-heavy sessions on Vertex AI getting stuck on a 400 error about the request size exceeding a 30 MB limit, instead of compacting and retrying
- Fixed an error when `max_tokens` exceeded the model's limit: Claude Code now retries the request with the maximum the Anthropic API reports
- Fixed `grep` in the Bash tool silently skipping some text files
- Fixed a crashed Node or Python hook showing only the first line of its stack trace; the error is now shown, and Ctrl+O shows up to 10,000 characters of the output
- Fixed `/goal clear` or a new `/goal` not sticking when typed while Stop hooks were running and background work was still in progress
- Fixed the automatic session recap being sent after a reply billed to usage credits; `/recap` still works
- Fixed auto mode staying on its local classifier, which counts toward usage, because of a stale saved value, such as one from an older Claude Code
- Fixed "Sign in with your Console account" in `/login` replacing your Claude subscription login when the browser sign-in used your Claude plan instead of a Console organization
- Fixed `/login` ending on "Login successful" while an approved `ANTHROPIC_API_KEY` was still used; it now says requests still use the key
- Fixed "Not logged in" staying after turning on the API key in `/config`; "Not logged in", `/login` and `/status` now name an unused `ANTHROPIC_API_KEY`
- Fixed `claude auth logout` leaving credentials behind, and token refresh failing, when only a Console profile's credentials are on a drive that rejects folder timestamps
- Fixed a past conversation resumed from agent view being sent on the background service's sign-in when the service doesn't have the terminal's API key or token
- Fixed model requests failing on a one-off authentication error (401) in Claude Desktop's Code tab: they are now sent once more first
- Fixed `forceLoginOrgUUID` and `forceRemoteSettingsRefresh` startup errors telling you to sign in again when a network block page (HTTP 403) was the cause
- Fixed `claude auth login` not showing a pasted sign-in code, so a wrong paste couldn't be seen or corrected before Enter
- Fixed `/login` and `claude setup-token` showing nothing after you submit a pasted code; they now show "Finishing sign-in…"
- Fixed Esc doing nothing while the first-run sign-in waits for the browser or a pasted code; it now goes back one screen
- Fixed `/logout` in fullscreen mode exiting without leaving the logged-out message on screen
- Fixed the shell prompt being drawn over the last screen after quitting with Ctrl+C or Ctrl+D at a sign-in or first-run step
- Fixed Ctrl+C twice doing nothing on the first-run theme choice, and freezing the terminal on setup screens or a background session at its startup question
- Fixed your OFF answer to the updated terms being replaced when keys were typed while it was saving, at startup and in `/privacy-settings`
- Fixed the `/privacy-settings` toggle sometimes saving the opposite of what the screen showed on a quick double press, changing your setting on keys pressed after Esc, and not saying when a save failed
- Fixed `/privacy-settings` saving your choice on the wrong account after signing in to a different account in another terminal
- Fixed `/privacy-settings` saying "set to true" when you picked OFF right after ON
- Fixed skills and slash commands failing to load in Code Mode under auto mode when an inline `!` command needs approval; Claude is now asked to run it
- Fixed background subagents started in Code Mode failing when they preload a skill with an inline `!` command
- Fixed mods being unable to use Bash, Read and other tools through `$.tool.call` and `$.tool.check` in Code Mode
- Fixed parallel MCP tool calls reading another call's saved result when two long results arrived in the same millisecond (anthropics/claude-code#105138)
- Fixed tool search sometimes loading another MCP server's tool when asked for a tool by its exact name; you may be asked again for that tool
- Fixed MCP prompts disappearing when two servers have nearly identical names
- Fixed a tool call to an MCP server that an SDK host had just removed reconnecting to it, or reporting that it needs authentication
- Fixed Claude not being told that a remote MCP server's question was declined when the server then failed the tool call
- Fixed MCP tools with a root `anyOf` or `oneOf` showing Claude only the first branch's form of an argument; text such as `42` can now arrive as a number where another branch takes one
- Fixed Claude not being told when an approved MCP resource tool was unavailable after a cloud session's worker was replaced
- Fixed `/mcp` not showing why a local (stdio) MCP server failed to start
- Fixed Esc doing nothing while an MCP server reconnects: Esc, or Ctrl+C pressed twice, now closes the wait and the reconnect continues in the background
- Fixed Enable in `/mcp` showing no progress for a slow server, and a second Enter disabling it again
- Fixed `claude mcp add-json` answering most mistakes with "Invalid configuration: : Invalid input"; it now says what to change
- Fixed the Ctrl+C hint on a background MCP task's question saying "cancel" when the second press leaves the question to answer later
- Fixed pressing `c` to copy an MCP sign-in URL leaving a stray `c` in the paste field
- Fixed Tab and Shift+Tab not moving between fields in an MCP server's input form, and a required field there keeping its tick after being emptied
- Remote Control: Fixed a session disconnecting mid-reply when the server was briefly unavailable
- Remote Control: Fixed the QR code in `/remote-control` being cut off in short terminal windows such as 80×24
- Remote Control: Fixed terminal sessions showing as idle on your phone while background subagents were still running; Stop on your phone or the web now ends them together with the turn
- Fixed Remote Control showing a session as running while it waited on a prompt that can only be answered in the terminal, and as idle when turned on while a tool was running
- Fixed a reply in a remote session running again after a restart when Stop had been pressed while Claude Code was restarting
- Fixed Stop in cloud and self-hosted runner sessions sometimes waiting for slow MCP servers to connect before taking effect
- Fixed files Claude sends from cloud and Remote Control sessions failing at once when a proxy answers an upload with its own HTTP 502, 504 or 520 to 524; the upload now gets a second try
- Fixed claude.ai chats and Cowork tasks sometimes not sending a file after you chose "Send it" at the check for secret keys
- Fixed claude.ai chats and Cowork tasks asking about a plugin file only because it holds a Word, Excel or other zip-type file; such files are now read for secret keys first
- Fixed `claude self-hosted-runner` asking for new tokens nonstop when a refreshed token was already due, such as when the machine's clock runs ahead
- Fixed `/autofix-pr` reporting a run as cancelled when its cloud session could not be stopped; it now links the session so you can stop it
- Fixed `/teleport` hiding a session from its list in narrow terminals
- Fixed artifact publishing refusing files in a background session's temporary folder
- Fixed subagents whose `disallowedTools` lists `Artifact` still being offered artifact tools in some cloud sessions
- Fixed Claude calling a just-published artifact private when people with access to its folder can open it
- Fixed the terminal not showing an artifact's link after Claude publishes or updates it
- Fixed the main conversation of a terminal session waiting in silence for a background subagent that another subagent had messaged: it's now told which agent the subagent reports to
- Fixed background agents being told you refused their tool call when a session ended by Ctrl+C twice at the exit dialog, or after an interface crash
- Fixed Up and Esc moving the main conversation's queued messages into the prompt box of a subagent or teammate you are viewing
- Fixed the agent rows under the prompt showing an agent as busy after its turn ended: the row now says what it is waiting on, and `/tasks` names the subagent behind each background command
- Fixed stopped and failed agents looking like running ones in the agent rows under the prompt, or showing "Done" when run in parallel, and a stopped agent's last command still showing "Running…"
- Fixed an opened background agent showing a normal spinner while its requests were being retried
- Fixed the "background agents launched" line stopping at two when Claude starts three or more agents in one reply
- Fixed every earlier turn's "done" line showing "1 shell still running" while a background task ran
- Fixed subagent tool counts in auto mode including the call that delivers the agent's final report
- Fixed the welcome header outside fullscreen mode showing the session's model while viewing a subagent or teammate that runs on a different model
- Fixed images pasted while viewing a background agent arriving as the text `[Image #1]`
- Fixed long background agent and background command results wrapping under the bullet instead of lining up with their text
- Fixed `claude --worktree` showing nothing while a slow worktree is set up
- Fixed the worktree exit dialog counting a new folder as one uncommitted file
- Fixed workflow resume telling Claude every finished agent would be reused after a call failed; Claude is now told how many results were reused and where reuse stopped
- Fixed a hang on malformed glob patterns in settings, plugin marketplace entries and Grep file filters
- Fixed plugin and marketplace requests waiting forever when `ALL_PROXY` is the only proxy set and the proxy never answers; they now fail after 25 seconds
- Fixed the `/` menu, `/skills` and `/plugin` repeating rows and losing the cursor when two skills or commands in one place share a name
- Fixed search in `/resume`, `/plugin`, `/permissions` and `/config` ignoring IME input, dictation and fast typing
- Fixed the cursor disappearing after clearing a search on the `/plugin` Installed tab
- Fixed a mod's `Text` with `wrap="truncate-end"` losing rows on the terminal when it holds a line feed
- Fixed `/model` showing your saved model as "Default (recommended)": Default now names your plan's default model, and choosing it in the terminal switches you back to that default
- Fixed a first skill, command or agent created during a session not being found right away
- Fixed `/clear --help` and other built-in commands running at an idle prompt instead of showing usage; added `/help <command>`
- Fixed a half-written reply sitting frozen with no spinner while Claude Code retried after a mid-response server error
- Fixed the API retry notice sitting at "Retrying in 0s" during the next attempt, now "retrying…", and the "will retry in" countdown freezing when a reply stalled or with Reduce motion on
- Fixed the transcript dropping a few rows, or the prompt jumping up, as a reply started streaming
- Fixed a line of a long list or code block going missing from scrollback, and text jumping a row, while a response streams
- Fixed a long queued message hiding Claude's reply while it streams, and erasing it from scrollback in the classic renderer
- Fixed fullscreen text jumping when a reply finishes while you're scrolled up or after answering an Edit or Write prompt, and losing your place or jumping turns when resizing
- Fixed the fullscreen transcript going blank when searching or jumping far back, and freezing partway through a fast scroll, in long sessions
- Fixed the pinned prompt in fullscreen showing an older question while a reply streams, and being copied with the reply when you drag a selection past the top
- Fixed the screen going blank and dropping keys after picking a model in `/model`, and `/model <alias>` and `/effort <level>` briefly hiding the prompt and dropping letters typed right after
- Fixed the screen scrambling after `/tui default` in a long conversation, or when the `tui` setting changed in another window (anthropics/claude-code#94879)
- Fixed the screen freezing for seconds when showing long newly created files in the permission prompt and the Ctrl+O transcript
- Fixed some very long Bash or PowerShell commands freezing the session for seconds
- Fixed Shift+Enter or Option+Enter pressed right after a paste sending the prompt instead of adding a new line
- Fixed Up, Down, End and mouse clicks putting the cursor on the wrong row of a prompt that wraps
- Fixed undo (Ctrl+_) losing the last words typed when pressed after deleting a line or word
- Fixed code or a diff pasted into a prompt losing its indentation in the transcript, and a pasted diff's added lines showing as removed
- Fixed `[Image #N]` landing in the middle of a word when typing right after pasting, and a pasted image not being sent after deleting its placeholder and pasting it back with Ctrl+Y
- Fixed asterisks disappearing from your own prompts in the transcript, such as `src/**/*.ts` or `2*3*4`
- Fixed `claude -p` showing nothing in the terminal while it retried an overloaded or failing API request, or when it failed with its text output redirected or captured
- Fixed Windows paths in Claude's responses losing the backslash before folders like `.claude` or `_build`
- Fixed bold text showing as raw `**` in Japanese, Chinese and Korean replies when it starts or ends with punctuation
- Fixed `/memory` opening a read-only file with no warning that changes may not save
- Fixed Claude editing `~/.claude/keybindings.json`, which has no effect in Claude Desktop, when asked to change a shortcut there
- Fixed Claude saying that an administrator can turn on Claude in Chrome when your organization's policy disables it, in apps that provide its tools such as Claude Desktop's Code tab
- Fixed the suggested next prompt sometimes being a bare tag, such as `<signal type="empty" />`
- Fixed long command output ending mid-line in the expanded view with no sign it was cut; it now names the saved file
- Fixed collapsed tool lines reading "Ran" or "Called" while still asking permission, and "Running…" or "Reading…" again when a panel opened after a call was stopped or refused
- Fixed failed, blocked or refused commands looking like passing ones in a collapsed tool line: it now shows "· 1 failed" or says they did not run
- Fixed the "done" line showing after a turn that failed or was refused at a permission prompt
- Fixed failed or refused skill and agent calls still showing "Initializing…"
- Fixed `/btw` showing only a lead-in such as "Let me check that file." with no notice when the model tried to use a tool (anthropics/claude-code#90314)
- Fixed long `/btw` answers looking finished and ignoring PgUp, PgDn, Home, End and the mouse wheel
- Fixed `/resume` search saying "No sessions match" for older sessions that exist, and a typed number opening a session instead of searching
- Fixed pressing Ctrl+R again in fullscreen prompt search not moving to the next older match
- Fixed Tab not completing file names without a slash in shell mode (`!`), and completed paths with spaces or shell characters not being quoted
- Fixed a rebound `chat:submit` key doing nothing while the slash command or @ file menu was open
- Fixed holding Esc over typed text opening Rewind after the text was cleared
- Fixed Esc over typed text cancelling a pending `/loop`
- Fixed "Esc again to clear" staying on screen after a second Esc would no longer clear the prompt
- Fixed typing landing in the wrong place in a question's note after going back to it or editing it in an external editor
- Fixed the "paste again to expand" hint hiding the mode and "esc to interrupt" after a paste was sent or deleted
- Fixed "paste again to expand" hiding the middle of a paste longer than 10,000 characters in fullscreen mode, and a prompt collapsing while you type past that length
- Fixed the arrow keys and `q` not working in a pager that `claude --help` is piped to, as in `claude --help | less`
- Fixed Claude Desktop's Code tab blaming the internet connection when a certificate's signature couldn't be verified
- Fixed Web Search showing nothing while its request was being retried
- Fixed desktop notifications not being sent inside tmux (with `allow-passthrough` on), or to iTerm2 over SSH, on the default setting
- Fixed `/copy` and `/export` saying "copied to clipboard" over SSH when the terminal may not have copied anything
- Fixed `/usage-credits` saying "Request sent to your admin" when the request was refused; people who have billing access themselves are now pointed to the usage settings page
- Fixed the transcript share question for Pro and Max users staying open after the next message, `/clear` or `/resume`
- Fixed an upgrade hint appearing under an old usage limit message after the limit had reset
- Fixed the effort level notice reappearing after every permission prompt or dialog, and the usage limit warning and other notices not appearing while the context warning showed
- Fixed `/tui default` saying it had switched back to the classic renderer when a setting kept fullscreen on; after a `/tui` that can't switch, Claude Code now says what keeps the renderer
- Fixed a new account's first session using a different renderer from later ones
- Fixed Reduce motion and Show tips in `/config` applying only to the current folder
- Fixed typing and spinners redrawing the whole pane in tmux 3.7
- Fixed Option+T typing † instead of toggling thinking over SSH from iTerm2 when Option isn't set as Meta
- Fixed `/terminal-setup` not naming the tmux settings that Shift+Enter needs, and promising Shift+Enter in Windows Terminal before 1.25, where it sends the prompt
- Fixed Program Status Protocol (OSC 7501) terminals showing a finished turn after idle compaction, or no status for background sessions opened with `claude agents`, `claude attach` or `--resume`
- Fixed terminals that support the Program Status Protocol (OSC 7501) not seeing Claude Code as waiting on you while the folder trust prompt is open (anthropics/claude-code#105801)
- Fixed the terminal progress bar showing Claude as working while it waited for your answer or was suspended with Ctrl+Z, and disappearing in Ghostty after 15 seconds while Claude was still working
- Fixed fullscreen giving no sign that a permission prompt or question was waiting while you were scrolled up
- Fixed the fullscreen tool group headline naming a finished or queued call instead of the running one
- Fixed finished tool groups in fullscreen counting a search or listing also as a shell command, and the tool timer there counting time at a permission prompt or queued behind another command
- Fixed a multi-line shell command filling the screen in fullscreen while it runs
- Fixed `!` shell commands showing no output for their first three seconds
- Fixed a running command showing no output or timer when its collapsed row was clicked open in fullscreen mode
- Fixed the jump-to-bottom pill disappearing in fullscreen while more of the reply was still below
- Fixed the prompt disappearing in short fullscreen windows while a survey or notice showed above it
- Fixed the custom status line disappearing and the screen jumping on Ctrl+C, in `!` shell mode and while pasting an image
- Fixed a custom status line keeping its old width, folder and session name after a terminal resize, `/cd` or `/rename` (anthropics/claude-code#107291)
- Fixed "esc to interrupt" missing beside a custom status line and showing while Esc would go to a panel or footer item
- Fixed mouse escape codes being typed into the shell after exiting fullscreen mode
- Fixed the Ctrl+Z message printing over the prompt box outside fullscreen
- Fixed `claude logs` painting over and mixing with what was already in the terminal
- Fixed the spinner tip flashing back and the screen bouncing as a reply finished
- Fixed the "Reading 1 file…" line blinking out and the prompt jumping when a tool call finished streaming
- Fixed the `claude --resume` session preview being garbled and not scrolling in fullscreen mode
- Fixed Esc not leaving the "Connect to your IDE automatically?" question in `/ide`, where Ctrl+C twice quit Claude Code
- Fixed first-run terminal setup saying nothing about what it changed or could not set up
- Fixed `/status` showing installation warnings twice
- Fixed the footer's PR badge showing the previous branch's pull request after switching branches
- Fixed the "Pushed to" summary naming the fetched branch when a command fetched or pulled first, and "Merged PR" or "Closed PR" showing when `gh` refused the action and the exit code was hidden
- Fixed URLs that wrap over several lines not being clickable in terminals with link support that Claude Code doesn't recognize, and labeled links in the Rex terminal
- Fixed the Ctrl+O transcript hinting Ctrl+B to background a command in fullscreen, where it pages up, and showing no sign that Claude is still working
- Fixed the Ctrl+R search, the model picker, plan approval, question previews, background shell output and `/plugin` install choices being cut off in short fullscreen windows
- Fixed the `/context` grid, API errors such as "Credit balance too low", "Waiting for API response" and retry notices, "esc to interrupt" and "Interrupted" being cut off or jumbled in narrow terminals
- Fixed wide tables breaking apart in plans and subagent prompts, cutting short words in half beside a long cell, and showing stray words and blank rows when drawn as label and value lists
- Fixed code keywords, added diff lines, the slow-reply spinner and "thinking" being hard to read in some themes and terminals
- Fixed code in diffs and file previews being invisible when the theme and the terminal background differ
- Fixed the unused part of `/usage` bars looking full in the light and ANSI themes
- Fixed the `/effort` slider ignoring mouse clicks in fullscreen mode
- Fixed text being drawn out of place after skin-tone or joined emoji, symbols such as ✌ and ☝, and Hindi, Tamil and other Indic vowel signs in terminals that draw them wider
- Fixed joined emoji pushing rows out of place in GNU screen
- Fixed the last item of JSON lists and right-aligned numbers losing their indent in command and tool output
- Fixed diffs numbering "No newline at end of file" as a line of code, which shifted the line numbers after it
- Fixed long single-line messages showing "(0 lines hidden)" instead of how much text is hidden
- Fixed notebook edits showing no tool row when Claude left out the cell type or deleted a cell, and showing `@undefined` when inserting a cell at the top
- Fixed the "Switch model?" and "Change effort level?" questions showing no key hints
- Fixed the `?` shortcuts list running its columns together in narrow terminals and being cut off at the bottom in short fullscreen windows
- Fixed leftover hint text in screen reader mode on macOS and Linux after closing the `/permissions` search when the rule list was taller than the terminal
- Improved Bash permission checks: some commands now ask first, or are refused where no one can answer
- Improved permission checks in Code Mode; more sandboxed commands now ask or are refused
- Improved the messages shown when Code Mode can't be turned on, so they say what you can do
- Improved Bash sandbox protections on macOS, Linux and WSL
- Changed edits in a session's mods folder to ask more often, and sandboxed commands to write to fewer folders; if every edit asks, remove any link there to an unreadable or network path
- Improved Claude's sandbox instructions on Linux to explain that a server is reachable only from the command that started it
- Improved how secrets are masked in push notifications from Remote Control and cloud sessions
- Improved `/logout` and `claude auth logout` in the terminal to retry revoking the login, and to say where to revoke it if the server doesn't confirm
- Improved Remote Control: replies from `claude remote-control`, Claude Desktop and VS Code sessions now stream to your phone or browser as they are written
- Improved typing, streaming and resize responsiveness, especially in long sessions
- Improved response time after reading or editing files, most noticeably on Windows
- Improved idle CPU use: an idle session now wakes the machine less often
- Improved CPU use when more than 20 subagents are running: token counts of background agents whose transcript isn't open now update every 5 seconds
- Windows: Improved the speed of a session's first Bash command by about a second
- Improved response time of the first message after `/compact` in git repositories
- Improved response time in Claude Desktop for messages queued while Claude finishes a reply
- Improved time to first response in Claude Desktop's new sessions: the first turn no longer waits up to 500 ms for local MCP servers whose tools load on demand
- Improved how a PreToolUse hook's `updatedInput` is kept when more than one hook answers a tool call; the rewrite now runs in more cases
- Improved the error when a PreToolUse hook exits 127, saying its check may not have run
- Improved hook failures, blocks and timeouts in the transcript: failures are now red instead of grey, a hook that stops Claude is yellow, and the reason is shown under them
- Improved the folder trust prompt, at launch and in `/cd`, to name the project settings files Claude Code will load; at launch it also marks files that run commands
- Improved the folder trust prompt to say why Claude Code exited
- Improved the message in non-interactive runs and background agents when a permission check fails with an error, so it names the cause
- Improved Claude in Chrome permission requests from a terminal session over Remote Control: on claude.ai they now name the site Claude wants to act on, also when it is already allowed
- Improved MCP tool errors in cloud sessions: when a call through the session's proxy is cut off after it was sent, Claude is told that the outcome is unknown
- Improved `/update-config` in the terminal to use about 13,000 tokens of context instead of 93,000, and a rejected settings edit to quote only the changed settings
- Improved Program Status Protocol (OSC 7501) reports: background commands, monitors and MCP tasks are listed, and a session waiting on them shows as working instead of done
- Improved Monitor: when a watch expires with no events and its command wrote to stderr, Claude is now told so and told which file holds the output
- Improved Claude in Chrome: a long `browser_batch` call now has 150 seconds to answer, up from 90, so fewer finished results are lost
- Improved `/doctor` to share findings as it works instead of staying silent until the full report
- Improved the error for a settings or `.mcp.json` file with broken JSON: it now gives the line and column
- Improved commands that are off for your provider, sign-in or an environment variable such as `DISABLE_TELEMETRY` to say why instead of "Unknown command"
- Improved the `CERT_SIGNATURE_FAILURE` connection error to name a possible cause after a CA renewal and what IT can change
- Improved the message shown when a team's pooled group budget is used up: it now says when the budget resets
- Improved the error shown when the API refuses a Console sign-in: it now says to run `/login` instead of pointing to an admin setting
- Improved sign-in prompts: pasting a verification code or a web address now says what to do instead, and the prompt stays so you can paste the right code (anthropics/claude-code#97)
- Improved the `/login` screen: the code goes in a proper text field, a rejected code says why under it, and pasting in a short window scrolls the field into view
- Improved `/design-login`, `/install-github-app` and MCP sign-in screens to match `/login`; the first two now mask the pasted code
- Improved the Claude apps gateway sign-in screens: the sign-in address is a link and `c` copies it
- Improved `/plugin` Discover and marketplace lists: they fit short windows with the cursor and key hints on screen, and Home, End, PgUp, PgDn, the mouse wheel and clicks now work
- Improved `/plugin` Marketplaces and Add marketplace: a compact list, a clearer remove confirmation, a clear text field and shorter errors when adding fails
- Improved `/plugin` Installed tab: Home, End, PgUp, PgDn and clicks now work, and hidden rows are counted
- Improved `/plugin` Errors and Stats tabs: long errors no longer fill the screen, uninstalling from an error asks first, and long skill names no longer break the table
- Improved `claude plugin`, `mcp`, `update`, `doctor` and `auth logout` output on a terminal to mark success, failure and warnings the same way (piped output keeps its old form)
- Improved wording across the terminal: `/plugin`, `/mcp`, sign-in, setup, settings, the agent view, `/teleport`, Remote Control, update messages, spinner tips, `/powerup` and `claude --help`
- Improved key hints in many dialogs and the `?` lists: they show the keys that work, in one order and wording, and fit narrow windows; deeper screens in `/hooks` and `/permissions` say Esc goes back
- Improved text fields in `/add-dir`, `/export`, `/permissions`, `/feedback`, `/install-github-app` and Bedrock and Vertex setup: one look, long text wraps, and a refused value can be corrected in place
- Improved dialogs, panels and the transcript: errors, warnings and confirmations in many dialogs start with ✘, ⚠ or ✔, and loading lines, status rows, counts and durations look and read more alike
- Improved long menus such as `/permissions`, `/resume` and `/model` to say how many rows are above and below, and the `/` and `@` menus to count hidden rows outside fullscreen and screen reader mode
- Improved list navigation: more lists wrap at both ends, checkbox lists in slash commands take Home and End, and `/permissions` says when a search finds nothing
- Improved the pickers in agent view to take Home, End and paging
- Improved agent view and the agent rows under the prompt to mark the selected row with the same pointer and color as other lists
- Improved the footer after Ctrl+C stops background agents: it now offers `↓ to resume subagent` while a stopped subagent is listed
- Improved fullscreen mode: the prompt's borders now show how many lines of a long prompt are out of view
- Improved `/autocompact` and `/scroll-speed` with a slider that shows every value, takes Home, End and (in fullscreen) clicks, and fits narrow terminals
- Improved on/off settings to read `on` / `off` in `/config`, `/memory` and auto mode setup
- Improved the send-now hint under queued messages: it now says "Queued" and no longer looks like part of your message
- Improved terminal setup to list every change before making it
- Improved alignment and spacing in `/btw`, `/help`, `/scroll-speed`, the settings error dialog and dialogs that suggest a plugin or setting
- Changed terminal and VS Code sessions in organizations with the Claude Code + Cowork HIPAA configuration to start in auto mode by default; `disableAutoMode` turns it off
- Changed terminal and VS Code sessions with no mode set to start in auto mode, not Manual mode, when your organization's policy hasn't loaded
- Changed a `managed-mcp.json` added mid-session so it may apply at the next check; restart open sessions for it to apply in full
- Changed Code Mode's `$` shell helper to refuse some values with an error; nothing runs
- Changed auto mode to stop some shell commands that ran before
- Changed some Bash commands on macOS that ran before to ask or be refused
- Changed a hook's `"decision": "block"` to hold in more cases, so a hook that always prints one may start blocking calls
- Changed sessions that start in auto by default to take a server-managed `defaultMode` once settings load, or Manual if settings fail with no stored copy and policy fails or requires it
- Changed auto mode for organizations with the Claude Code + Cowork HIPAA configuration: on a direct Anthropic API connection, the server-side classifier now checks actions, as for other organizations
- Changed the Bash sandbox to keep its state in some cases during a session, until you run `/sandbox` or `/cd`; Bash may ask first
- Changed sandboxed commands on macOS, Linux and WSL to no longer write to some sensitive home folders by default; some can be allowed with `sandbox.filesystem.allowWrite` in user or managed settings
- Changed the Bash sandbox to set aside unexpected entries in a repository's `.git` folder after a command
- Changed the Bash sandbox on Linux and WSL to create some missing `--add-dir` folders before each sandboxed command, so commands that create them can fail, skip, or land inside them
- Changed commands that a permission hook or SDK host rewrites while approving to stay in the sandbox if the original was checked as sandboxed; the approver can add `dangerouslyDisableSandbox: true`
- Changed `claude mcp serve` to ignore `sandbox.excludedCommands`
- Changed `/rewind` on macOS, Linux and WSL to leave some files untouched and report them as skipped when the sandbox is on
- Changed the Bash sandbox to ask before some lines that set environment variables when auto-allow is off; unattended runs can refuse them
- Changed Claude's file tools to refuse writes to Claude Code's sign-in files, such as `.credentials.json`
- Changed the Bash permission check to ask before more commands reach Claude Code's sign-in files
- Changed some file tools to refuse some device and process files
- Changed some `cp` and `mv` commands to ask first
- Changed some tool calls in bypass permissions mode to ask for approval, or be denied where no one can be asked
- Changed the Bash permission check to ask about some commands with very long values it can't finish checking, or to refuse them where a deny rule may apply or no one can answer
- Changed subagents isolated in a worktree to refuse, in any repository, some git commands in Bash that can rewrite branches shared with your checkout; sessions are not affected
- Changed `ExitWorktree` to refuse removing a worktree while a background subagent or shell command may still be running in it, unless Claude passes `discard_changes`
- Changed the computer use macOS permissions panel to ignore j and k; the arrow keys and Ctrl+P/Ctrl+N still move the selection
- Changed the PowerShell tool to ask before some more commands; unattended runs refuse them unless an allow rule, auto mode or bypass permissions mode allows them
- Changed the PowerShell tool to ask about some more commands, even in bypass permissions mode, and to refuse some of them
- Changed some malformed PowerShell commands to be denied
- Changed some PowerShell tool commands that define a function named like a built-in command to be refused, so Claude can rename it
- Changed auto mode to ignore some wildcard shell allow rules, such as ones that name no program or that start with `$HOME`, so the safety check decides those commands
- Changed auto mode to judge wildcard allow rules whose program is a Windows backslash path, so those calls can be blocked; exact rules keep their allow; we plan to restore rules that start with `.\`
- Changed a managed `autoMode.environment` list without `"$defaults"` to replace every built-in entry in Claude Desktop and Agent SDK apps too; add `"$defaults"` or copy the sensitive-target ones
- Changed `--add-dir` and `/add-dir` in local terminal sessions to show the trust prompt for a folder you have not trusted yet; `claude --bg` refuses such a folder
- Changed self-hosted runners under `--trust-workspace false` to ignore more repository settings; set such values in user or managed settings
- Changed how permission answers over Remote Control and on self-hosted runners save "always allow" choices
- Changed enabled plugins that were refused for a malformed `plugin.json` display field: they now load, with their hooks and MCP servers; administrators should check the plugins they deploy
- Changed how `allowedHttpHookUrls` and `httpHookAllowedEnvVars` apply to hooks from managed settings
- Changed HTTP hooks to ignore `Content-Length` and `Transfer-Encoding` in their `headers` setting; the request's length comes from its body
- Changed plugin uninstall to also delete the files extracted from the plugin's MCP bundles (`.mcpb`, `.dxt`), unless another plugin uses the same bundle
- Changed some worktree sessions to skip some plugin settings; a notice names what was skipped
- Changed `/plugin` uninstall, remove and switch questions to lists answered with the arrow keys and Enter, or Esc to cancel; `y`, `n` and `u` no longer answer them
- Changed automatic compaction in plan mode to use the model answering you, such as Opus with `opusplan`, so it can cost more
- Changed Cowork cloud sessions to hold an organization's OpenTelemetry export until the first turn; a session that gets no message now sends nothing, so `claude_code.session.count` can fall
- Changed Claude's messages to a session on another machine to be refused when your session uses an API key, auth token, profile or workload identity beside a saved claude.ai login
- Changed `--bare` sessions on an unapproved API key: moving one to the background is now refused in most setups, and `claude --bare --bg` exits with an error if the background service lacks the key
- Changed "Continue automatically at usage limit" to stop with a notice, sending nothing, when your login changes or ends during the wait
- Remote Control: Changed how it connects through a proxy: requests now use a CONNECT tunnel, so a proxy that refuses CONNECT stops Remote Control with an error
- Remote Control: Changed the session debug logs written under `--verbose` to go to `~/.claude/child-logs/`
- Self-hosted runner: Changed Linux and macOS sessions with no `gh` to get a built-in `gh api` by default, via Anthropic, which adds their GitHub sign-in, if any; `--use-anthropic-gh false` turns it off
- Changed agent view so that quitting with Ctrl+C twice, Ctrl+D twice or `/exit` after pressing `←` in an empty conversation ends that session, instead of leaving it running for 5 minutes
- Changed `--await-initialize` to be refused with `--bg` or `--worktree --tmux`, which never read the initialize request, instead of starting without the fields it carries
- Changed worktree creation, `/teleport` and IDE checkouts to run git with a stricter `PATH`; a git filter or helper may need its full path
- Changed the card for approving a subagent's plan to two choices, "Yes, and switch to default (ask each time) for this session" and "No", chosen with the arrow keys and Enter (typed text moves to No)
- Changed the `/claude-api` skill to build agents on Managed Agents by default, unless you want to host the agent loop yourself
- Changed `/usage` in fullscreen mode to show plan limit bars before session cost for subscribers; `/cost` still starts with cost
- Changed the wording of some messages that `claude` subcommands print; JSON output is unchanged
- Changed first-run setup to preselect the "Auto (match terminal)" theme instead of Dark mode
- Changed fullscreen `/cd` to refuse "Yes" while its trust prompt doesn't fit, with a line saying to make the window taller
- Removed the tmux notice that said the mouse wheel needs `set -g mouse on` in fullscreen; the wheel scrolls without it
- Removed the spinner tip that suggested `/clear` 30 minutes into a running turn
- [VSCode] Added a `claudeCode.promptSuggestions` setting that turns prompt suggestions off
- [VSCode] Fixed "Rewind code to here" in a forked conversation sometimes undoing one turn too many and deleting files created in that turn
- [VSCode] Fixed the Sandbox dialog creating empty files and folders in the home directory and the project's `.git` folder while the sandbox is off
- [VSCode] Fixed the saved sign-in being lost on some networks
- [VSCode] Fixed sign-in ending when a verification code, a web address or a code from another sign-in attempt is pasted; the panel now says what to paste instead
- [VSCode] Fixed the sign-in screen showing briefly each time a panel or window opened while signed in to Console without an API key
- [VSCode] Fixed the usage-limit banner's "Request more" button for Team and Enterprise members coming back after each press without sending anything, after you signed in again during a session
- [VSCode] Fixed `/ide` in a second Claude Code session silently losing the editor connection back to the first session; the newest connection now wins and the displaced session shows how to switch back
- [VSCode] Fixed saved memories not being listed in the Memory dialog, or RAM use growing without end, when the memory folder held symlink loops, and a hang when it held a named pipe
- [VSCode] Fixed a running command's live output stopping after one failed read
- [VSCode] Fixed "Open in Terminal" showing only the shell's error when `claude` could not be started: in bash, zsh, fish and Git Bash, a notice now explains why and links to the install guide
- [VSCode] Fixed the panel showing no "Open artifact" link after Claude publishes an artifact
- [VSCode] Fixed the prompt suggestion hiding the "attach selected text" hint while the chat panel is unfocused
- [VSCode] Fixed buttons with no visible border in the high-contrast themes, and the dark welcome art on the sign-in screen in Light High Contrast
- [VSCode] Improved Edit and Write speed: no wait for new problems on files that are not open in a tab when the editor has been reporting none for such files
- [VSCode] Changed a running command's live output in the chat to look like the command card's OUT row
- [VSCode] Changed the text of extension errors in event listeners, views and activation to stay out of the editor's own error telemetry

## 2.1.325

- Fixed a security issue in how zstd-compressed responses are decoded
- Added a spinner tip in VS Code and similar integrated terminals about re-running a notebook cell, shown once Claude has read or edited a Jupyter notebook
- Added a line under the error shown when your organization's policy blocks a request, saying how to continue: run `/rewind` and change the message, or run `/clear`
- Added a note for Claude when a sandboxed `git checkout`, `git stash` or autostash pull cannot update protected files such as those in `.claude`
- Fixed `/security-review` and skills' inline git commands stopping with an error in worktrees of bare repositories, `--separate-git-dir` checkouts and Android `repo` checkouts
- Fixed subagents with their own model being moved to the plan-mode model when the model setting is `opusplan` or `haiku`
- Fixed subagents on a different model sizing file reads and MCP results with the main session's model
- Fixed sessions on many third-party gateways and Foundry stopping with a context length error on every turn instead of compacting
- Fixed recent turns sometimes going missing from a resumed session after Claude Code stopped without a clean exit
- Fixed shell commands running in the launch directory after the working directory was deleted; the command now fails with a message and can be re-issued
- Fixed an approved plan edit being lost when the `plansDirectory` folder can't take it: the plan is now saved in the default plans folder, and a warning says where and why
- Fixed a saved `sonnet[1m]` model setting being rewritten on a new install to a model id the API rejects
- Fixed focus view hiding the reply to your prompt when a scheduled task replied after it
- Fixed the prompt sometimes missing from a background subagent's view when fullscreen is off
- Fixed long options in lists and permission prompts being partly overwritten when they wrap, and first-run screens losing lines on narrow terminals
- Fixed startup warnings about permission rules and the "N MCP servers need authentication" notice being recorded as seen when they were scrolled out of view
- Fixed the welcome header showing control characters or splitting across lines when an agent's name or the working folder contains them or a line break
- Fixed the red error shown when Claude tries a command only you can run: a dim line now says it runs only when you type it at the prompt
- Fixed `/stats` showing an Active days total that was one day too high
- Fixed `/insights` saying a report was ready when no session qualified for analysis, and writing two values into its HTML report without escaping them
- Fixed `/voice` saying voice mode changed when managed settings, `--settings`, or the project's `.claude/settings.json` or `.claude/settings.local.json` kept it as it was; it now says what holds it
- Fixed the IDE welcome dialog showing Cmd+Esc for Quick Launch on Windows and Linux
- Fixed Slack app tips showing when your organization's policy denies cloud sessions
- Fixed `claude purge` hanging silently when there is no terminal to read keys from, and its project picker and `-i` prompts ignoring the keyboard when stdin is piped
- Fixed `claude plugin eval --output-dir ''` writing the report into the current folder; it now exits with an error
- Fixed `claude -p` text output on a terminal passing control sequences other than text styling; pipes and files are unchanged
- Fixed leftover `.oauth_refresh.lock.owner.tmp.*` files piling up in the config directory
- Fixed `/fast` saying "Fast mode has been disabled by your organization" under the keyless Console sign-in, where Claude Code had not asked the server
- Fixed `/model` saying that your organization restricts a model when Claude Code could not check that, for example with no network
- Fixed "Sign in with your Console account" in `/login` replacing your existing login when you pressed Esc right after the browser step
- Fixed the browser showing the sign-in success page in some cases where sign-in failed or was canceled
- Fixed `claude auth status` and other short commands leaving a lock behind on a Console profile, which made the next session hang for about a minute
- Fixed background sessions started on your claude.ai login using (and billing) an API key or token from the shell that started the background service
- Fixed more cases of a session moving to another sign-in in the background; these moves are now refused, with a message saying what works
- Fixed a second Enter in the exit dialog stopping background work after the move to the background was refused
- Fixed token counting on Amazon Bedrock sending the conversation to Bedrock when the `allowedProviders` managed setting does not allow it
- Fixed AWS `credential_process` helpers and Google Cloud default credentials failing when Claude Code is started without a `HOME` environment variable
- Fixed a session sometimes going back to an earlier permission mode after a subagent's plan was approved
- Fixed one invalid value in an Agent SDK `applyFlagSettings()` call silently discarding all settings from earlier calls; a call that would do this is now refused with an error
- Fixed sessions showing as waiting for input when a finished pull request only needed your own review or merge
- Fixed an unrecognized `teammateMode` settings value being ignored without a warning: `claude -p`, the startup warning and `claude doctor` now list it as a skipped entry (still not applied)
- Fixed `--worktree` skipping a `WorktreeCreate` hook from a plugin in `CLAUDE_CODE_PLUGIN_SEED_DIR` on the first run in a new home directory
- Fixed brief-mode sessions, such as Dispatch, sending a reply again after the turn had already replied
- Fixed Claude saying a working Atlassian, Asana or Sentry connector had failed in cloud sessions when a plugin listed it at a different URL
- Fixed Claude Desktop and SDK sessions listing a folder's own MCP servers (`.mcp.json`, local) as host-added or not at all, and not connecting WebSocket ones, after a folder move or pre-warmed start
- Fixed `/mcp` still listing a plugin's MCP server after a plugin reload removed it while it was connecting
- Fixed an MCP server staying "needs authentication", and its `mcp_tool` hooks being skipped, after a token refresh that was refused only for a moment
- Fixed MCP elicitation requests being cancelled without asking in headless mode after a server's connection was replaced during a tool call
- Fixed MCP tool calls from an SDK host answering "Not connected" after a tool call had reconnected the MCP server
- Fixed an MCP task getting stuck after its question was closed with Esc or asked again: the footer now says it needs your input, and Enter in `/tasks` shows the question again
- Fixed background MCP tasks that stopped updating after another call to the same server lost the connection, when a later call reconnects
- Fixed a background MCP task's question opening over a message you were still typing; it now waits until you send or clear the draft, and the spinner and turn timer keep running
- Fixed `worktree.sparsePaths` and sparse plugin and marketplace clones leaving out the repository's root files on older git versions, such as 2.34
- Fixed self-hosted runner sessions with several repositories being unable to use a repository added mid-session
- Fixed Claude asking for permission before reading your own artifact or its data
- Fixed deny and ask permission rules and hooks for the Artifact tool not applying in some cloud sessions
- Fixed Code Mode scripts ignoring a worktree entered with `EnterWorktree`, writing `~` paths into the project, and leaving `/mcp` showing an MCP server as connected after its sign-in expired
- Fixed words typed with a Yes at a permission dialog or plan approval not reaching Claude in Code Mode
- Fixed Claude starting work by itself when you resumed a session that ended during a Code Mode script; it now waits for your next prompt
- Fixed a missing OpenTelemetry `user_prompt` event for a message sent while tool calls run. The event has `delivery.mode: "mid_turn"` and the running turn's `prompt.id`
- Fixed the OpenTelemetry `user_prompt` event leaving out earlier messages' text when queued messages merged into one turn in VS Code, or when one message had an image
- Fixed a slash command's `allowed-tools` grants applying to background agents woken during or after its turn
- Fixed `/feedback` and `/bug` to upload other sessions only when they were recorded by the signed-in account or organization
- Fixed relative deny and ask permission rules (e.g. `Read(./.env)`) no longer covering the project after a `cd`; they now also apply in added directories
- Fixed deny and ask permission rules starting with `mcp__plugin_*_` missing a plugin's MCP server or tool spelled in another letter case
- Fixed deny rules not being applied to a permission approval that arrives after Claude Code restarts, in self-hosted runner and `claude remote-control` sessions
- Fixed a case where a committed `.claude/settings.local.json` could be treated as the user's own when Claude Code was started in certain subfolders of a repository
- Fixed some deny and ask rules not applying to certain Bash commands
- Fixed a gap in Bash permission checks where some compound commands could run without asking; these now ask for permission
- Fixed a case where a Bash allow rule could run a different program than the one it names
- Fixed a connector tool's approval prompt in cloud sessions being answered automatically while plugins were still loading
- Fixed some subagents changing an artifact that people outside your organization can see, or uploading files to it, without asking first when an allow rule is set or uploads were approved earlier
- Fixed some artifact publishes skipping the confirmation for pages that people outside your organization can see when "don't ask again" had been chosen for Artifact
- Fixed auto mode judging only the first change to an artifact that people outside your organization can see; its yes now covers that change alone
- Fixed a managed `strictPluginOnlyCustomization` lock on agents and skills not taking effect in sessions that were already running
- Fixed sandboxed commands being able to write to the native updater's download folder in some cases
- Fixed a case where the Bash sandbox did not fully protect a worktree's settings and hooks
- Fixed a case where the Bash sandbox did not fully protect a linked worktree's shared git folder
- Fixed `/teleport`'s stash choice in some unusual git states: it now stops and says what to do
- Windows: Fixed a start-up stall that could last about a second when a PATH entry sits under a folder your account cannot open
- Fixed `/resume` on Windows refusing or hiding sessions whose folder was recorded with a different drive-letter case or slashes
- Fixed an in-session `/resume` on Windows dropping a project's saved trust when the session was recorded with a different drive-letter case
- Linux: Fixed sandboxed Bash commands failing with `bwrap: Can't create file` when the working directory was below an `allowRead` folder inside a `denyRead`, such as under a symlinked home directory
- Fixed Claude Desktop's third-party deployments staying on "Stopping" until a token renewal finished (once it includes this version)
- Improved subagents cut off at the output token limit: they are now asked for the whole answer again, more briefly, instead of returning only its end
- Improved startup with a keyless Console sign-in or other Anthropic profile login: a token that is still valid is read without waiting for the credentials lock
- Improved the account email check: it now also refuses your email as a client's identity in scripts a command runs, file writes, web fetches and MCP calls
- Improved the `HTTPS authentication failed` message for private plugin marketplaces: it now says git's terminal prompts and askpass programs are disabled, and it also appears with newer git versions
- Improved the add-marketplace confirmations, plugin recommendation prompts and plugin install warning to say that plugins can run code on your computer, with access to your files and shell
- Improved the `claude --desktop` sign-in error to name the API key, provider or setting that stops a Claude account sign-in from working
- Improved the `/voice` "No audio detected" message on macOS and Windows: it now says where to pick your microphone
- Improved MCP tasks: Claude is now told when a task is waiting for your answer, and can point you to `/tasks`
- Improved `claude remote-control`: it now exits with status 4 when it stops by itself (single-session runs still exit 0) and 69 when it can't register, so a service manager can start it again
- Improved the messages shown when a background session can't use its session's API key or token: they no longer suggest adding the key to settings
- Improved the bundled dataviz skill's part-to-whole advice for static images and for parts with a natural order, such as age bands
- Changed sandboxed Bash commands to follow the normal permission flow by default; set `sandbox.autoAllowBashIfSandboxed: true` to keep running them without prompts
- Changed managed settings that turn the sandbox on: to keep commands running without prompts, set `sandbox.autoAllowBashIfSandboxed: true` in your highest-ranking managed source
- Changed read-only git commands to ask first in a repository that isn't the project's or one you trusted; name it with `--add-dir`, not the `additionalDirectories` setting, to run them without prompts
- Changed scheduled tasks and `/loop` to ask before running a skill that declares `allowed-tools` or hooks; add `Skill(name)` to `permissions.allow` to run it unattended
- Changed "Always allow" in Desktop, IDE and SDK hosts: a rule alone is offered only when saving it would allow that command again, so a scheduled task that relied on one can now wait for you
- Changed the sandbox to refuse sandboxed writes to `.claude` settings, skills, agents, commands and hooks in added directories, as it does in the launch folder
- Changed worktree isolation: an isolated worktree session or agent is now refused `git bisect run`, `git maintenance register|start` and `scalar`'s set-up commands, and is told what still works
- Changed plugin MCP bundles (`.mcpb`, `.dxt`) to unpack under the plugins directory, not `.mcpb-cache` in the plugin's folder, so read-only plugin folders load; one fetched by URL downloads again once
- Changed plugins of a remote marketplace that managed settings declare, enable and list in `prependPlugins` or `appendPlugins` to count as the organization's; `pluginDigests` is deprecated and ignored
- Changed plugin loading to skip, and `claude plugin validate` to report, some unsafe paths and links in a plugin's folder
- Changed nested skill loading: `.claude/skills` folders in `--plugin-dir` plugins no longer load from a session started above them; start Claude Code in the plugin folder instead
- Changed EnterWorktree to refuse a `WorktreeCreate` hook path that goes through a symlink inside the project; have the hook print the real path
- Changed tmux and iTerm2 teammates, and new sessions from the agents view opened with ←, to start in the session's folder instead of where the shell last ran `cd`
- Changed prompt suggestions in the terminal to refresh less often after 8 turns in a row started by background or scheduled tasks, saving usage until you press a key or return to the terminal
- Changed Esc on a background MCP task's question to "answer later": nothing is sent to the server, and the question stays in `/tasks`
- Changed `CLAUDE_CODE_MAX_CONTEXT_TOKENS` to also set the context window of unrecognized model IDs that start with `claude-`, such as a gateway's `claude-sonnet-latest`
- Changed `/login` to ask for permission to change your privacy settings
- Changed `/cost`, `$.session.usage()`, `--max-budget-usd` and the cost and token metrics to count a mod's `$.model.complete` and `$.model.classify` calls
- Changed the programs that Claude Code's sandbox starts for its own use, such as its network bridge, to run without Claude Code's sign-in tokens and API keys in their environment
- Changed ripgrep, local git commands and the sandbox runtime's own helper programs to run without the mTLS client key's passphrase in their environment
- Remote Control: Changed `/resume` and `/teleport` to disconnect first when the connected session has a share link, or when that can't be checked; run `/remote-control` to connect again
- Changed Claude Code on the web, cloud scheduled tasks and Cowork cloud sessions to start despite `sandbox.failIfUnavailable`: the hosted container has no command sandbox
- Changed requests for settings, permission rules, hooks or status over a cloud or self-hosted session's connection to return less or be refused; what applies in the session is unchanged
- Changed `claude -p` with no cached account data to wait for that data before its first request, so a first run in a clean environment can start a few seconds later
- Changed Claude's instructions to keep files you'll want out of its temporary scratchpad folder, which can be cleared
- Changed marketplace `ref` to accept the full ID of any commit on a branch or tag; clients before this version can't clone such a pin, so a marketplace pinned this way stops loading there
- Changed plugin marketplace and plugin downloads to use a CONNECT tunnel when `ALL_PROXY` is the only proxy set; a proxy that refuses CONNECT now fails them
- Changed `-p` and SDK runs in a worktree or submodule mounted into a container to apply `.claude/settings.local.json` allow rules only once the folder is trusted
- Changed self-hosted runners to refuse a session whose session folder or repository path is a symbolic link, other than a `checkout` hook's checkout
- Removed "ask your admin to raise it" from spend limit and shared budget errors in cloud sessions and under Remote Control
- [VSCode] Added prompt suggestions wherever the terminal shows them: Tab accepts the suggested next prompt; `promptSuggestionEnabled: false` in Claude Code's settings.json turns them off
- [VSCode] Added a Console sign-in that creates no API key
- [VSCode] Added a field to paste the redirect URL when signing in to an MCP server from the panel in SSH, WSL and container windows
- [VSCode] Fixed the model picker's check mark staying on the old model after Claude Code restarted on another model or the model was switched over Remote Control
- [VSCode] Fixed the effort selector offering levels above the effort cap set by your organization or the `maxEffortLevel` setting
- [VSCode] Fixed the sign-in screen offering sign-ins that the managed `allowedProviders` setting refuses
- [VSCode] Fixed the permission prompt for MCP tools not saying why Claude Code asks when a safety check raises the question
- [VSCode] Fixed the message for organization settings that couldn't load saying to run a command again; it now says to try again, matching the tab's Retry link
- [VSCode] Improved the note shown for an untrusted folder: it now says why the extension is off and how to turn it on
- [VSCode] Improved the error shown when the system refuses to run Claude Code: it now says your IT team can allow a blocked program
- [VSCode] Improved the sign-in card to say what to do when the browser shows a connection error for localhost
- [VSCode] Changed the install link's marketplace confirmation button to "Trust marketplace and continue"
- [Claude Code on the web] Fixed new cloud sessions cutting MCP tool descriptions loaded through tool search at 4,096 characters; the limit is now 16,384, as in other Claude Code sessions
- [Claude Tag] Fixed artifact links pasted in Slack getting no card when the poster's Claude sign-in had expired in a workspace their organization doesn't manage; a plain card now appears

## 2.1.323

- Added Code Mode, an experimental opt-in in which Claude writes JavaScript to call its tools; see https://code.claude.com/docs/en/code-mode to turn it on, or to turn it off for an organization
- Added `engines["claude-code"]` to `plugin.json`: plugins outside their stated Claude Code version range are not installed, updated or loaded, and install and update pick the newest version that fits
- Added type checking of a plugin's TypeScript hooks module to `claude plugin validate`; each finding is a warning, and `--strict` fails on it
- Added to `claude plugin validate` the `$` nouns a mod's `engine.create` hook adds, withholds or replaces
- Added support for `CLAUDE_CODE_AUTO_MODE_MODEL` in managed settings for Claude Desktop sessions on third-party providers (takes effect once Claude Desktop includes this version)
- Added an options menu (stop, switch to usage credits, upgrade) when a model needs usage credits that are turned off or used up
- Added a progress heartbeat every 30 seconds while hooks run long in `claude -p` and SDK sessions, so a host such as Claude Desktop won't end the turn as hung (once it includes this version)
- Added `.docx` support to Artifact tool asset uploads
- Added a `/diff to close` hint to the diff panel, and the keys that focus and close a panel to the `?` shortcut guide
- Added a start-up warning for Bash allow rules with a `*` in a variable's value, such as `Bash(PORT=* npm run dev)`
- Added a warning when a plugin's language server can't start, naming the server and what to check
- Added a one-time startup notice naming `CLAUDE_CODE_PERFORCE_MODE` when Perforce settings are found and the mode is off
- Added `CLAUDE_CODE_DISABLE_AGENT_PROGRESS_SUMMARIES` (available since 2.1.318): set it to `1` to turn off subagent progress summaries and the requests that write them (anthropics/claude-code#86879)
- Added `CLAUDE_CODE_RESUME_HINT_COMMAND`, which a program that starts Claude Code can set to have the exit hint name its own resume command
- Added `unsetOptionCount` to the `claude plugin install --json` result: how many `userConfig` options are not yet set
- Added `isPromptCovered` to the props a mod's pane is drawn with, telling it when a dialog or a field above the prompt covers the prompt
- Fixed running `/compact` again, or after a command such as `/context`, summarizing away a message that Claude had not answered yet
- Fixed a resumed session joining your next message to an old interrupted message that was not resumed
- Fixed a memory spike at the next prompt after Claude changed a very large file
- Fixed a setting saved in a running session undoing a hand edit made to `settings.json` moments earlier; a settings file you delete during a session now stays deleted
- Fixed `claude plugin` commands and `claude mcp list` signing you out of a Console profile when they ended while the token was being renewed
- Fixed Edit and Bash running out of memory on certain `/proc` files, and Edit hanging or running out of memory on devices and named pipes
- Fixed Claude Code failing to start, or to clear stored credentials at sign-out, when saving its configuration file failed with "Out of memory"
- Fixed requests sent without streaming failing on errors that streamed requests recover from, such as a rejected image, thinking block or beta header
- Fixed `ExitWorktree`, the worktree exit dialog and `/resume` leaving the session in the wrong folder when the folder the shell was in before entering the worktree had been deleted
- Fixed accents and other combining marks sometimes landing left of the text, leaving stale copies on screen, or silently disappearing when text wraps
- Fixed the last key of a key chord, such as Enter in ctrl+x enter, acting on a dialog's text field when the chord's own action isn't available there
- Fixed `ps` processes piling up when the process listing Claude Code runs before stopping a command takes too long
- Fixed subagent transcripts and large tool results being saved apart from the session's transcript after entering a worktree created by a `WorktreeCreate` hook or belonging to a nested repository
- Fixed a session on a named Anthropic profile moving to another sign-in when `/fork`, the Left arrow or `--bg` continued it in the background; reopen any session that was open during the update
- Fixed a background session sending a conversation under another sign-in when its named Anthropic profile is missing, changed or overridden; it now stops and says so
- Fixed a session on an API key, auth token or workload identity from its shell (not a setup token) moving to another sign-in in the background; it now stops and says so
- Fixed MCP tool calls ending in the sign-in server's error, such as `TOKEN_EXPIRED`, instead of asking you to sign in again
- Fixed an expired claude.ai login showing "Credit balance too low" when a saved Console key or `ant auth login` profile without credit was used instead
- Fixed a session on a named Anthropic profile being handed to an older background service that could not keep its sign-in; it now says to restart the service
- Fixed a background session's sign-in leaving the previous account's login or other credentials in place; it now clears them for every session on the computer, and a refused sign-in can leave no login
- Fixed background sessions moving between a profile and the stored login when an update restarted them
- Fixed sessions opened before a sign-in keeping signed-out feature flags after the sign-in
- Fixed sessions that kept failing after a Claude apps gateway sign-in expired: once you sign in again with `/login` in another terminal, they carry on at the next message
- Fixed the billing notice naming your `ant auth login` organization when a custom `X-Api-Key` header is set
- macOS: Fixed "Not logged in · Please run /login" coming back right after a successful `/login` or a token refresh when the keychain was slow to answer
- Fixed turns failing in Claude Desktop when an organization's gateway answers an expired token with 403: Claude Code now asks Desktop for a fresh token and retries
- Fixed the error shown when Amazon Bedrock refuses your account a model: it no longer says to refresh your AWS credentials, it says to enable the model
- Fixed the `awsAuthRefresh` or `gcpAuthRefresh` command sometimes running twice for one request when three or more sessions needed a fresh sign-in at once
- Fixed the `claude -p` warning about an ended claude.ai login to say that `claude auth logout` also removes saved MCP server logins and plugin secrets
- Fixed Bash permission prompts offering "don't ask again" for commands that write to sensitive paths such as `.git` or `.claude`, where the saved rule did not stop the next prompt
- Fixed a case where some `lsof` commands ran without a permission prompt
- Fixed Bash commands that write a file with `cat > file <<EOF` being shown as "Read 1 file"
- Fixed a case where Bash permission checks judged an `rm` from the wrong folder and skipped the dangerous-removal prompt under bypass permissions or a Bash allow rule
- Fixed `--permission-mode auto` or a settings `defaultMode: auto` starting in a mode that could allow more when auto mode was unavailable. It now starts in Manual mode, which asks first
- Fixed plan files sometimes being written outside the project when `plansDirectory` is set; a write that can't be shown to stay inside the project is now refused
- Fixed a permission prompt when Claude read the output of its own background command or agent after entering a worktree
- Fixed a case where Bash permission checks missed part of a command
- Fixed a case where the Bash sandbox could switch off during a session
- Fixed Bash allow rules with an attached wildcard, such as `Bash(ls*)`, skipping the permission prompt in some cases; a rule that names a variable, such as `Bash(NODE_ENV*)`, now asks
- Fixed auto mode running behind a gateway at `ANTHROPIC_BASE_URL` on a model whose gateway name contains "haiku"; such a model, other than `claude-haiku-5-5`, is now refused, as Haiku 4.5 is
- Fixed Bash deny and ask rules missing some commands run through `sudo`, `env` and similar wrappers
- Fixed Bash allow rules written with combined `sudo` flags skipping the permission prompt in some cases
- Fixed `sandbox.excludedCommands` letting a command that it does not name run outside the sandbox in some cases
- Fixed a case where the Write and Edit tools could write to a path covered by a `Read` deny rule
- Fixed a case where a Bash command ran without a permission prompt for zsh users with certain non-default shell options set
- Fixed the Bash sandbox not fully protecting Claude Code's own config on installs still using the legacy config file
- Fixed a permission prompt from a mod's `tool.check` hook naming every plugin hooked on the tool instead of the one that asked
- Fixed sandboxed commands being able to read Claude Code's file checkpoint copies under the config directory
- Fixed a rewind sometimes changing your permission mode
- Fixed project settings sometimes being read through a symbolic link that leads to a different folder than the one Claude Code checked
- Fixed HTTP hooks failing with HTTP 500 on Linux when `CLAUDE_CODE_SUBPROCESS_ENV_SCRUB` is set and `sandbox.enabled` is off
- Fixed `claude -p` and the Agent SDK running Bash unsandboxed when `--settings` or SDK settings that turn the sandbox on fail validation; Claude Code now stops at start-up and names the invalid setting
- Fixed `/export` silently stopping early after a long run of calls to an MCP tool that is no longer loaded
- Fixed earlier MCP tool calls missing from a resumed conversation, and lines repeating in scrollback, when the server connects late
- Fixed `claude mcp add --help` splitting long example commands across lines in narrow terminals and pipes, so a pasted example ran without its header
- Fixed plugins with `defaultEnabled: false` staying off in a claude.ai chat's cloud session after you turn them on in claude.ai
- Fixed `/fast on` and `/fast off` on Vertex not asking a plugin's `config.set` hook, as the `/fast` menu does
- Fixed documents created through the Claude Docs connector not opening in your browser when you work in a terminal
- Fixed the misleading "not cached" error for a plugin only a repository's settings enable: it now says it isn't installed, gives the install command, and shows in text and stream-json `-p` runs
- Fixed mods being able to reword Claude Code's own confirmation questions
- Fixed a mod's hot reload sometimes ignoring a file created just after a failed reload
- Fixed marketplaces named `npm`, `pip`, `uv`, `cargo`, `github` or `gh` being refused as reserved names
- Fixed a stopped MCP call, or a stopped shell command in fullscreen, reading as "Called" or "Ran" in a collapsed tool group: it now says no result was recorded and shows its input
- Fixed load errors of plugins enabled by managed settings going only to the debug log in SDK and Desktop sessions: `init.plugin_errors` now lists them
- Fixed plugin installs hiding what a plugin's install command wrote to stderr when that command succeeded, such as a note that the plugin has no skills yet
- Fixed one malformed entry in a plugin marketplace's `renames` map making Claude Code ignore the marketplace's other renames
- Fixed `claude --bg --safe-mode` sessions stopping at startup to ask about project MCP servers that safe mode never starts
- Fixed MCP link prompts offering Accept for non-http links without saying the link wouldn't open
- Fixed `/mcp` and `/plugins` opening an MCP server's page with the cursor on "Disable" when the server needs authentication but still holds its sign-in; the page now offers "Reconnect" and opens on it
- Fixed plugins with a version list in `enabledPlugins` staying off with no message: `/plugin` and `claude plugin list` now say why
- Fixed plugins and marketplaces failing to install on Windows when the path of a cloned file reaches 260 characters
- Fixed a Stop pressed right after sending a message showing as an error in remote and SDK sessions while a `UserPromptSubmit` or plugin prompt hook was still running
- Fixed an MCP server staying disconnected with no tools after an Agent SDK app or `claude -p` caller removed and re-added it, when a tool call had tried to reach it in between
- Fixed text-output `claude -p` runs printing nothing to stderr when a `--plugin-dir` mod's hook hangs or crashes the hooks worker
- Fixed SDK sessions giving an MCP server named by `--allowedTools` or an `mcp_tool` hook less than 2s before the first turn when settings lowered `CLAUDE_CODE_MCP_STARTUP_WAIT_MS` after start-up
- Fixed headless sessions ending when an SDK host sent a null entry in an MCP server's tools list
- Fixed WebFetch dropping empty table cells and shifting later values a column left
- Fixed temporary files of a session that had changed directory being left behind when the session expired under `cleanupPeriodDays`
- Fixed managed settings (`managed-settings.json`, `managed-settings.d`) sometimes being missed at start-up while another program was rewriting the file: start-up now reads such a file a second time
- Fixed `.claude/settings.local.json` not being ignored globally when the folder became a git repository later, or on a new machine
- Fixed `/diff` waiting for Claude to finish before closing the diff panel in fullscreen
- Fixed `/memory` showing wrong or roundabout paths for folders whose names start with the working directory's or home folder's name, and losing slashes in the file path on Windows
- Fixed a broken emoji character in a tool call's parameter name being resent with later requests, which strict JSON parsers reject
- Fixed a collapsed tool call looking as if it ran after you rejected it with a reason: it now shows "Not run · rejected"
- Fixed a case where part of a saved session could be lost on NFS or FUSE file systems when Claude Code discarded a reply
- Fixed WebFetch not rechecking organization policy and `CLAUDE_CODE_DISABLE_WEB_FETCH` at each call
- Fixed file titles, app names and session names in @-mentions from claude.ai and the desktop app sometimes being treated as text you typed
- Fixed a multi-row status line being pushed off screen by a long prompt in the fullscreen renderer
- Fixed a case where certificate errors behind a TLS-inspecting proxy persisted when the proxy itself is reached over `https://`
- Fixed Pro and Max accounts being offered feedback drafts that their organization would refuse
- Fixed Claude in Chrome's policy message telling people to contact their admin when no admin setting can turn it on
- Fixed the artifact preview sometimes opening a different artifact than the one Claude just published
- Fixed certificate name-constraint errors being retried for minutes; they now fail at once with a message that says what to fix
- Fixed `claude --teleport` opening an empty session when the server could not find the session's history, and `claude -p --teleport` exiting without an error when the resume failed
- Fixed a misspelled keybinding modifier, such as `ctl+k`, binding the bare key; the binding is now ignored
- Fixed `/btw` answers and recaps sometimes including earlier replies from the conversation
- Fixed start-up requests switching from an organization's managed proxy and CA settings to user-set ones when a read of the managed settings file failed
- Fixed Claude giving a wrong reason when a new message interrupted a file it was sending you
- Fixed `CLAUDE_CODE_RESUME_INTERRUPTED_TURN` re-running a turn that a hook's `continue: false` had stopped
- Fixed Claude being told that automatic model switching is off when safeguards stopped a subagent whose model had no other model to switch to
- Fixed the changed-files list of remote sessions leaving out files added with `git add -N` before the first commit
- Fixed some Claude in Chrome tool calls, such as `browser_batch`, not showing the tool's name in the fullscreen transcript (ctrl+o) or in a subagent's progress
- Fixed subagent progress summaries skipping an update when the reply took between 10 and 20 seconds
- Fixed `claude doctor` and `/status` saying a linked managed settings file is still read when it could not be read
- Fixed an interactive `--chrome` session giving no reason for starting without Claude in Chrome when your organization's policy turns it off: a line now says so
- Fixed the `/rewind` list on network paths and hung folders: it named every tracked file as changed, was slow to show labels, and showed none at all when a file read never returned
- Fixed `--debug` and `--debug-file` replacing a file named `latest` in the debug log's folder
- Fixed a timed-out feedback send being reported as too large; it now says the request timed out
- Fixed screen reader mode cutting off an announcement when the system clock moved forward while it was being read
- Fixed screen reader mode dropping dictated or pasted text, and emoji, typed into an answer to a question or permission prompt
- Fixed the name label under permission and plan dialogs hiding part of some agent names
- Fixed a case where pressing Ctrl+C just as `claude update` finished removed the `claude` command
- Fixed the fullscreen header naming the session's effort level for a viewed subagent on a different model, which that subagent doesn't use
- Fixed the model picker and `/model` showing a picked effort level that `CLAUDE_CODE_EFFORT_LEVEL` overrides
- Fixed the tip after a slow worktree creation suggesting a `sparsePaths` list without `.claude`, which left worktrees without your project settings and rules
- Fixed the newest model's highlight missing from the `/model` picker
- Fixed `/upgrade` and Ctrl+clicked links in fullscreen failing silently when no browser can open: the address is now shown
- Fixed the Claude apps gateway's JSON logs escaping newlines and other control characters in a message twice
- Fixed terminal control sequences in a subagent's message taking effect instead of showing as plain text when the message is expanded
- Fixed Claude in Chrome setup saying `/chrome` finishes the connection; it now tells you to restart with `claude --chrome`
- Fixed the Option-key hint appearing while typing ø or π inside words on Danish, Norwegian, Faroese and Greek keyboard layouts
- Fixed a Claude Desktop session getting stuck as busy after another of your sessions sent it the same message twice or many messages at once
- Fixed long tool results staying on disk after a session run with `--no-session-persistence`; they are now removed on normal exit, Ctrl+C or SIGTERM
- Fixed `PreCompact`, `PostCompact` and post-compaction `SessionStart` hooks not receiving `agent_id` and `agent_type` when a subagent compacts
- Fixed `CLAUDE_CODE_TRANSCRIPT_LOCAL_GC` dropping messages from the saved transcript when another process rewrote the file while it was being trimmed
- Fixed the "Now using usage credits" notice repeating or not showing past the weekly Fable limit when Claude Code made a quick side request on a smaller model, such as naming the session
- Fixed Fable's weekly limit showing no reset time and no options menu in the terminal
- Fixed a wait chosen in the usage limit menu silently moving to a later reset when its request was refused; the menu now opens
- Fixed the spend limit menu offering a lower limit when your current limit couldn't be loaded
- Fixed `/usage` hiding limit bars for setup tokens and `CLAUDE_CODE_OAUTH_TOKEN`: it keeps the session and weekly bars and says why the rest are missing
- Fixed `/usage` showing a whole-session percentage beside a subagent type's name, and saying sessions ran 8 hours when it only counts hours with requests
- Remote Control: Fixed sessions showing as disconnected for a minute or more after a network change such as switching Wi-Fi or reconnecting a VPN
- Fixed Remote Control showing nothing while Claude Code asks whether to use usage credits: the question now also shows in the Claude app
- Fixed Remote Control showing a session as running while it waited on a permission prompt that can only be answered in the terminal
- Remote Control: Fixed `claude remote-control` reconnecting as a new computer when restarted in the same folder more than 4 hours after it stopped; it now keeps its identity for up to 30 days
- Remote Control: Fixed sessions left running at shutdown, and finished sessions holding their slot, when the disk stops responding
- Remote Control: Fixed other devices and phone notifications not showing what Claude is asking permission for when `DISABLE_TELEMETRY` or `DO_NOT_TRACK` is set
- Remote Control: Fixed the host exiting, or stopping reading a session's output, in verbose or debug mode when a tool call's `command` was a number, boolean or object
- Remote Control: Fixed a host that could stall after sessions failed to start in folders on a filesystem that had stopped responding
- Remote Control: Fixed sessions from the desktop app showing as idle on your phone while background subagents were still running
- Fixed the Agent SDK's `managedSettings` ignoring the Remote Control, agent view, Workflows and Artifact off switches
- Fixed OpenTelemetry export failing silently when an `otlp` exporter had an endpoint but no `OTEL_EXPORTER_OTLP_PROTOCOL`: it now defaults to `http/protobuf`
- Fixed OpenTelemetry export to the default `localhost:4318` endpoint going through a configured proxy
- Fixed one malformed `OTEL_RESOURCE_ATTRIBUTES` entry dropping all of that variable's attributes from the OpenTelemetry resource; the others are now kept, and `/status` names the one left off
- Fixed OpenTelemetry `user_prompt` events and interaction spans recording a background agent's reply when `OTEL_LOG_ASSISTANT_RESPONSES=0`
- Fixed OpenTelemetry exports failing when a proxy took over 10 seconds to reach the collector; it now has 25 seconds, also the most that `OTEL_EXPORTER_OTLP_TIMEOUT` can allow (previously 30)
- Fixed OpenTelemetry `agent.name` showing a user-defined subagent's name instead of `custom` when an official plugin's skill launched it
- Fixed `claude agents` showing a status from an earlier turn after a session resumes
- Fixed read-only git commands needing approval, or being refused under `claude -p`, when `CLAUDE_CODE_SUBPROCESS_ENV_SCRUB` is set on Linux
- Fixed `claude agents` losing a typed prompt: Esc now needs a second press to clear it, and ctrl+y restores it
- Fixed the move-to-background key doing nothing in `claude attach` and `claude agents` sessions; to detach with Ctrl+B d, press d within 800 ms of Ctrl+B
- Fixed background sessions ignoring a `DISABLE_ERROR_REPORTING` set only in your shell when the background service started without it
- Fixed false "needs input" notifications in `claude agents` after replying to a blocked session, and repeated ones after a background turn ended with no text and only basic tools such as Bash or Read
- Fixed `claude -p` silently using another model in text output when settings block the requested one; it now warns on stderr
- Fixed `claude -p` printing notes about `deniedModels` and `availableModels` entries on every run; `/status` and `claude doctor` still list them
- Windows: Fixed some file-reading Bash commands running without a permission prompt when given a wildcard or a list of files
- Windows: Fixed Claude Code running a `.cmd` or `.bat` wrapper found beside a program's `.exe` in the same PATH folder (a `git.cmd` next to `git.exe`, say); it now runs the `.exe`, as `cmd.exe` would
- Windows: Fixed shell commands failing with "Working directory was deleted" on drives where a folder's real path can't be resolved
- Fixed a cloud session's history becoming unreadable if its machine stopped just after the history was rewritten
- Fixed scheduled tasks from an ended session sometimes not running after another session in the same folder used `/clear`, `/resume` or `/branch`
- Fixed an approved plan being answered with "You are not in plan mode" when the approval arrived after the session's process had restarted, in cloud, self-hosted runner and SDK sessions
- Cloud sessions: Fixed an answer to Claude's question being lost after a restart in a long conversation
- Fixed a message dropping out of a cloud session's conversation when the session restarted before Claude replied
- Cloud sessions: Fixed Claude saying an attached image is missing when the message names its file
- Fixed a resumed cloud session making a model call nobody asked for when files arrived right after a chat's first reply
- Fixed streamed replies in cloud sessions missing text from the middle when the session's container shut down partway through a reply
- Fixed skill files sent from Cowork cloud sessions sometimes failing to upload on the first try
- Self-hosted runner: Reverted the exit code of an on-demand runner whose work order was superseded to 1; 2.1.321 and 2.1.322 had changed it to 0
- Improved sign-in errors in `/login` and `claude setup-token` for a rejected, unreachable or timed-out request: they now say what happened and what to check
- Improved Bash permission checks so the same command more reliably gets the same answer on a slow or busy machine
- Improved Bash permission checks: some commands that could run differently from how they were checked now ask for permission
- Improved `/mcp` to show how many of a server's tools were left out because the API would reject their input schema, and why
- Improved the "Not now" choice when Claude Code asks to turn on the mods it writes in a session: it now says when they load
- Improved the error for an MCP tool call whose connector ID is mistyped by a character or two: for a server that the host application registered, it now names the tool to call
- Improved Claude Desktop and cloud sessions for claude.ai accounts with more than 2,000 plugins turned on: a shorter wait at startup, and Claude can now say why plugins are missing
- Improved memory use with many subagents: a finished subagent's transcript is freed sooner instead of staying in memory while later subagents run
- Improved installing with the install script: the latest version is no longer downloaded twice
- Improved WebFetch speed and memory use on deeply nested pages
- Improved the `cleanupPeriodDays` cleanup to count folders it can't read as errors
- Improved the Claude apps gateway's `/v1/models` to state `max_input_tokens` for models whose context window is certain on every upstream
- Improved `ToolSearch` to say when a tool Claude searched for by its short name is already available, instead of only reporting no match
- Improved start-up on Linux when `/home` is an autofs map: Claude Code no longer looks up files in `/home` itself. Set `CLAUDE_CODE_AUTOMOUNT_ROOTS` for a map root deeper than one folder below `/`
- Improved the Fable limit message in `-p`, SDK, IDE and cloud sessions: it now says when the limit resets, along with how to continue
- Changed `/security-review` to ask before Claude runs it, and skills' inline git commands to stop in bare-repository worktrees and similar folders until you allow them, outside auto mode and bypass
- Changed how many messages each of your sessions on the same machine can send the others without a prompt from you, from about 20 to 100,000
- Changed the number of messages a Claude Desktop Code tab session can send to your other sessions before it waits for you to type again from 20 to 100,000
- Changed organization settings and policy requests to no longer use a proxy set only by `ALL_PROXY`; set `HTTPS_PROXY` if your network needs a proxy for them
- Changed the context window assumed for a model ID that Claude Code doesn't recognize from 200K to 1M; use `/autocompact` to compact earlier, or `CLAUDE_CODE_DISABLE_1M_CONTEXT=1` to keep 200K
- Changed sessions on other vendors' models with a smaller window: once full, they can fail every turn until `/clear`, so set `CLAUDE_CODE_DISABLE_1M_CONTEXT=1` before they fill
- Changed Claude Code's own ripgrep and most internal git commands to run without most of its sign-in tokens and API keys, so a credential helper or hook under such a git command no longer finds them
- Changed `MCP_SDK_GENERATION=v1` to run the v2 MCP client in a compatibility mode (earlier handshake, relaxed OAuth sign-in checks), because the v1 MCP client is removed
- Changed the tool Claude uses to finish an MCP server sign-in so that it asks you to confirm, even in bypass and auto modes; where nobody can be asked, such as in `dontAsk` mode, use `/mcp`
- Self-hosted runner: Changed a session at a connector's approval prompt or sign-in inside a running tool to be released as paused at the idle or lifetime limit; a late answer resumes from a fresh clone
- Changed artifact updates to ask first, even under an allow rule, when people outside your organization can see the artifact or Claude can't check who can
- Changed `glab config set` without `--global` or `--host`, and `glab config edit --local`, to fail read-only inside the Bash sandbox; run them outside it
- Changed the Bash sandbox on macOS, Linux and WSL to ignore write access granted through a symlink in a writable folder that leads elsewhere or to a missing path; grant the real path instead
- Changed "don't ask again" so an allow rule that looks like it holds a secret, or would be saved to a `settings.local.json` that git tracks, lasts for the session only and isn't saved
- Changed the sandbox on macOS and Linux: `git worktree add`, `move` and `remove` now fail read-only, as do commits in a worktree the session wasn't started in or given, even one inside the project
- Changed start-up to stop when a `--settings` file isn't valid JSON and has a `sandbox` key, even one that turns the sandbox off
- Changed what happens when a tool's permission check fails with an error after a `PreToolUse` hook returned "allow": Claude Code now decides the call as if no hook had answered
- Changed what happens when a tool's permission check fails on input that a `PermissionRequest` hook rewrote: Claude Code now asks again, or refuses the call where nobody can answer
- Changed the GitLab merge request badge to show only for the repository a sandboxed session opened in
- Changed the `claude mcp add --help` example to a local command
- Changed mods: a `*`, namespace or negated hook on `engine.create` now only observes. To add or withhold a `$` noun, hook `engine.create` by name
- Changed `claude plugin validate` to fail a mod whose `engine.create` hook isn't written in the one accepted form; installed mods keep loading
- Changed marketplace and plugin installs to fail when a git submodule isn't on the commit its repository records
- Changed project (`.mcp.json`) MCP server approvals to match the server's exact name; an approval entry written in another spelling now asks again
- Changed self-hosted runners under `--trust-workspace false` and VS Code sessions in an untrusted folder: the repository's settings can no longer disable your hooks or turn plugins on or off
- Changed `tool.list` plugin hooks so the tools they add or remove apply to the model and every agent
- Changed `claude plugin install` and `/plugin` to show a warning instead of success when a plugin's install command writes to stderr
- Changed claude.ai chats and Cowork tasks to check a plugin file for secret keys before sending it, and to ask first if it may hold one
- Changed `claude rm` and the agents view to say a session is removed from the list, not deleted; `claude rm` help says the conversation is kept and `claude --resume` lists it
- Changed `/stickers` to say that the sticker pack is all claimed for now, instead of opening a page in the browser
- Changed a managed settings `policyHelper` to no longer take environment variables from user or `--settings` files; set what it needs in managed `env` or the launching shell
- Changed a `/skill` or `@file` typed between two files picked in claude.ai or the desktop app, or after a picked file and a link, to no longer take effect
- Changed split-pane agent teammates to check that requests come from their team lead: one that outlives its lead has its asks refused, and plan approvals must be re-sent after `/clear` or `/resume`
- Changed worktree creation to refuse checkouts whose `.git` folders are links or hold hard links, such as git-new-workdir layouts and `cp -al` copies; use a plain clone
- Changed what Claude is told after safeguards stop a forked skill or a workflow agent: retry with a narrower prompt or tell you, instead of doing the work itself
- Changed browser tool calls (Claude in Chrome, the desktop browser pane) to refuse some escaped or JSON-text inputs and tell Claude how to respell them
- Changed workflows so that a prompt an app marks as not typed no longer reaches their agents as your request
- Changed computer use on macOS to refuse key chords that hold Space with Control or Option, and more system shortcuts that need your grant
- Changed first-run setup in Terminal.app to name the "Use Option as Meta key" setting, what Option stops typing, and how to undo it before you agree
- Changed the maximum of `CLAUDE_CODE_OVERLOADED_RETRY_MAX_DELAY_MS` from 64000 to 300000
- Changed workflows in the desktop app's Code tab to pause at a usage limit and continue after it resets
- Changed the spend limit and 1M context errors, and `/usage-credits`, in cloud sessions and under Remote Control: they no longer give a web address
- Changed which MCP servers are reported by name in OpenTelemetry exports to follow the current connector directory
- Changed `/logout` in a background session, which had no effect: it now signs out every session on the computer, deletes stored MCP logins and plugin secrets, and ends the session, as in a terminal
- macOS: Changed the Bash sandbox so `lsof` and similar tools may show less about processes a command did not start
- Changed cloud scheduled tasks: a `PostToolUse` hook from your own settings can no longer replace the plan in `ExitPlanMode`'s result
- Changed `CLAUDE_AUTOCOMPACT_PCT_OVERRIDE` in Anthropic-hosted cloud sessions to stop applying to auto-memory extraction and, in some sessions, to `/btw`; the main conversation still follows it
- Removed the `subagentStatusLine` setting: subagent rows always use the default look, and settings files that still hold the key load as before
- Deprecated a plugin's `agent` setting: it still applies, and now warns at startup, in `claude plugin list` and in `claude plugin validate`
- [VSCode] Added a Claude Code trust prompt before the first session in a folder you haven't trusted; declining leaves the folder's settings and MCP servers unused
- [VSCode] Added the live output of a running Bash or PowerShell command to the chat, under the command's card
- [VSCode] Fixed a response that was discarded because its tool call could not be parsed still showing after Claude retried
- [VSCode] Fixed a queued message missing from a conversation or fork when it directly followed a compaction summary
- [VSCode] Fixed the "Buy usage credits on claude.ai" button counting as agreement to pay for Fable while usage credits were off
- [VSCode] Fixed the "extensions want to relaunch the terminal" warning coming back on open terminals after every window reload or restart
- [VSCode] Fixed "Couldn't load this conversation's saved history" appearing in a new chat whose Claude process had restarted before the first prompt
- [VSCode] Fixed the sign-in screen showing the login choices again after a pasted code; it now shows "Signing in…" until the sign-in finishes
- [VSCode] Fixed the "You've hit your Fable limit" line staying in the VS Code and JetBrains panels after you pick another model
- [VSCode] Fixed the Fable usage warning in the VS Code and JetBrains panels naming usage credits when they're off or used up
- [VSCode] Fixed the diff tab not opening for multi-line edits on files with CRLF line endings
- [VSCode] Fixed dictation continuing to record after switching sessions
- [VSCode] Improved sign-in errors behind TLS-inspecting proxies: a certificate failure now says what to do, as the terminal does
- [VSCode] Changed opening a Claude Code on the web session in a folder where Claude Code's sandbox is on: the extension no longer switches to the session's branch for you, and the dialog says why
- [Claude Code on the web] Improved the message when a file fails to upload to a cloud or Remote Control session: it now gives the reason, such as too many pages, a password or a time-out
- [Claude Code on the web] Improved adding a repository Claude can't access to a cloud session: a short message and a Reconnect GitHub button replace the long error
- [Claude Code on the web] Fixed self-hosted sessions staying on "Starting Claude Code" after it had started, when you reopened a paused session without sending a message
- [Claude Code on the web] Fixed a paused session in a self-hosted environment sometimes still showing "Sending" and a Stop button under the "Session paused" banner
- [Claude Code on the web] Fixed pull request updates from GitHub Enterprise Server linking to github.com in cloud sessions; new updates link to your own server
- [Claude Code on the web] Improved the message when some network secrets can't be added to a new cloud environment: it lists each host, says why where it can, and stays until you dismiss it
- [Claude Code on the web] Fixed very large GitHub Actions job logs and run log archives failing to download or being cut off in cloud sessions
- [Claude Code on the web] Improved the new-session repository picker when GitHub single sign-on hides organizations: it now says so even with other repositories listed, and links to reconnect GitHub
- [Claude Code on the web] Fixed new cloud sessions started from the iOS app with a repository not getting a branch of their own
- [Claude Code on the web] Fixed an open cloud or Remote Control session's page staying "Disconnected" after a few minutes of failed connections; it now tries to reconnect by itself
- [Claude Code on the web] Fixed Try again on an open cloud or Remote Control session's "Connection lost" card sending "Try again" as your message; it now tries to reconnect instead
- [Claude Code on the web] Fixed the Stop button disappearing from a cloud session five minutes into a reply that had shown nothing yet while Claude was still working
- [Claude Code on the web] Fixed an approval prompt sometimes disappearing from a tab left open after a self-hosted runner released the session while it waited for your answer
- [Claude Code on the web] Added a failure notification when a scheduled task's run can't start because its settings require a sandbox that isn't available where it runs
- [Claude Code on the web] Improved the Git providers page when your GitHub sign-in has expired: it now asks you to reconnect instead of silently hiding organizations you can link
- [Claude Code on the web] Fixed removing a repository from a scheduled task silently moving its GitHub trigger to another repository; Save now waits until you pick one
- [Claude Code on the web] Fixed git clones and fetches that take longer than ten minutes in a cloud session sometimes being cut off at the very end
- [Claude Code on the web] Added the No repository option to the repository picker for new sessions on a self-hosted environment
- [Claude Code on the web] Added a warning to a cloud session's Delete dialog when deleting it will pause scheduled tasks that run in that session
- [Remote Control] Fixed your own session saying its environment was deleted when you deleted nothing; it now says your computer is no longer connected
- [Remote Control] Fixed some sessions still showing as running in the session list after the computer disconnected before Claude started; they now show an error mark or as idle
- [Remote Control] Added a Try again button to the error shown when the computer running your session is signed out of Claude Code
- [Claude Tag] Added Claude Tag sessions started in Slack to the Compliance API on Enterprise plans, in beta: list the sessions and read their transcripts
- [Claude Tag] Added a confirmation step when an admin turns off Claude Tag for the organization, with a dialog that says what stops
- [Claude Tag] Fixed scheduled tasks in a Slack channel moved between Enterprise Grid workspaces failing to use Slack until someone posted there
- [Claude Tag] Fixed the Approve and post card in a DM with Claude appearing for private or Slack Connect channels, where Claude can't post; Claude now gets the reason and shows no card
- [Claude Tag] Added a Retry button to a Slack channel's Configure page for when its settings fail to load
- [Claude Tag] Added a Scope filter to the Network events tab of Claude Tag's Activity page, so admins can download one scope's events instead of the whole organization's
- [Claude Tag] Fixed Remove connector in Claude Tag admin settings being refused when access bundles also held its credentials; it now removes those set on the connector and leaves the bundles' own
- [Claude Tag] Fixed the Channels tab in Claude Tag admin settings splitting a workspace from its channels across pages; channels now appear right under their workspace
- [Claude Tag] Fixed the Set for Claude Tag link on the Cloud environments admin page not leading to the environment setting; it now opens the Slack page's Advanced tab, where you set it
- [Code Review] Added a Download CSV button to Code Review admin settings: export review costs per repository by month, week or day, for one repository, one GitHub organization or all

## 2.1.322

- Added fast mode on Vertex in the global, us and eu regions, falling back to standard speed if Vertex refuses it

## 2.1.321

- Added Claude Fable 5.2 (`claude-fable-5-2`), now the default Fable model — 1M context, $8/$40 per Mtok with $0.20/Mtok cache reads
- Added `--settings <file>` to `claude remote-control`, which applies a settings file to every session it starts; if the file changes, no new session starts until you restart `claude remote-control`
- Fixed MCP OAuth requests sending secrets such as refresh tokens to another host when a server redirected them
- Fixed a case where a read-only Bash command ran outside the sandbox without a permission prompt
- Fixed a case where Bash permission checks judged a file write from the wrong folder and didn't prompt
- Fixed deny rules and protected-file prompts not applying to the file that a `cp` or `mv` into a directory writes
- Fixed the "Draws from usage credits" note showing after a switch to Fable on Enterprise seats whose plan includes Fable
- Fixed the fallback model sometimes declining a request or mentioning a stopped response when the first model was blocked before replying
- Fixed `claude mcp login` printing a SEP-2352 issuer warning each time you sign in again to a server that Claude Code registered with
- Fixed `NotebookEdit` deleting or overwriting a notebook's first cell when the call named no cell, on network paths (UNC shares, WSL folders, `/net` mounts)
- Fixed Edit changing the first of several matches, replacing a whole file on an empty `old_string`, or editing a notebook as text, on network paths (UNC shares, WSL folders, `/net` mounts)
- Fixed `/config` showing Manual as the default permission mode when new sessions start in auto mode; pressing Space on "Auto (default)" now saves Don't Ask, not Plan
- Windows: Fixed `FileChanged` hooks stopping for paths set through `watchPaths` after the first shell command, when the session's working directory had a lowercase drive letter
- Fixed `--plugin-dir .` and `--plugin-dir ./builtin` writing generated type files for Claude Code's built-in plugins into a `builtin` folder
- Fixed context usage estimates overcounting tool definitions when exact token counts are unavailable
- Fixed `/compact` showing twice in Remote Control on web and mobile
- Fixed plugin auto-updates and `/plugin` marketplace updates downloading a plugin again for each worktree or folder of a repository
- Fixed auto mode losing a background subagent's report that had started a turn when the conversation was compacted before Claude answered it
- Fixed project skills, commands and agents staying missing after their folder was removed and came back mid-session, such as with `git stash`, including after entering a worktree
- Fixed `claude -p` sometimes telling Claude that background commands get 30 minutes when they are stopped after 10
- Fixed `pkill`, `pgrep` and `pidwait` in cloud sessions matching the session's own parent processes
- Fixed Claude in Chrome and computer use server processes staying alive after their parent exits behind a proxy that stalls connections
- Fixed a large hook output pointing Claude to a file that held another hook's output from the same tool call
- Fixed apps that embed Claude Code getting their own PreToolUse hook's `ask` reason instead of another hook's when both asked
- Fixed a PreToolUse hook's `ask` being lost when another hook's `defer` finished first and could not be honored
- Fixed a rare crash on permission prompts and background tasks
- Fixed project skills, commands and agents disappearing from the menu in SDK and desktop sessions after Claude entered a worktree
- Fixed `/desktop` on macOS saying Claude Desktop is not installed when it is in `~/Applications`
- Fixed OpenTelemetry repository attributes (`vcs.*`) missing from Claude Desktop sessions that start on a pre-started process
- Fixed WebFetch passing "No response from model" to Claude as page content when the model reading the page returned no text; the call now fails with a clear error
- Fixed screen reader mode delaying the prompt at startup when the system clock moved back while Claude Code was starting
- Fixed a command's panel sometimes not coming back after a dialog closed, leaving no panel or prompt on screen until the next redraw
- Fixed a project's MCP server being disconnected after the first message in a Claude Desktop Code tab session when the desktop app has an MCP server or extension of the same name
- Fixed a turn ending with "API Error: EPROTO: The TLS handshake failed" when the connection broke partway through a reply; the partial reply is kept or the request is retried, as before 2.1.302
- Fixed high memory use in long sessions that repeatedly read single lines from large files
- Fixed fast mode losing replies, switching models or retrying for minutes when fast serving is rate-limited, overloaded or failing; it now tries standard speed on the same model first
- Fixed one request carrying far more background agent reports than intended after Claude was stopped while several were waiting
- Fixed messages from a Claude Desktop Code tab session to your other sessions staying paused after you typed while Claude was still working
- Fixed `claude agents` ignoring `--permission-mode`, `--dangerously-skip-permissions`, `--model`, `--effort` or `--agent` typed before `agents` when a flag such as `--verbose` was also on the line
- Fixed a case where Remote Control showed as off with "login expired" in the desktop app while its connection was still up, because the app was briefly unable to hand over a sign-in token
- Fixed a Remote Control message sent with "Queue for later" reaching Claude in the middle of the running turn
- Fixed the git status given to Claude at session start reading as clean when git status failed; it now reads as unavailable
- Fixed the git status given to Claude at session start showing the first listed file as staged when its changes were not staged
- Fixed a hang or out-of-memory crash when a connector in a cloud session lists resources with very long names
- Fixed Remote Control showing as connected after its connection closed for good while the session's history was still uploading
- Fixed screen reader mode turning off when you return to a conversation from agent view
- Fixed screen reader mode y/n questions taking as yes a stray "y" at the end of text typed as the question opened
- Fixed cloud sessions telling Claude that a host is probably not allowed when it is allowed and the network proxy could not connect to it
- Fixed an MCP server sometimes showing as connected with no tools after it was reconnected or the session's directory changed while its tools were still loading
- Fixed Bash commands sometimes running in the wrong folder when Claude sent several at once and an earlier one changed folders
- Fixed files Claude sends from cloud and Remote Control sessions failing at once when an upload gets an HTTP 507 from a proxy; the upload now gets a second try
- Fixed new messages not being saved, and `claude -p`, SDK and VS Code sessions hanging, when memory ran out while the transcript was being read
- Fixed sign-in, token refresh and logout waiting indefinitely when something on the network accepts the connection but never answers the TLS handshake
- Fixed a sent file showing under a different name in the Claude apps when its name hid text-direction or control characters; Claude now refuses to send such a file
- Fixed sub-agent progress summaries running a request to its end after the model replied with a tool call
- Fixed Bash reads such as `grep -r foo "$PWD/src"` asking for permission when the same command with the path typed out runs without asking
- Fixed Claude apps gateway refusing to start when a `desktop` setting holds a field newer than the gateway, such as a managed MCP server's `oauth.omitResource`; it now warns and serves it
- Fixed Bash commands coming back empty for zsh users whose `.zshrc` sets `KSH_OPTION_PRINT`
- macOS: Fixed "Unable to read managed policy settings" at startup when a valid MDM profile was slow to read: the read is retried once, and a timeout is now reported as a timeout
- Fixed agent view erasing another agent view's saved input text when it restarted for an update with nothing typed
- Fixed remote sessions giving no reply after a restart when a `UserPromptSubmit` hook blocked a replayed permission answer; these hooks no longer run on that replay
- Fixed `claude remote-control` accepting a `y` typed without Enter at its first-run question when the terminal's input ended
- Fixed Claude Desktop not showing spend limit warnings behind a Claude apps gateway whose policy has no `code:` rules
- Fixed fullscreen sessions with some plugins ending with an error when a tool result that had got shorter scrolled off the top of the screen
- Fixed prompt suggestions making extra API requests when the model replied with a tool call
- Fixed `PreToolUse` `mcp_tool` hooks on stdio and HTTP MCP servers being skipped when their answer was over 16 MiB; the tool call is now refused
- Fixed skill and command names holding a Bamum letter that some fonts draw as blank: they are now refused
- Fixed `claude -p` on Linux exiting 0 in silence when a full NFS export or a used-up NFS quota lost transcript lines: it now prints an error and, in text and json output, exits 1
- Fixed background agents being reported as stopped by the user, and refused a resume, when a service interrupted a cloud session and nobody pressed Stop
- Fixed NotebookEdit reporting success to hooks and telemetry when the edit failed, for example when the notebook changed while the permission prompt was open
- Fixed a blank screen or no answer at startup, and empty `claude mcp list` output, when a stored MCP sign-in record was null
- Fixed the Artifact tool telling Claude to add filters when an artifact's database collection is too large to sort; it now says to read the collection page by page and sort the results
- Fixed a restarted cloud session dropping a message with a large image when the restart came before Claude's first reply to it
- Fixed a restarted cloud session leaving a subagent's message to the main conversation unanswered
- Fixed Claude not being told when you stop or pause a running workflow, so it no longer says the workflow is still running
- Improved the `/model` picker: "More models" is now an unnumbered row below every other, and older models open under it without renumbering the rest
- Gateway: Improved spend limits on a busy replica, which now skips fewer checks and records spend sooner
- Improved the Claude apps gateway's sign-in limit messages in Claude Code and on the `/device` page: they no longer name gateway settings, which the gateway's own log still names
- Improved `claude install` and the install scripts: they finish 2 to 4 seconds sooner
- Improved how soon a Remote Control session whose process crashed can pick up a new message
- Windows: Improved startup and first-command time by finding programs on PATH without starting a helper process
- Improved auto mode in headless sessions, the desktop app and VS Code: reports from background subagents that wait together are answered in one model call, as in the terminal
- Improved the agent view's row for a `claude --bg --worktree` session that couldn't set up its worktree: it now shows the error from its beginning, not an internal tag or its last 200 characters
- Improved the messages shown when an artifact is in another organization: `/login` is offered only if it's one of yours, and Claude now says where a copy may be after an account move
- Improved sessions with more images than fit in one request: Claude is told whether it has already seen a dropped image, and repeat reads of an unchanged image are limited
- Improved `claude remote-control`'s messages for an unanswered first-run question: each now says what to do next
- Improved start-up time by loading trusted TLS certificates faster
- Improved Claude apps gateway error messages to show the gateway's address without any user name or password
- Improved the Claude apps gateway's spend limit error: the reset now shows in your local time, such as "resets 4pm (America/Los_Angeles)"
- Windows: Improved startup time with a standard Git for Windows install by no longer checking which git.exe to run on every launch
- Updated the session-feedback message and the `allowedProviders` setting description to name Ultra alongside Pro and Max, and the `forceLoginMethod` description to cover every paid Claude plan
- Updated the bundled dataviz skill to suggest a list of meters, one row per item, for several ratios that each have their own limit
- Updated the "Upgrade to Max" options to say "Upgrade to Max or Ultra"
- Changed mods Claude writes to turn on without asking in auto and bypass modes, even with managed `allowUnsandboxedCommands: false` or `allowManagedDomainsOnly`, and not to load in `dontAsk` mode
- Changed mods' own tool calls (`$.tool.call`, `$.mcp.call`) to raise no permission prompt, even under your own ask rules or in `dontAsk` and `-p` runs; deny rules and organization policy still apply
- Changed saved Fable 5.1 model picks to move to `fable`: on Pro and Max plans at once, on Team and Enterprise plans once your organization allows it; use `/model claude-fable-5-1` to switch back
- Changed the fast mode labels in `/fast`, `/config` and `/model` to name your current model when it supports fast mode, and removed "(Opus only)" from the VS Code row
- Changed nested skill loading: `.claude/skills` folders inside `~/.claude/plugins` no longer load when Claude works on files there
- Self-hosted runner: Changed an on-demand runner that the server refuses because it is not needed (session ended or paused, work order superseded) to exit 0 instead of 1
- Windows: Changed how Claude Code finds programs it starts itself, such as git, to skip relative and UNC PATH entries and links onto a network share, and to pick up PATH changes from settings
- Changed OpenTelemetry hook events in non-interactive sessions to leave two built-in hooks out of `num_hooks` and `num_success` after Bash and PowerShell calls
- Changed the number of messages a Claude Desktop Code tab session can send to your other sessions before it waits for you to type again from 10 to 20
- Changed `AskUserQuestion` in `claude -p` and SDK sessions to deny a host's permission answer that sets the undocumented `afkTimeoutMs` input field
- Changed managed `extraKnownMarketplaces`: a declared name can't be added from another source, an entry from elsewhere is hidden, and plugins the declared marketplace lists are reinstalled from it
- Changed Claude in Chrome tools that an app running Claude Code provides, such as the Claude desktop app's Code tab, to follow your organization's Claude in Chrome policy
- Changed `policy_mode: layered` in the Claude apps gateway: managed MCP servers now add up over every matching policy, `match: {}` included, so a gateway already on it serves more after the upgrade
- Gateway: Changed Bedrock, Vertex and Foundry upstreams to ignore the `ANTHROPIC_*_BASE_URL` variables in the gateway's environment. Set `base_url` on the upstream to use another endpoint
- Changed headless sessions to reload mods in `.claude/skills` when their files change; set `CLAUDE_CODE_PLUGIN_DIR_WATCH=0` to turn this off
- Changed the Cyber Verification Program sentence on a cyber safeguard block to use the same words as claude.ai
- Changed Cowork cloud sessions: a PostToolUse hook can no longer replace the answer to AskUserQuestion or the plan in ExitPlanMode's result; Claude reads the originals
- Changed `cp` and `mv` spelled by a path, such as `/bin/cp`, to get the same path checks as `cp` and `mv`
- Changed background command notifications and TaskStop results to show Claude only the start and end of a command over 1,000 characters, which saves context
- Changed artifact design guidance to treat Inter and Space Grotesk as good default typefaces
- Changed the account email check to refuse only a shell command that holds your email and names a User-Agent, without asking, so other commands and scheduled runs no longer stop at its prompt
- Changed Remote Control sessions to keep the folder they were started in: a connected client can no longer move a session to another folder
- Changed managed `extraKnownMarketplaces` take-overs from an undeclared source: saved data is set aside for `cleanupPeriodDays`, and options and secrets until `claude plugin restore-set-aside`
- [VSCode] Added a warning above the prompt box when both an auth token and an API key are set, matching the terminal's startup warning
- [VSCode] Fixed a plugin's permission request showing a name with hidden characters: it now reads "a plugin"

## 2.1.319

- Changed auto mode with telemetry or feature flags off, including behind LLM gateways: calls the server can't check are asked about or denied, with no fallback to the built-in classifier; set `CLAUDE_CODE_AUTO_MODE_SERVER=0` to keep using it (Bedrock, Vertex and Foundry are unchanged)
- Changed auto mode behind an LLM gateway: `CLAUDE_CODE_AUTO_MODE_SERVER=1` turns on the server-side check even with `CLAUDE_CODE_DISABLE_EXPERIMENTAL_BETAS` set; if managed settings set the latter, they must set the `1` too
- Added support for MCP tasks in the terminal: when an MCP server runs a tool call as a task, Claude Code moves it to the background right away and tells Claude the result when it finishes
- Added the `CLAUDE_CODE_DISABLE_MCP_TASK_BACKGROUND` environment variable to make Claude Code wait for an MCP task inside its tool call instead of moving it to the background right away
- Added `permissions.denyInsteadOfPrompting` setting: a tool call that would wait on a permission prompt is denied and the turn continues, in terminal sessions, subagents and teammates
- Added `/claude-api latency-optimize` to find where your Claude API code makes people wait and try faster settings against your eval
- Added the `CLAUDE_CODE_DISABLE_FEATURE_FLAGS` environment variable, which stops feature-flag fetching without turning off telemetry; every flag then uses its built-in default
- Added spend for today, this week and this month to `/usage` for developers behind a Claude apps gateway who have no spend limit, when the gateway runs this version or later
- Added `admin.pooled_conflict_rule` and `admin.pooled_priority_order` to the Claude apps gateway, to set which pooled group budget pays first for a developer in several groups
- Added an optional `login_notice` setting to the Claude apps gateway that shows an operator-defined message on the gateway's browser verification page and on Claude Code's sign-in screen
- Added `CLAUDE_GATEWAY_LOG_FORMAT=json` to the Claude apps gateway: operational log lines become JSON with `severity`, `time` and `message`, for log collectors that read the level from a field
- Added a Claude apps gateway boot warning for a case where another policy's `availableModels` also allows a custom model id that one policy lists by name
- Added start-up warnings to the Claude apps gateway for policies with no `desktopHome` that rely on `coworkTabEnabled: false` or `chatSessionRetentionDays`, ahead of Claude Desktop's November 10 change
- Added a warning when your claude.ai login ends and Claude Code continues on the sign-in from `ant auth login`, which bills usage to your Claude Console organization
- Added a line at startup naming the Claude Console organization that is billed in a case where Claude Code uses the sign-in from `ant auth login`
- Added an "Earlier in this session" row to `/tasks` that lists finished subagents, so you can reopen one and message it even after it leaves the list or you restart
- Added a note to `/loop` confirmations in cloud sessions that a timer stops with its container, with an offer of a loop that survives
- Fixed MCP servers on the older handshake failing to connect, or returning empty results, because Claude Code declared an extension that it only uses with newer servers
- Fixed a long-running MCP tool call on a claude.ai connector sometimes never reporting its result after `--resume`
- Fixed a session's diff failing to load on claude.ai and the mobile apps when the folder Claude Code runs in has a file or folder named `HEAD`
- Fixed `/diff` showing "Diff unavailable" when a git repository has a file or folder named `HEAD` at its top level
- Fixed the `/diff` pane opening blank in sessions where 64 or more turns edited files
- Fixed slash commands typed after a leading space, tab or newline being sent to Claude as plain text instead of running
- Fixed a request that kept failing with a 401 refreshing your login on every retry and causing 401s in your other sessions
- Fixed `/context` sending its full visual grid to Claude on every later turn; Claude now reads only the table
- Fixed `claude -p` exiting 0 in auto mode when its actions were refused because no safety check was available: text and JSON output now exit 1
- Fixed a case where Claude Code listed every project file at start on Linux for projects on a network file system (NFS, SMB, Lustre and similar)
- Fixed a case where auto mode was wrongly refused when a client sent a model change and a request for auto mode back to back
- Fixed `/status` showing "Auto mode server: Enabled" when the server-side review isn't reaching the session, for example behind an LLM gateway that drops it
- Fixed Claude-drafted feedback, surveys and `/feedback` continuing to appear after the server refused feedback for your organization
- Fixed Claude drafting feedback on third-party gateways, where it can't be sent
- Fixed auto mode refusing actions without saying why when permission rules or `autoMode` settings are very large: it now explains and, unless `autoMode` deny rules are set, asks you in the terminal
- Fixed a case where Bash deny and ask rules missed commands written with quoted words
- Fixed subagent hand-back reports showing an internal marker and provenance note when expanded outside verbose mode
- Fixed `claude -p --resume` with a prompt losing a deferred tool call when its MCP server is missing: the run now exits 1, keeps the call and refuses later input
- Fixed a case where text was dropped from informational messages sent to SDK clients
- Fixed a case where Agent SDK hosts got a generic exit-code error instead of a failed run's own error message when the disk was full
- Fixed `CLAUDE_CODE_RESUME_INTERRUPTED_TURN` re-running a turn that was interrupted in plan mode when the session resumes in another permission mode
- Fixed edits to a settings file being ignored when made within a few seconds of Claude Code writing that file
- Fixed a config file left at the legacy name hiding your setup with no warning: Claude Code now says on stderr when a home holds two config files, and which is in use
- Fixed `~/.claude.json`, settings and edited files ending up empty or cut off when the disk fills during a save in a read-only folder or to a bind-mounted file (one session saving at a time)
- Fixed Write ending the turn as a refusal when it couldn't read the file to overwrite
- Fixed background Bash commands that finish almost instantly losing their output while being reported as completed
- Fixed the Bash tool's diff of changed files missing a file that the command wrote just before it ended
- Fixed a mistyped model name, such as `opus-5-5`, telling you to update Claude Code instead of suggesting the model you meant
- Fixed a case where `NotebookEdit` changed the wrong cell when the notebook changed while a permission prompt was open
- Fixed a ~0.5s hang after pressing Enter on the `/login` success screen: the dialog now dismisses immediately and the post-login refresh runs in the background
- Fixed Ctrl+G not opening the external editor while typing an "Other" answer to a question in screen reader mode
- Fixed Monitor's WebSocket watch failing with "could not resolve" behind a proxy when `CLAUDE_CODE_PROXY_RESOLVES_HOSTS` is set and the machine has no DNS of its own
- Fixed `claude plugin eval` warnings suggesting `max: 0` for a tool that must not be called, which could never pass
- Fixed background plugin auto-update not installing a dependency added by the updated plugin version
- Fixed Cmd+click not opening links in Ghostty over tmux in sessions opened from the agents view
- Fixed a mod's hot reload in `.claude/skills` missing a file that was deleted just after it appeared, and missing its return
- Fixed `/rewind` failing with "No files were restored" when restoring code to a checkpoint from before `/branch`
- Fixed the `/claude-api` skill saying Console web settings don't apply to Managed Agents sessions, and tightened its credential and permission examples
- Fixed needless permission prompts for read-only commands wrapped in a plain `timeout DURATION`, such as `timeout 30 rg foo`
- Fixed WebFetch describing claude.ai shared-chat links as empty pages; it now says shared chats can't be read and to paste the conversation instead
- Fixed Artifact database calls being re-sent to artifacts without a database; errors now say whether republishing helps
- Fixed a case where artifact database reads that save to a folder (`out_dir`) were refused
- Fixed detailed beta tracing not presenting `CLAUDE_CODE_CLIENT_CERT` to collectors that require a client certificate
- Fixed the OpenTelemetry `claude_code.session.count` metric counting Agent SDK `prewarm()` processes that were never claimed; a pre-started process now counts once, when it is claimed
- Fixed `/clear` killing running commands of background agents, teammates and workflows that keep running, and foreground subagents of background agents and teammates
- Fixed a terminal whose Claude apps gateway sign-in had expired sending telemetry and managed-settings requests that the gateway refused and logged as `invalid_token`
- Fixed the agents view appearing to send a reply to a background session waiting on a permission prompt; the reply now stays in the box with a hint to open the session and answer
- Fixed agent view removing a draft saved by another agent view in the same directory when exiting
- Fixed a case where agent view came back with another agent view's input text after restarting itself for an update
- Fixed the agents view preview cutting off long commands, results and status lines without an ellipsis, and dropping `**`, backticks and tags from commands waiting for approval
- Fixed Claude in Chrome reporting the extension as not connected when the connection dropped mid-action; Claude now checks the page before repeating an action that may have run
- Fixed Remote Control sessions still showing "Limit reached" on other devices after a usage limit was lifted outside the session
- Fixed the file card sometimes missing in the Claude iOS app when Claude sent a single file
- Fixed self-hosted runner sessions failing with no explanation when the server keeps refusing to renew model access: the runner now retries sooner and posts a warning in the session
- Fixed `/permissions` in cloud sessions replying only that it isn't available; it now says where the session's rules live and how to change them
- Fixed cloud sessions losing session-scoped deny and ask permission rules, such as those a PermissionRequest hook adds, when the session moves to a new worker
- Fixed mod hot-reloading turning off for the session when you typed three messages instead of answering its question in a cloud session
- Fixed background tasks that keep running after `/clear` disappearing from the task list in Claude Code on the web until another task started or ended
- Fixed hidden commands appearing in the slash command menu of cloud sessions on mobile and web
- Fixed a case where `/rewind` could restore or delete a file through a directory symlink
- Fixed a case where a `sed` command could skip the permission check in accept-edits and auto mode
- Fixed a case where `CLAUDE_CODE_AUTO_MODE_SERVER=1` in managed settings was ignored behind an LLM gateway when the gateway's URL is set only there and server-managed settings can't be fetched
- Fixed a Bash permission bypass where a crafted environment prefix could hide part of a command from permission checks
- Fixed a case where deny and ask rules, hook matchers and `disallowedTools` entries written with a claude.ai connector's terminal name (`mcp__claude_ai_Slack`) were ignored in Claude Desktop (takes effect once Claude Desktop includes this version)
- Fixed a sandbox escape when creating a worktree
- Fixed self-hosted runners: `--trust-workspace false` now also stops hooks in the repository's settings files and skills from running
- Fixed a case where idle background sessions started through a shell-exported LLM gateway left the gateway after an update
- Fixed help links in `/status` and the auto mode billing notice opening only part of the address when they wrap
- Fixed a case where certificate errors behind a TLS-inspecting proxy persisted when `CLAUDE_CODE_DISABLE_NONESSENTIAL_TRAFFIC` was set. With it set, Claude Code now makes a TLS handshake with the configured API host after a certificate failure, through your http:// proxy if one is set; it sends no API request
- Fixed `claude remote-control` exiting silently with status 0 when a first-run question gets no answer (scripts, services, batch jobs, Ctrl+C); it now says why and exits 1
- Fixed `claude remote-control` ignoring a piped `y` that has no newline after it at the first-run question; it now counts as a yes
- Fixed `/rename` reporting plain success when the new name could not be saved to the session transcript; it now warns that the new name may not last
- Fixed `${CLAUDE_PLUGIN_ROOT}` not being substituted in a plugin-provided `subagentStatusLine` command, which can now reference the plugin's own scripts
- Fixed `claude plugin update` and `/plugin` "Update now" not installing dependencies added by the new plugin version
- Fixed subagents being told after compaction to expect a completion notice for background agents they neither started nor took over
- Fixed a case where a background agent's later report was lost silently: the notification now says it was refused and how to ask for it
- Improved config saves on Windows: Claude Code waits longer for a file another program has open, so a kill during a save is less likely to leave `~/.claude.json` empty
- Improved Claude in Chrome after a brief disconnect: it waits up to 6 seconds for the session's own browser to return before picking another
- Improved Claude in Chrome: `javascript_tool` results of up to 60,000 characters now stay in the conversation instead of being saved to a file
- Improved `claude purge` and the clean-up of old sessions to retry a folder that could not be fully deleted, and to report it as an error if it remains
- Improved the refusal for a path outside the working directories on macOS and Windows: when only its letter case differs from a path inside them, the message names that spelling
- Improved the contrast of faint gray secondary text, such as hints, details in `/stats`, `/model` and `/sandbox`, and rejected-action messages
- Improved the artifact database error when an update targets a document that does not exist, and when the service pauses repeated refused writes
- Improved the Claude apps gateway's warnings about a failed upstream call: each now names the upstream, not only its provider
- Improved the Claude apps gateway's spend limit error: it reads "spend limit reached · resets Dec 1", then `admin.blocked_message` if one is set
- Improved the `/model` picker: older models are now grouped under a "More models" row instead of being listed after the current ones
- Improved `/context` at the terminal so the table Claude reads stays short: each list keeps its 10 largest rows, and MCP tools that load on demand share one row per server until they're called
- Improved `/usage` in cloud sessions: it now links to Settings → Usage on claude.ai in a case where plan limits can't be shown
- [VSCode] Improved the confirmation for removing a plugin marketplace: it now checks which of its plugins are installed at that moment
- Changed MCP tasks to work in the terminal without feature-flag fetching (Bedrock, Vertex, Foundry, LLM gateways, `DISABLE_TELEMETRY`); set `CLAUDE_CODE_DISABLE_MCP_TASKS=1` to turn them off
- Changed auto mode so that a project's settings files or a plugin can no longer switch its server-side check back on once you have switched it off outside the project
- Changed Monitor's WebSocket watch to follow a rule on every Bash command: a deny refuses it, and under an ask rule an allow on Monitor, bypass mode or auto mode no longer skips the prompt
- Changed `CLAUDE_CODE_PROXY_RESOLVES_HOSTS` so that settings files can no longer set it where the host manages the network; set it in the process environment
- Changed a session's exact Bash or PowerShell ask rule to be refused, not asked about, when a broader deny rule covers the command
- Changed the Bash tool to ask for permission before running `which` with flags outside a lookup/display set
- Changed `--add-dir` directories to contribute `extraKnownMarketplaces`, and in interactive sessions `enabledPlugins`, only once that directory's own trust dialog has been accepted
- Changed nested skill loading: with the Bash sandbox on, skills in `.claude/skills` folders below the starting folder load only if you start Claude Code there or `/cd` there
- Changed self-paced `/loop` to end when a turn finishes without rescheduling, instead of scheduling a fallback wakeup; set `CLAUDE_CODE_LOOP_KEEPALIVE=1` to keep the old behavior
- Changed PostToolUse hooks to run, with up to 10 seconds to finish, on tool calls that finish after a new message interrupts the turn
- Changed what Claude is told after safeguards stop a subagent: retry with a narrower prompt or tell you, instead of doing the work itself
- Changed cloud sessions to drop session-scoped allow rules at a move to a new worker when their deny and ask rules can't all be kept, so you may be asked again
- Changed the automatic certificate repair behind a TLS-inspecting proxy: it no longer runs when `ALL_PROXY` is the only proxy variable set. Set `HTTPS_PROXY` to the proxy's http:// URL instead
- Changed artifact database saves of rows others may have written: each file gets a hidden marker file, and existing files without one, earlier versions' exports among them, are left alone and reported
- Updated `/claude-api managed-agents-onboard` templates to match the Claude Console: removed Performance tuner, renamed two, and turned off web search and fetch in five whose prompts don't use them
- Removed `shortcuts_list` and `shortcuts_execute`, which listed and started shortcuts saved in the extension, from Claude Code's built-in Claude in Chrome tools
- Gateway: Added startup warnings for upstreams that mix AWS GovCloud with other upstreams, and for base URL variables in the gateway's environment
- Gateway: Added a start-up log warning when managed settings name an Amazon Bedrock guardrail in a header, which the gateway doesn't forward, and no `bedrock` upstream sets a `guardrail`
- Gateway: Fixed Claude Desktop offering a web search tool that always failed when every upstream is Amazon Bedrock
- Self-hosted runner: Fixed a runner started with `--use-anthropic-git-proxy` or `--configure-git` registering before a failed startup check made it exit; it now exits first
- Self-hosted runner: Changed `CLAUDE_RUNNER_CHECKOUT_PATH` so that each repository in a session gets its own folder: a folder name already taken in the session gets `-2`, `-3`, … at the end
- Self-hosted runner: Removed the end-of-session upload of a session's debug log; a failed session's log stays on the runner host unless `--remove-session-state` is set
- [VSCode] Fixed prompts over 50,000 characters being cut off silently: the prompt now stays in the chat box with a notice, and a paste over the limit is refused with a notice
- [VSCode] Fixed a click on the survey or "Report a problem" buttons sending the unfinished prompt
- [VSCode] Fixed cloud sessions opened from the extension's Web tab bringing back turns that `/clear`, or Retry or Edit of a typed prompt, had removed
- [VSCode] Fixed a deleted session's file coming back when that session was renamed in the extension
- [VSCode] Fixed Claude carrying out an unapproved plan after a window reload: a step interrupted in plan mode now stops with a notice when the session comes back in another permission mode
- [VSCode] Improved the "not signed in" message behind a Claude apps gateway: it now looks like an error and has a Sign in link
- [VSCode] Changed links in Claude's replies that point at Claude sign-in, connector or API addresses to show as text with the address, instead of opening in the browser
- [VSCode] Fixed a possible chat panel freeze when a dropped item's path contains a very long run of "/" characters
- [VSCode] Fixed the `claude-vscode.toggleDictation` command starting dictation in every open Claude view at once; it now acts only in the view you are using, and a second press stops it
- [VSCode] Fixed the chat panel slowing down while a reply with many unclosed `$$` math fences, each shorter than the last, streams in
- [VSCode] Improved the chat panel's diagnostics tool for large workspaces: it leaves out files with no problems, returns compact JSON, and accepts an optional minimum severity
- [Cloud sessions] Fixed scheduled tasks silently dropping a connector named memory: runs now keep it, mounted under that name plus a short suffix
- [Cloud sessions] Fixed Send now on a waiting message in cloud sessions ending running background agents; they now keep running
- [Cloud sessions] Improved the stalled-setup warning on self-hosted environments: its link now prefers your organization's default or an environment with a live runner, and names it
- [Code Review] Changed unlinking a GitHub organization to also turn off its All repositories setting in Code Review; it stays off after you relink until you turn it back on
- [Claude Tag] Fixed Claude Tag setup blocking launch when the channel list couldn't fully load; admins can now launch without picking a channel
- [Claude Tag] Added a Claude Tag row to the Models admin page for Enterprise orgs with Claude Tag connected, linking to where its model defaults are managed
- [Claude Tag] Fixed saving auto mode allow rules in Claude Tag admin settings overwriting another admin's changes; the save is now refused with a message

## 2.1.318

- Added a record of your answer when Claude Code asks to turn on the mods it writes in a session
- Added `assume_role` on `mantle` upstreams of the Claude apps gateway, for a role in another AWS account and for per-developer AWS cost attribution
- Added an `effort` option to a mod's `$.model.fork`, so a quick side job can run at `low` whatever effort the session uses; the result reports the effort sent
- Added the date a stored claude.ai sign-in ends to `claude auth status` (`loginExpiresAt`) and to `claude -p` JSON results (`credential_expires_at`)
- Added a one-line stderr warning to `claude -p` text output, starting 10 days before a stored claude.ai sign-in ends
- Fixed `--continue` sometimes losing the earlier conversation after a malformed tool call's retries ran out (regression in 2.1.314)
- Fixed macOS sessions with many running Bash commands stalling while memory grew
- Fixed permission prompts being answered by keys typed just after sending a message, or before a slow prompt appeared
- Fixed `/logout`, `claude auth logout` and `claude mcp remove` reporting success, and changes to trust, consent or MCP settings being dropped with no word, when the config file could not be updated on a shared network home directory
- Fixed jobs exiting with `Not logged in` when another terminal or host signs in again to the same account and organization on the same home
- Fixed `claude mcp add` and `remove` writing the config without its lock: they now wait for it or exit 1, though another job's save can still replace a saved server
- Fixed `claude plugin` commands exiting before a slow token refresh was saved, which could sign you out on the next run
- Fixed `claude plugin validate` passing a custom-named marketplace file that `claude plugin marketplace add` rejects
- Fixed stdio MCP servers that exit on the version probe being re-probed on every start; a server that dies in under 3s for its own reason is also pinned to the legacy handshake for 7 days
- Fixed sessions being refused at startup by an `allowedProviders` list that another login on the same machine had stored
- Fixed idle compaction replacing a conversation with a reply that was not a summary
- Fixed the "Now using usage credits" notice reappearing about every 30 seconds while a background subagent is running
- Fixed custom slash commands that fail, or that only Claude can invoke, printing nothing in `claude -p` and SDK sessions
- Fixed `claude -p` and Agent SDK sessions reporting success when an API error cut off a reply while a mod hooked `turn.step`
- Fixed a message sent right after a model change still running after Stop in headless sessions: Stop now cancels or stops it as it would a queued message
- Fixed a deleted session transcript being re-created with its last prompt when an idle non-interactive session exited
- Fixed `claude remote-control` hosts, the background daemon and self-hosted runners failing to start new sessions (`spawn ENOENT`) after an update or version cleanup removed the binary of a still-running process
- Fixed a running Claude Code process owned by another user (for example one left by `sudo claude`) being treated as dead by version cleanup, which could delete its binary
- Fixed `/remote-control` showing a session as available after a failed connection
- Fixed `/design revoke` reporting success when the request failed with a 404
- Fixed a shell command approved after a self-hosted runner or cloud session restart running in the session's start folder, not the folder it was asked in; if that folder can't be entered, it is not run
- Fixed Claude not being told when an approved connector tool was unavailable after a cloud session restart
- Fixed cloud sessions being stopped in the middle of a turn when the service refuses uploads for several minutes
- Fixed variables a `Setup` hook writes to `CLAUDE_ENV_FILE` not reaching the Bash tool in some cloud sessions
- Fixed the iPhone app showing a cloud session's turn as finished while it kept running, after a response was cut off at a tool call or a refused image or document was removed
- Fixed a restarted session re-sending a message that failed with an API error, ahead of the newer message waiting behind it
- Fixed a restarted session dropping its interrupted turn when the restart came right after Claude read a large image or retried a tool call
- Fixed every connection failing when the `NODE_EXTRA_CA_CERTS` file is empty, not PEM, or starts with a damaged certificate: readable certificates are now used, with a warning on stderr
- Fixed workflows re-running finished agents when resumed after a usage limit
- Fixed `/mcp` in cloud sessions counting tools the model can't use; a server's row now shows how many of its tools are available
- Fixed a duplicate notification when Claude left the status field out of a PushNotification call
- Fixed the error for a too-large image in a request with more than 20 images always saying the limit was 2000px; it now shows the API's limit
- Fixed the runtime in background shell details not updating while the dialog is open
- Fixed a mod's `turn.step` hook making a stopped reply finish as a success in headless runs
- Fixed retention cleanup leaving a home that only runs `claude -p` with no `~/.claude.json` backup: it now takes a fresh backup before deleting the last good one
- Fixed the stored login being replaced by an empty file when a network home directory has no room left for data but still takes new files
- Fixed tokens from `setup-token` being refused at start on machines with `forceLoginOrgUUID`, when the token belongs to a permitted organization
- Fixed non-interactive launches replacing a `~/.claude.json` that isn't valid JSON with defaults; the start now fails, says how to restore the file, and leaves it as is (anthropics/claude-code#87551)
- Fixed an empty `~/.claude.json` with no backup being reported as corrupted; Claude Code now starts as it does when the file is missing
- Fixed the restore command printed for a damaged or missing `~/.claude.json` naming an empty or cut-off backup, or failing on a read-only file
- Fixed the sign-in failure when a stored claude.ai login reaches its time limit: it now says so, and in `claude -p` names `claude auth login` and `claude setup-token`
- Improved how `~/.claude.json`, settings files and the stored login survive saves on shared network home directories: they are less often deleted, briefly emptied or replaced by a near-empty or older copy
- Improved sessions on network file systems to look again when the configuration file is wrongly reported as missing, so fewer start without your MCP servers and trusted folders
- Improved MCP tool errors: a call made before the tool is loaded now returns its input schema
- Improved the reliability of git commits and pull request creation when the Bash tool runs macOS's built-in `/bin/bash`
- Improved "Ask your admin for more usage" in the usage limit menu to send the request in one step
- Improved how fast remote sessions reconnect after a pause or sleep
- Improved You should know toasts to say "try again" instead of "press 2", which only works in the terminal
- Improved auto-update reliability: a brief network failure while verifying a release is now retried right away instead of waiting for the next check
- Improved unattended runs (`claude -p`, SDK apps) to stop rewriting `~/.claude.json` on every run when nothing in it changed
- Changed Claude Code to no longer install or update the IDE extension when started in an IDE terminal; use `/ide` from an outside terminal or your editor's extensions view
- Changed subagents to stop instead of switching models when "Switch models when a message is flagged" is set to "Ask each time"
- Changed background subagents to move a shell command to the background after 3 minutes on all providers, so the prompt cache doesn't expire while it runs
- Changed subagent progress summaries on Bedrock, Vertex, Foundry, or with telemetry off: on a cold prompt cache, one can now wait up to 5 minutes for the subagent's pending response
- Changed what a mod attaches at `prompt.submit` to stay in the user's turn rather than go out as a system message
- Changed `deniedMcpServers` URL entries to also block Anthropic-provided servers whose upstream URL matches, and connectors in cloud sessions and on self-hosted runners, where the session is given the connector's own URL; otherwise deny a connector by name
- Changed the `/permissions` rule details, built-in rules and delete confirmation views to use the standard dialog; pressing Ctrl+C twice there now goes back or cancels instead of quitting
- Changed `/claude-api managed-agents-onboard` to give a new agent's built-in tools, and a quickstart template's MCP tools, the `auto` permission policy ("Judge risky actions") by default, matching the Claude Console; say "run without asking" to opt out
- Removed the 2.1.288 fix that kept the model's earlier thinking when resuming a conversation started on 2.1.286 or earlier; that thinking can now be dropped
- Gateway: Added a log warning when the Google access token from a federation (`external_account`) credentials file is about to expire
- Gateway: Improved the log hints about `listen.trusted_proxies`: they now say to list only a proxy that adds the connecting address to `X-Forwarded-For` itself
- Gateway: Improved the warning when AWS CountTokens fails on Amazon Bedrock: it says Claude Code, not the gateway, counts after the 501, and points at IAM only when AWS denies access
- Self-hosted runner: Added `CLAUDE_RUNNER_SPAWN_REASON` to the orchestrator's spawn-runner hook environment: why Anthropic sent the request (e.g. `runner_lost`, `resumed`); unset when none was sent
- Self-hosted runner: Added a startup warning when `--release-idle-session-min` is the last argument with no value (still ignored) or has a value of only spaces (still read as `0`)
- Self-hosted runner: Changed the orchestrator's log lines: `ok session=…` now prints at every log level on stdout (was debug only, stderr) with `reason=…` after `jti=…`, and `nack session=…` ends its fields with `reason=…` after `retryable=…`; update scripts that match `retryable=true:` or `retryable=false:`
- Remote Control: Fixed a misleading "spawn error: ENOENT" when a session's working folder is missing; the error now names the folder
- Remote Control: Improved the title a fork of a terminal fork is created with when the app doesn't set one: "Name (fork 2)"
- [VSCode] Fixed a window whose sign-in the organization's settings refuse starting a new Claude Code process in the background every minute
- [VSCode] Fixed a long word in the chat panel's error banner pushing its close button out of view
- [VSCode] Improved the sign-in screen to show what Claude Code printed when its sign-in status check fails
- [Cloud sessions] Added a No repository option: a cloud session on an Anthropic-hosted environment can now start without picking a repository
- [Cloud sessions] Added the usual Chrome names to cloud sessions, so tools other than Playwright can find the built-in Chromium through google-chrome and CHROME_PATH
- [Cloud sessions] Added a New session button to the card shown when a cloud session's environment was deleted, where the message box is hidden
- [Cloud sessions] Fixed reading GitHub Actions logs in cloud sessions: `gh run view --log` and `gh api` log requests now get the log in most environments, not an unreachable redirect
- [Cloud sessions] Improved most Create PR failure messages in cloud and Remote Control sessions: they now give the reason or a link to GitHub instead of saying Try again
- [Cloud sessions] Changed connector search results to tell Claude that the search covers only part of the connector directory
- [Remote Control] Fixed side-by-side checkouts of one repository looking identical in the environment menu's Remote Control rows; each now shows its own folder name
- [Claude Tag] Fixed keyboard focus and screen reader announcements in Claude Tag admin setup; pressing Escape in the connect form no longer also closes the Add dialog
- [Code Review] Improved the Code Review analytics page to retry once after a server or network failure, then show a Try again banner instead of empty cards

## 2.1.317

- Added a warning to `/schedule` when a new cloud scheduled task gets connectors you did not ask for, with how to remove them
- Added a check that asks before a web or shell tool call sends your account email address to the network
- Added `onFailure: "block"` for Agent SDK hook callbacks, so a callback that fails blocks the action instead of letting it run
- Added a notice in Claude Desktop's Code tab when your organization's remote managed settings haven't loaded for the session, and another once they do
- Added a notice when auto mode's check has no answer for a subagent's tool call, which used to leave nothing in the main view
- Added `anthropic.plan`, `anthropic.seat_type`, `anthropic.provider` and `anthropic.custom_base_url` to OTel metrics, events and spans
- Added a cost report to the Claude apps gateway admin API, `GET /v1/organizations/analytics/cost`, for reading past spend over a date range in total, per developer, per day or per IdP group
- Added a daily record of each developer's IdP groups on Claude apps gateways with `admin:` set, kept for `admin.identity_retention_days`, which the cost report groups by
- Added `CLAUDE_CODE_DISABLE_NESTED_SESSION_ID`: set it to `1` on a self-hosted runner to have `claude -p` run inside a session use that session's ID and transcript, as in earlier versions
- Fixed project and local MCP servers disconnecting after the first turn in some Claude desktop sessions
- Fixed auto mode failing every turn when an LLM gateway set as the base URL answers 403 or 422 to its server-side safety check (a 403 with an apiKeyHelper is unchanged)
- Fixed `claude auth status` exiting before a slow token refresh was saved, which could sign you out on the next run
- Fixed a project's `effortLevel` setting being ignored by sessions that an app starts ahead of time and then opens in the project, such as new sessions in the desktop app's Code tab
- Fixed `claude --from-pr` reporting "No conversations found" in projects with many sessions when the linked session was older than the first page
- Fixed the second of two simultaneous permission prompts showing no file path or command on claude.ai and the mobile apps
- Fixed Remote Control and SDK hosts offering "don't ask again" on a mod's tool calls
- Fixed session titles being lost in cloud and SDK sessions when a new message or Stop arrived while the title was generating
- Fixed self-paced `/loop` wakeups sometimes not being scheduled when Claude left a field out of its request
- Fixed auto mode in cloud sessions stopping for approval when the Artifact tool uploaded, wrote to a database or saved a file through the outputs folder
- Fixed skills synced from claude.ai being lost or downloaded again every ten minutes when they can't be written to disk
- Fixed `/schedule` leaving a cloud scheduled task's next run time and link out of its results after creating or updating it
- Fixed screen readers speaking a running subagent's elapsed time and token count on every change in screen reader mode
- Fixed a region or network block (HTTP 403) being shown as a sign-in failure; the error now explains the block
- Fixed Claude saying a working claude.ai connector needed authorization or had failed in cloud sessions when a synced plugin included the same server
- Fixed `claude -p` exiting 0 when a full disk or quota lost its transcript or ~/.claude.json writes; it now prints an error and, in text and json output, exits 1. Full NFS exports may be missed
- Fixed edits to settings files made in the first second or so after launch not taking effect until a settings file changed again
- Fixed old transcripts not being cleaned up on machines where some runs skip cleanup, such as runs using `--setting-sources`
- Fixed deleted agent team inboxes being re-created by a teammate's late message
- Fixed a re-created agent teammate being removed from its team by an earlier shutdown approval
- Fixed stored scheduled tasks being impossible to list or delete after scheduled tasks were turned off
- Fixed Claude deleting your most recently updated `/team-onboarding` guide when asked to delete one without naming which
- Fixed Claude saying a `/team-onboarding` guide was deleted when the server refused the delete
- Fixed the Claude apps gateway hiding Amazon Bedrock's "Input is too long." error, which left sessions failing every turn with "upstream rejected the request" instead of compacting
- Fixed self-hosted runner sessions losing recent turns or the whole conversation when restarted while a plan waited for approval
- Fixed "Prompt is too long" after automatic compaction in sessions whose very large CLAUDE.md changed since it was last sent
- Fixed high memory use and slow startup in headless sessions with many plugins that register commands
- Fixed stdio MCP servers receiving an empty `AWS_BEARER_TOKEN_BEDROCK` when their env config sets it to empty; the variable is now unset, so the server can use the machine's own AWS credentials
- Fixed API requests failing with "unable to get local issuer certificate" behind some TLS-inspecting proxies after a root certificate renewal
- Fixed very long conversations losing their earlier summary when compaction had to shorten its own request
- Fixed a PDF's own metadata being able to make Read and @-mentions under-count its pages
- Fixed `DISABLE_PROMPT_CACHING_OPUS` and `DISABLE_PROMPT_CACHING_SONNET` having no effect on `[1m]`, other-region and undated spellings of the default model
- Fixed `/artifacts` and the Artifact tool's shared list showing no shared artifacts when you have 200 or more of your own
- Fixed Claude treating partial Grep and Glob results as complete when a search hit its time limit
- Fixed OpenTelemetry exports to an `https://` endpoint through a proxy never being sent when they started while another export was still in progress
- Fixed a flood of connection attempts to a proxy that blocks (HTTP 403) OpenTelemetry exports to an `http://` endpoint
- Fixed OpenTelemetry exports hanging indefinitely behind a proxy that never answers; they now time out after 10 seconds, or `OTEL_EXPORTER_OTLP_TIMEOUT` up to 30 seconds
- Fixed resumed sessions telling Claude again about a file change it already knew about
- Fixed Claude sometimes not using a built-in tool in a resumed session after an earlier call failed because the tool was switched off
- Fixed `/remote-control` answering "Unknown command" instead of saying that Remote Control is turned off by the `disableRemoteControl` setting
- Fixed agent team teammates in tmux or iTerm2 panes starting in auto mode when the lead session was in manual mode
- Fixed a background session sometimes losing a just-made change of permission mode when it was upgraded or retired
- Fixed Ctrl+C stopping all running background agents when pressed to clear typed text at the prompt
- Fixed /feedback showing "Enter to confirm" while a report is being sent
- Fixed child processes of a stopped shell command sometimes being sent SIGTERM twice, which could make some programs skip their cleanup
- Fixed `claude -p` run inside a cloud or self-hosted runner session sharing that session's ID: it wrote into the session's transcript, and a restart could resume the wrong conversation
- Fixed `claude -p` run inside a cloud or self-hosted runner session generating a title of its own and sending it to that session
- Improved the error shown on Microsoft Foundry when Azure credentials can't be loaded: it now says to check or refresh them, and reports as `cloud_credential_error`
- Improved `/design-sync` to say up front when your design system has moved to Claude, and stop before building instead of failing at upload
- Improved the startup error when a required Claude apps gateway can't be reached: it points to the network instead of a sign-in, and says when the gateway's TLS certificate can't be verified
- Improved the "Resume this session with" hint shown at exit to repeat the flags you launched with (for example `--chrome --debug`) ahead of `--resume`
- Improved how self-hosted runners recover from server errors: after a 5xx other than 501 or 529, a runner's next poll now opens a new connection instead of reusing the one that failed
- Improved how self-hosted runner sessions recover from server errors: after a 5xx other than 501 or 529, a session now opens new connections instead of reusing the one that failed
- Improved how self-hosted runner sessions recover when connections stop answering: after a heartbeat gets no answer, a session now opens new connections instead of trying each idle one in turn
- Changed SendMessage so a message to a running background agent arrives earlier: its running command moves to the background, without being stopped
- Changed subagents and teammates on a different model from the main conversation to use that model's saved effort level or its default, instead of the session's effort level
- Changed exit to skip the "Background work is running" prompt for plugin monitors
- Changed the built-in `plugin-authoring` skill to offer once, after a mod you built works, to help share the mod
- Removed the Read tool's "file unchanged since your last Read" stub: reading an unchanged file again returns its content
- Windows: Fixed every tool call being refused on some volumes where the native path lookup fails; the working-directory check now compares the folder's identity instead
- Windows: Fixed the session scratchpad and other temporary paths growing with your project's path length in sessions not started by Claude Desktop, which made repositories cloned into them hit the 260-character path limit
- Gateway: Fixed the status line and `/usage` showing a developer's own spend limit as 100% used after their group's pooled budget ran out
- Self-hosted runner: Fixed Claude not seeing the interrupted tool call when a session moves to a new runner and the turn is older than `CLAUDE_CODE_RESUME_INTERRUPTED_TURN_MAX_AGE_MS`
- Self-hosted runner: Fixed an MCP server that was switched off coming back on after the session moved to a new machine, when the session service had refused to save the switch
- Remote Control: Improved fork names when the app doesn't set one: a long name keeps its "(fork)" ending, and in sessions started with `claude remote-control` a fork of "Name (fork)" is "Name (fork 2)"
- [VSCode] Fixed forked conversations dropping messages: only one of the tool calls Claude ran in parallel was kept, and the last messages a compaction kept were lost, which could leave Claude's answer without the question it answered
- [VSCode] Fixed a message being lost when Claude did not finish starting in time: the extension now starts Claude once more before showing the error
- [VSCode] Fixed the sign-in screen opening when a request is blocked for its region or network
- [VSCode] Fixed the Account panel showing the plan name with a lower-cased second word
- [VSCode] Fixed file links in a Claude tab opening on top of the chat instead of in another editor group
- [VSCode] Fixed attachment chips, menus, banners and dialogs in the Claude panel staying small when `chat.fontSize` is raised
- [VSCode] Fixed `ultrathink` not raising effort for its turn or showing its rainbow when telemetry is off
- [Cloud sessions] Added a link card to cloud sessions, so you can open or decline a link an MCP server asks you to visit instead of the request going unseen
- [Cloud sessions] Changed the organization environment dialog in admin settings to the personal dialogs' short layout: each section opens from a row, and unsaved input asks before closing
- [Cloud sessions] Fixed adding a network secret for a host that already has one silently replacing it; the Add secret form now refuses and points you to the existing secret
- [Cloud sessions] Fixed new scheduled tasks ignoring your organization's default environment: the form now starts on the one an admin chose instead of the Anthropic-hosted default
- [Remote Control] Fixed the next message to an idle session going unanswered after you restart `claude remote-control`, when you sent it within a minute of your previous message
- [Claude Tag] Changed newly pasted artifact links in Slack to show a simpler card with an Open button that opens the artifact in Claude, instead of Slack's side panel

## 2.1.316

- Added `CLAUDE_CODE_DISABLE_ULTRATHINK`, which turns the `ultrathink` keyword off
- Added pooled group budgets to the Claude apps gateway: one monthly budget that a group's members share, on top of each member's own limit, set with `pooled_budget` on the spend limits admin API
- Added `CLAUDE_CODE_DISABLE_LOOPED_CROSS_CERT_DROP` to keep system cross-certificates that certify each other in a loop, for servers whose private CA needs one
- Added `CLAUDE_CODE_SUBAGENT_EFFORT` to set the effort level subagents run at when nothing else names one, instead of inheriting the session's
- Added `managed.policy_mode: layered` to the Claude apps gateway: every policy that matches a developer applies, each merged over the ones listed below it, not only the first
- Added `guardrail.input_tagging` on Claude apps gateway Bedrock upstreams, which wraps prompts in the input tags that an Amazon Bedrock guardrail's prompt attacks filter needs; `all_messages_and_system` also tags the system prompt
- Deprecated fast mode for Opus 4.8 as of October 30, 2026; it will be removed on November 30, 2026. After removal, fast mode requests on Opus 4.8 return an error and do not fall back to standard Opus 4.8. Migrate to Opus 5.5 to keep the speedup
- Fixed shell commands being left running on macOS and Linux when Claude Code exits by itself, for example when credentials are refused or a cloud session is archived
- Fixed bash aliases with line breaks in their value (except in Git Bash), and functions whose names start with a dash, being garbled or lost in the Bash tool's shell
- Fixed bash scripts started from the Bash tool stopping after their first command when `SHELLOPTS` is exported
- Fixed PowerShell hooks not blocking on exit code 2 when the command begins with a type cast, `param`, `using` or an attribute
- Fixed some network requests hanging when a compressed response was cut off or corrupted
- Fixed `sonnet`, `opus` and `haiku` on Vertex AI and Amazon Bedrock showing an error mid-session instead of switching to an older model when the newest is not yet available to the account or region
- Fixed the Claude apps gateway not checking every model a request names against `availableModels`, `deniedModels` and `models`; a request that names a blocked model now gets a 400 naming the field
- Fixed `claude auth login` refusing to run where managed settings require a Claude apps gateway; in a terminal it now shows the gateway sign-in
- Fixed `--restricted` sessions uploading files from outside the working directories when a Read allow rule covered them
- Fixed prompts containing invisible characters needing a second Enter to send; plain prompts now send cleaned on the first Enter, and commands still wait for review
- Fixed sub-agents that inherited a parent sub-agent's model moving to the main model when a background job or message woke them
- Fixed a managed `autoMode.allow` list without `"$defaults"` getting the built-in exceptions back from a host app's `--settings`, a first rule added in `/permissions`, or `/auto-mode-setup`
- Fixed cloud sessions and cloud scheduled tasks not being marked as failed when auto mode stopped a turn because the server returned no safety verdict
- Fixed `claude -p` text output sometimes not saying why auto mode stopped a turn when a background agent was still running
- Fixed `CLAUDE_CODE_AUTO_MODE_SERVER=1` being ignored in sessions started by a host application (such as Claude Desktop) behind a proxy or LLM gateway with experimental betas turned off
- Fixed plugin MCP `headersHelper` scripts receiving a corrupted `CLAUDE_PLUGIN_ROOT` and server URL when a credential-named environment variable was set to a switch value such as `1`
- Fixed the SDK `register_repo_root` control request not loading the CLAUDE.md of a directory outside the working directory (with `CLAUDE_CODE_ADDITIONAL_DIRECTORIES_CLAUDE_MD=1`)
- Fixed the Artifact tool showing `?` for artifact database access rules at the `self` level, and not quoting those rules back when it refuses a republish that would drop them
- Fixed `/model <id>` not warning when the model isn't recognized by this version and auto-compact will assume a 200K context window
- Fixed the "hold space to speak" hint using up its three showings in one session, and showing an empty key when push-to-talk is unbound
- Fixed Grep and Glob never returning when the search process is killed at the timeout but does not exit, seen on Windows
- Fixed a rare case where resuming a conversation did not restore its plan, when `/clear` or `/resume` had been run while part of that conversation was still being saved
- Fixed first-run setup dropping words from the security notes and the terminal-setup explanation in narrow terminals
- Fixed the Enterprise survey card taking a typed 1 or 0 after a short pause; a typed answer now needs Enter
- Self-hosted runner: Fixed a message sent while Claude was working being answered after a Stop, once the session's process had been replaced
- Self-hosted runner: Fixed an MCP server's on/off switch sometimes being lost when a session moved to a new machine
- Windows: Fixed the Bash tool losing your aliases and functions in Git Bash when the rc file sets errexit and pipefail and only winpty aliases, or none, are defined
- Improved `/code-review` started from the Code tab in Claude Desktop or on the web: cloud and `claude remote-control` sessions now show the findings card, not a plain-text list
- Improved `/diff` on large repositories: each refresh usually runs one fewer full-repository git command, and refreshes are spaced out when git is slow
- Improved the messages shown when `/ultrareview`, a cloud session or a cloud agent finds no GitHub remote: they now say to create a repository at https://github.com/new, and `/ultrareview` no longer suggests a `gh` command that `gh` rejects
- Improved SSL certificate errors to name the likely causes, among them a server that leaves out an intermediate certificate, and the fix for each
- Changed auto mode so that an `autoMode.allow` list without `"$defaults"` no longer removes the built-in rule on scheduled-task prompts
- Changed server-managed settings for Team and Enterprise logins: settings fetched from Anthropic's API now apply without an approval prompt, and a stored copy that doesn't verify is refused
- [VSCode] Added sign-in to a Claude apps gateway from the chat panel, with no terminal needed
- [VSCode] Changed `ultrathink` to run its turn at `xhigh` effort and show in a rainbow in the chat box, as in the terminal
- [VSCode] Fixed the missing Effort slider, Ultracode switch and model name when the model setting has the `[1m]` tag, such as `opus[1m]`
- [VSCode] Fixed saved `/btw` side-question history being deleted too early while a settings file has errors
- [VSCode] Fixed a conversation coming back in Auto mode after a reload or restart when its plan was approved with "Yes, and manually approve edits"
- [Cloud sessions] Added a form card to cloud sessions, so you can fill in or decline a form an MCP server asks for instead of the request being canceled without you seeing it
- [Cloud sessions] Added a "Catching up…" line that shows while a cloud or Remote Control session you switch back to is still bringing its messages up to date
- [Cloud sessions] Changed network secrets so Enterprise members can add and delete them on their own cloud environments, instead of only viewing them
- [Cloud sessions] Improved the Changes pane for cloud sessions: the note about what the list leaves out is now a badge beside the branch name, not a row above the diff
- [Cloud sessions] Fixed file search in a cloud session's Files pane showing folders as ../.. paths after Claude changed directory; results now show their path from the project's root
- [Claude Tag] Fixed Claude refusing to edit or append to a canvas it made in a Slack channel, from that channel, once the canvas was also shared to another channel or a DM
- [Claude Tag] Fixed untagged replies going unanswered in a Slack Connect thread when both organizations have installed Claude and Slack delivered the reply to the other organization's app
- [Claude Tag] Fixed a cloud scheduled task's live status checklist in Slack staying half-done; a run can now edit the top-level messages it posted during that run
- [Claude Tag] Changed a Slack channel's Respond automatically switch to a "How Claude participates" choice on the channel's Configure page and in Claude Tag admin settings
- [Code Review] Added a findings-by-severity card to the Code Review analytics page, showing the period's total findings, a daily chart stacked by severity, and each severity's count

## 2.1.314

- Added `permissions.blockWritesOutsideWorkingDirectories`: Write, Edit and NotebookEdit refuse paths outside the working directories in every permission mode
- Added an optional `groups` list to Claude apps gateway upstreams: only developers in the listed IdP groups are sent to that upstream, on failover too
- Added `guardrail_trace` to Claude apps gateway Bedrock upstreams, to log which Amazon Bedrock guardrail filter fired on a request, without the matched text
- Added idle compaction to VS Code and Claude Desktop's Code tab: a 200K+ token conversation left idle is summarized, and the summary is used on your next message if the prompt cache has expired
- Fixed sessions failing turn after turn with "Invalid effort level" when an organization's admin caps a model's effort: Claude Code now lowers the effort, retries, and says which level it uses
- Fixed `claude -p` exiting with code 0 and no output when startup failed; it now prints the error and exits 1
- Fixed Bedrock sessions with many images failing every turn and `/compact` with "400 Input is too long." instead of removing older images and compacting
- Fixed Microsoft Foundry sessions failing when the resource has no deployment for the default Sonnet, Opus or Haiku model: Claude Code now falls back to an older model of that family
- Fixed repeated refused requests behind a gateway that doesn't accept tool search's `tool_reference` blocks: the request is sent again once without tool search, and the session remembers
- Fixed TLS connections failing with `UNABLE_TO_GET_ISSUER_CERT` when the system certificate store holds a renewed root certificate that is cross-signed with its predecessor
- Fixed MCP servers that also work without sign-in showing "needs authentication" after their stored sign-in stopped working; they are now used signed out
- Fixed `claude mcp logout` reporting success when the MCP sign-in was not removed, for example while the macOS keychain is locked over SSH
- Fixed extra sign-in renewals when several sessions share an Anthropic profile login and the credentials lock is busy
- Fixed `claude ultrareview` and `claude remote-control` asking the workspace trust question in a CI job that has a terminal; with `CI` set they now refuse an untrusted folder at once
- Fixed an administrator's TLS trust settings in managed settings not being applied in Claude Desktop sessions
- Fixed model switching being refused on machines with managed plugin settings when one of your own `--plugin-dir` or `--plugin-url` plugins had a broken manifest or failed to download
- Fixed the Bedrock and Vertex model upgrade offer coming back at every start when managed settings pin the model
- Fixed `forceRemoteSettingsRefresh` set only in remote managed settings no longer applying once the stored copy had expired, which let sessions start without policy when the server could not be reached
- Fixed "Continue automatically at usage limit" continuing more than three times without a prompt from you when a task restarted itself between waits (a /goal check-in, a background or scheduled task)
- Fixed background and cloud sessions started with Ultracode turning it back on at their next start after it had been switched off
- Fixed the last broken reply and its retry prompts staying in the conversation after Claude gave up on a tool call that could not be parsed
- Fixed a PreCompact hook with very large output making compaction fail or repeat; each hook's output is now cut at 10,000 characters
- Fixed background diff refreshes briefly taking the repository's index lock, which could make a git command run at the same moment fail with "Unable to create '.git/index.lock': File exists"
- Fixed markdown tables jumping between grid and stacked layouts on half-typed rows while streaming, and long tables falling back to raw pipes
- Fixed the /resume picker showing the text of CLAUDE.md or CLAUDE.local.md as a session's title when the session only ran slash commands
- Fixed `/btw` answering from the main conversation when asked from a subagent's open transcript
- Fixed pasting an image over SSH to a Linux machine doing nothing silently; the prompt now says to copy the file over and paste its path
- Fixed `claude remote-control` sessions that failed to start when the session service was slow for a moment: the worker's registration is now retried with growing waits
- Fixed model switches over Remote Control that take over 8 seconds getting a "still pending" error instead of the final result
- Fixed the `sandbox.excludedCommands` setting description saying listed commands always run outside the sandbox; it now says every command in a call must match an entry
- Fixed shell and MCP calls that auto mode, a deny rule or a PreToolUse hook blocked, or that otherwise did not run, reading as if they ran in a collapsed tool group
- Fixed sandbox protections not applying to a worktree entered by `claude -p --resume` or `--continue`
- Fixed hooks matching Bash not running on shell commands started by the Monitor tool; such hooks can block or ask, but not approve or rewrite those commands
- Fixed a settings file excluded with `--setting-sources` still supplying some settings, such as auto mode rules and saved permission consents
- Fixed auto mode reporting a call as blocked, and listing it in `/permissions`, when its safety check gave no verdict
- Fixed a Claude apps gateway Vertex upstream hanging for minutes when a Google token endpoint accepts the connection and never answers
- Fixed the Claude apps gateway's start-up warning for a deprecated Claude Desktop key that it still serves as written saying "stops being accepted" after the key's end date
- Fixed `/upgrade` opening the browser and starting a new login for plans billed through the App Store or Google Play; it now says where to change the plan
- Fixed `--resume`, and rewinding past a switch to another model after a refusal, moving a session on a model name Claude Code doesn't recognize to a different model
- Fixed requests failing when a gateway or cloud provider refuses one of Claude Code's beta headers by name: the request is sent again without it
- Fixed model IDs spelled with a dot behind an LLM gateway, such as `claude-opus-4.8`, being treated as an older model with the wrong context window, output limit, effort, thinking mode and cost
- Fixed Remote Control clients showing a stray "Compacted (ctrl+o to see full summary)" row after /compact
- Fixed the cloud sessions tip and the Remote Control idle notice showing when an organization's policy turns those features off
- Fixed a resumed claude.ai cloud session making a model call nobody asked for when the previous worker stopped just after receiving a new chat's files
- Fixed WebFetch in Cowork cloud sessions silently dropping a PDF's text past 100,000 characters; it now says how much was unread and where to read on
- Fixed Claude being told only that a command was declined after you stopped it with Esc or Stop in a cloud session or the IDE; it now also hears that the command may have run
- Fixed blank lines at the top of a code block disappearing when the code block opens a quote
- Fixed a blank line appearing above some `⎿` rows in the transcript view (Ctrl+O)
- Fixed vim mode `dw`, `dW`, `yw` and `yW` carrying on past the end of the line, and made `w` and `W` stop on empty lines
- Fixed x and Enter in the agent panel sometimes acting on the wrong agent when another agent started or finished
- Fixed pasted text and dragged-in files being lost in Claude's question dialog unless the "Other" row had focus
- Fixed pasted text being lost when a row in the prompt footer was selected
- Fixed vim mode `p` over a character selection ignoring whether the yanked text was whole lines
- Fixed vim mode `aw` and `iw` taking the line break at the end of a line
- Fixed ↓ selecting footer items hidden by the ? help menu, the command list or a paste hint
- Fixed Esc on a command's panel, such as `/btw`, also interrupting the subagent whose transcript is open
- Fixed the welcome header in fullscreen mode showing the session's model while viewing a subagent or teammate that runs on a different model
- Fixed the fullscreen transcript being left mid-conversation after "Restore conversation" in the rewind menu while scrolled up
- Fixed a rare case where a deleted session could reappear in the resume list as an almost empty entry
- Fixed prompts containing tags such as `<bash-stdout>` or `<local-command-stdout>` not being acknowledged to a local stream-json host
- Fixed sessions staying untitled when the first prompt failed (for example on a usage limit) and the conversation continued afterward
- Fixed the skill file watcher checking every removed skill kept in `~/.claude/skills/.trash`, which added file system load that grew with each removal
- Fixed the session name from /rename disappearing while Claude asks for permission or a plan decision, so side-by-side sessions stay identifiable
- Fixed background sessions that fail to start being reported as a deleted daemon binary when the binary is still on disk
- Fixed the tip and idle reminder about push notifications appearing when the push settings in `/config` are hidden or your organization has turned off Remote Control
- Fixed `~/.claude/skills/.trash` and `~/.claude/plugins/.trash` growing without limit: each now holds about 1024 entries, whatever `cleanupPeriodDays` says
- Fixed the Bash edit diff listing a whole file as changed when a CRLF file under git's line-ending conversion was re-saved unchanged or had one line edited
- Self-hosted runner: Fixed an idle session moving to another runner instead of pausing when the runner's request to pause it lost its connection before Anthropic answered
- Improved memory use in long headless and SDK turns that run many subagents: the parent session no longer keeps each subagent's tool results until the turn ends
- Improved prompt history: Ctrl+R now matches text inside collapsed `[Pasted text]` pills
- Improved the `/design-sync` upload prompt to show the folder, the project and the files it will upload or delete
- Improved `/permissions` review tab, now called Recently blocked: the footer says what Esc will do with marked rows
- Improved auto mode's blocked calls: messages name the command, say Claude may retry and auto mode checks again, and point to `/permissions` to review
- Improved permission prompts: a long reason takes fewer rows, so it pushes the command being approved off the screen on fewer terminals
- Improved the cloud session error shown while a request refused for your claude.ai login is still being retried: it now also suggests `claude auth login`
- Improved the behavior of stored claude.ai, Team, and Enterprise logins when MDM and remote settings differ on base URL or `apiKeyHelper`
- Improved `/config` in agent view to say how to stop agent view opening by default
- Improved session auto-titles: a session that starts with a skill or a prompt-based command such as `/security-review` now gets a title from it instead of staying untitled
- Improved `--resume` speed and memory use on damaged transcripts
- Improved `/context` speed in sessions with ten thousand or more MCP tools
- Self-hosted runner: Improved the error shown when a session's branch isn't on the git remote: it now covers a never-pushed branch, says how to fix each case, and no longer suggests retrying
- Updated the `/claude-api` skill: its Datadog setup for API tracing now sends the `dd-llmobs-enabled: true` header, as the Console does, and its `ant` install instructions drop the outdated macOS `xattr` step
- Updated the bundled dataviz skill to advise printing y-axis tick labels in full under 10,000, and horizontal ones in full under a million where they fit
- Updated the bundled dataviz skill to answer donut and pie chart requests with ranked bars or a segmented bar that prints its values
- Changed Claude's file tools to ask before editing the local copy of your organization's server-managed settings, as they do for your settings files
- Changed `/ultrareview` to check workspace trust before it runs git, as `claude ultrareview` does
- Changed the Bash tool's shell to clear any inherited `which` alias or function and to stop passing exported `which`/`unsetenv` functions to commands, so `which` is the system command or zsh builtin
- Changed `/permissions` Recently blocked to refuse approving a call you can't read in full, including one the terminal is too short to show
- Changed auto mode in Cowork cloud sessions: a hook's allow of an MCP tool call now counts as no answer, so the classifier or a permission prompt decides
- Changed hook `if` conditions such as `Monitor(tail *)` to match the Monitor tool's shell commands as `Bash(tail *)` matches Bash's
- Changed the `claude-api` skill to ask to read a Managed Agents workflow run's workflow before changing the agent to improve that run
- Changed flagged requests to retry on another model, not end in a refusal, when `ANTHROPIC_DEFAULT_OPUS_MODEL`, `availableModels` or `deniedModels` leaves only an older Opus model, or none
- Changed idle compaction to also run for subscribers with telemetry turned off, and on Bedrock, Vertex, Foundry and LLM gateways once the one-hour prompt cache is on
- Changed `FORCE_HYPERLINK=false` (also `no` and `off`) to turn hyperlinks off instead of on
- macOS: Changed `git grep` in most commands that Claude runs to use the C locale, to avoid a reported memory leak in macOS's regex library on files that aren't valid UTF-8
- [VSCode] Fixed "Clear authentication" for MCP servers reporting success when the saved sign-in could not be removed
- [VSCode] Fixed missing spinner and Stop button while a queued message's hooks run
- [VSCode] Fixed session group changes that cannot be saved, such as a delete, failing silently; an error notification now appears
- [VSCode] Fixed Cmd+F / Ctrl+F not opening the find widget in the plan preview tab
- [VSCode] Fixed the voice dictation shortcut (Ctrl+D) doing nothing under non-Latin keyboard layouts such as Russian, Greek or Hebrew
- [VSCode] Fixed missed one-time saved scheduled tasks being deleted without asking when the extension opened without a chat
- [VSCode] Changed `CLAUDE_CODE_DISABLE_CFC_PROMPT` to also stop the extension adding the Claude in Chrome instructions to a session's messages; the browser tools stay available
- [Cloud sessions] Added an Include completed button to the Scheduled tasks page when finished one-off tasks are the only ones hidden, so you can show them without opening the Sort menu
- [Cloud sessions] Fixed recently used self-hosted environments never appearing among the recent environments on the new session card
- [Cloud sessions] Fixed cloud sessions reporting uncommitted changes every turn after Claude moved a branch to a commit it had pushed from another worktree
- [Cloud sessions] Fixed the self-hosted environment details dialog in admin settings squeezing its content out of view in very short windows or at high zoom; the dialog now scrolls
- [Cloud sessions] Fixed the permission mode picker staying on Auto after a running cloud or Remote Control session refused the switch; it now shows the mode in use and tells you
- [Cloud sessions] Improved scheduled tasks: runs in Anthropic's cloud now load the plugins enabled on your claude.ai account
- [Cloud sessions] Improved Test connection for GitHub Enterprise in admin settings to also connect the way cloud sessions do, and to warn you when that second test fails
- [Cloud sessions] Improved cloud session transcripts: a rename row now names the new title, and repository and environment lists show as a table instead of one line of JSON
- [Cloud sessions] Changed cloud sessions from the web, desktop and mobile apps to start even when a setup script exits with an error, instead of failing to start
- [Remote Control] Fixed the permission mode button in Remote Control sessions showing the wrong mode until you typed; while your computer is online it now shows the real mode on open
- [Claude Tag] Added a dismissible link to the Claude Tag API docs on the Bundles and Channels tabs in admin settings, for Enterprise organizations with Slack connected
- [Claude Tag] Fixed `@Claude !restart` giving up after one failed workspace check in channels shared across Enterprise Grid workspaces; it now retries, then asks you to run it again
- [Claude Tag] Fixed a second confirmation DM and channel note when you connect your Claude account from Slack twice from the same link within a few minutes
- [Claude Tag] Fixed follow-up messages in Slack showing no sign of progress while Claude's session waits for a self-hosted runner; Claude now posts a wait notice in the thread
- [Claude Tag] Fixed Claude sometimes not answering a tag in its own thread in Slack Connect channels where both organizations have installed Claude
- [Claude Tag] Fixed Retry on plugin and skill pages in Claude Tag admin settings discarding unsaved access changes after a failed load; your edits now stay in place
- [Claude Tag] Fixed the repositories control in Claude Tag admin settings showing the same action twice; its menu now lists only what the button doesn't already do

## 2.1.312

- Added `oidc.user_id_claim` to the Claude apps gateway, to identify people by an id_token claim other than `sub`, such as Microsoft Entra ID's `oid`
- Added click to send: in fullscreen, clicking the "to send now" hint under a queued message sends it right away, as its key does
- Fixed managed settings and organization policy not being fetched for the rest of the session after signing in from the VS Code extension
- Fixed Claude overwriting a very large CLAUDE.md, rules file or @-included file in a subdirectory after seeing only its start; Write now asks Claude to read it all or edit in place
- Fixed per-directory and `paths:` skills not being found after a Bash `cd` deeper into a git repository
- Fixed a rare case where the first reply after resuming a session in the terminal could be missing the next time the session was resumed
- Fixed a command with an invalid name stopping all commands from loading, which could leave `claude -p` with no output
- Fixed the Read tool sometimes failing on PDF pages with "pdftoppm failed: Could not write image" when the clean-up of old session files ran at the same time
- Fixed the spinner, OpenTelemetry `effort` values and transcripts naming a newly picked effort level during a task before the model applied it; they now show the level in force
- Fixed the `/model` and `/effort` cache warning saying the re-read waits for your next message; a change made while Claude is working can trigger it sooner
- Fixed some sessions showing as waiting on you when the last message only mentioned items waiting on you mid-sentence
- Fixed agent view restoring input text on the next launch after it was cleared with Ctrl+C just before exiting
- Fixed agent view reopening in shell mode after exiting with Ctrl+D from an empty `!` input
- Fixed vim mode `d`, `c` and `y` with a `gj` or `gk` count larger than the lines left deleting or copying text; like Vim, they now only move the cursor
- Fixed `/verify` showing a long description meant for Claude in `/help` and the `/` command menu instead of a short one
- Improved the prompt's effort indicator: a change made mid-task now says it may wait for your next message, and the note clears when it no longer applies
- Improved WebFetch errors in cloud sessions: a host that does not resolve is now explained as possibly outside the allowed network domains, so Claude names the host to allow
- Changed Bedrock, Vertex, Foundry and Mantle to use the shorter system prompt for model names Claude Code doesn't recognize, such as custom deployment names and inference profile ARNs, even when they front Sonnet or Haiku; set `CLAUDE_CODE_SIMPLE_SYSTEM_PROMPT=0` to keep the full prompt
- Changed automatic model switches after a flagged message to also cover model names Claude Code doesn't recognize, such as custom deployment names; set `CLAUDE_CODE_DISABLE_REFUSAL_FALLBACK=1` to turn them off
- Changed usage limit messages to call the 5-hour window the "5-hour limit" instead of the "session limit"
- Changed cloud sessions started from the CLI to get their names and branch names from the server
- Changed prompt and agent hooks to run at most 24 at a time per session, sub-agents included, plus at most 12 that have waited longer than their event's timeout; a `timeout` under 1 second now counts as 1 second
- Changed a subagent's `autoCompactWindow` to lower the window set by `CLAUDE_CODE_AUTO_COMPACT_WINDOW`, where it had no effect before; it still never raises that window
- Changed OpenTelemetry `mcp_server.name` to report the real name of fixed-URL remote MCP servers declared by plugins from the official Anthropic marketplace, instead of `custom`
- Changed Claude Code to stop sending the `claude_code.safety_event` OpenTelemetry event
- [VSCode] Fixed sessions ending on a bare exit code when your organization's settings couldn't be loaded or were refused at startup; the tab now says why and offers Retry or Sign in again
- [VSCode] Changed usage limit resets to show a clock time ("Resets at 3:10 PM") and to say "5-hour limit"
- [Cloud sessions] Added an effort level to the model picker when you create or edit a routine that runs in the cloud
- [Cloud sessions] Added a Bash editor with colors, line numbers and a Copy button to the setup script box in cloud environment settings
- [Cloud sessions] Improved the step shown when Claude adds a repository to a cloud session: opening it now shows a short table of what happened instead of raw JSON
- [Cloud sessions] Fixed resending an unchanged message after a failed send in a cloud session sometimes running it twice
- [Cloud sessions] Fixed a failed cloud environment creation showing its error only as a toast outside the open dialog; it now appears inside the dialog
- [Cloud sessions] Fixed Edit in a routine's menu on the Routines page going to the routine's page without opening its edit dialog
- [Remote Control] Fixed an unarchived Remote Control session showing as working until a computer reconnected; it now shows as idle
- [Claude Tag] Improved Claude Tag's retry notice in Slack to name the model in use, or say rate limits were hit, instead of a generic API error
- [Claude Tag] Fixed a Claude Tag channel's on/off switch and agent settings falling back to workspace defaults when an older private Slack channel goes public and gets a new ID
- [Claude Tag] Fixed Claude in Slack not replying in channels whose environment has network access set to None
- [Claude Tag] Fixed Claude in Slack sometimes posting a file in the wrong thread when it was answering in another thread of the same channel
- [Code Review] Fixed Code Review reviewing an outdated commit, or none at all, when GitHub delivered a push event late; it now reviews the pull request's current commit

## 2.1.311

- Added `--hold-idle-file` and `--max-hold-min` to `self-hosted-runner`, to keep an idle session while your host reports processes it left running
- Added a tip for the Explanatory output style, shown when you ask Claude for explanations
- Fixed long freezes at startup and after reading or editing files when a CLAUDE.md file holds a very long list item
- Fixed interrupting Claude not taking effect until a timeout while an MCP server had not answered a resource read or a skill was still downloading
- Fixed standard-context sessions stopping with "Usage credits required for 1M context" when a request ran over 200K tokens; Claude Code now compacts the conversation and continues
- Fixed Write and Edit stalling for up to 5 seconds after they ran, and reporting 0 lines changed, when changing thousands of lines in a file
- Fixed subagents being unable to use MCP tools from servers that finish connecting after the subagent starts
- Fixed Claude seeing stale MEMORY.md and CLAUDE.md content right after automatic compaction when those files were edited earlier in the session
- Fixed `claude -p` and SDK sessions saving transcript messages out of order or keeping messages that were taken back
- Fixed `SubagentStop` hooks running about twice a minute for each running subagent instead of once when it finishes
- Fixed the @ file picker ignoring `.ignore`/`.rgignore` negation rules that re-include git-ignored files
- Fixed a subagent's isolated worktree being removed while a background subagent it started was still working in it
- Fixed background agents in auto mode that wait on their own shells starting a new main conversation turn on every wake
- Fixed the Bash tool description claiming the working directory always persists between calls
- Fixed the environment block naming a shell commands don't run in, such as fish when the Bash tool uses zsh
- Fixed `claude mcp add`, `claude mcp remove` and `/mcp` naming the current folder instead of the project entry in `~/.claude.json` that holds a local-scope server when run below a repository root
- Fixed `claude mcp list` and `claude mcp get` showing the error code twice on failed-connection lines (for example `ENOENT: ENOENT: …`)
- Fixed Remote Control sessions staying on "Connecting" for about two minutes when a network proxy blocks a startup request
- Fixed messages that Claude sends to a cloud or Remote Control session appearing as your own message in the Claude mobile apps
- Fixed Claude not being told the cause when a file attached to a message sent over Remote Control or to a cloud session could not be saved because the disk was full, or that a message's attachments past the first 20 were left out
- Fixed WebFetch and WebSearch hanging on a stalled response in Cowork cloud sessions; an unfinished request now fails after 300 seconds
- Fixed a background session that crashed between turns not being restarted while it was attached, pinned, or had a scheduled task or wake-up set
- Fixed the "background service did not respond" error suggesting the disabled `claude daemon restart`; it now suggests `claude daemon stop --any` and says it ends background sessions
- Fixed `claude respawn <id>` starting the background service before reporting that no background session matches the id
- Fixed `/effort` not warning about a prompt cache miss in plan mode when the plan model differs from the session model
- Fixed `/ide` saying the VS Code extension was installed before the install finished or when it failed
- Fixed the Write tool's file preview skipping rows and miscounting hidden lines when a line is wider than the terminal
- Fixed ↑ in an agent's chat tab recalling a message that was still waiting to be delivered, so resending it sent a second copy
- Fixed Cowork cloud sessions losing their connectors and most tools after a restart when a plugin or your settings named an `agent`; Cowork cloud sessions now ignore that setting
- Fixed agent teams sessions showing an empty task list when coming back with `--resume`, `--continue`, `/resume` or `--session-id`, including after `/clear` or a crash, and `/branch` writing to the original session's list
- Fixed pasting text that mentions an image file, such as `! open /tmp/shot.png` or `/review look at /tmp/shot.png`, attaching the image and dropping its path from the prompt
- Fixed the feedback draft card showing its 1/2/0 and Esc shortcuts while the prompt has text, when those keys act on the prompt instead of the card
- Fixed a lone backslash in quotes or brackets, like `"\"` or `(\)`, disappearing from Claude's responses
- Fixed agent teammates compacting their history when `DISABLE_COMPACT` is set
- Fixed the rewind menu offering "Summarize from here" and "Summarize up to here" when `DISABLE_COMPACT` is set
- Fixed a finished `/code-review`, or another skill that runs in a sub-agent, running a second time when a cloud or background session restarts
- Fixed long hidden thinking being cut off as idle on Google Vertex AI, Microsoft Foundry and Claude Platform on AWS, where the endpoint sends thinking progress updates
- Fixed `/ide` saying it had installed the JetBrains plugin when nothing was installed
- Fixed Claude Pro and Max subscribers being told to ask their admin when their subscription can't be used; the message now points to billing settings
- Fixed the diff pane opening by itself after an edit in wide fullscreen terminals when it had nothing to show
- Fixed `/mcp` showing a remote server as failed after "Clear authentication" when the server works without sign-in
- Fixed `/mcp` showing "authenticated" for a remote server that Claude Code sends no credentials to
- Fixed a `--plugin-dir` folder of plugins loading as one plugin when an empty `.mcp.json` was at its top
- Fixed `/usage` never showing large prompt-cache misses under "What's contributing to your limits usage?"
- Fixed status line links staying plain text in background sessions after you open them from a terminal that supports links
- Fixed the /rewind confirmation saying the conversation "will be forked" when the later messages are removed from the conversation
- Fixed the /rewind warning that wrongly said manual and Bash edits are never affected by a code restore
- Fixed plan approval in screen reader mode sending feedback you had dismissed with Escape
- Fixed Claude Code retrying requests the API marked not to retry, which could hold a turn for minutes or, in unattended retry mode (`CLAUDE_CODE_RETRY_WATCHDOG`), indefinitely
- Linux: Fixed sandboxed Bash commands failing with `bwrap: Can't create file` when a `--plugin-dir` folder was also an added directory and `permissions.blockReadsOutsideWorkingDirectories` was on
- Self-hosted runner: Fixed a session failing to start when a rate limit (HTTP 429, or a git wrapper that exits 75) blocks an added read-only repository; it now starts without that repository
- Improved startup time for Pro and Max accounts by skipping two network requests on launches within an hour of the last check
- Improved `/teleport` and `claude --teleport` to warn when a compacted cloud session loads from its last compaction, so the messages it summarized aren't in the local copy
- Improved the messages shown when a background session's process exits: they no longer promise a restart that isn't coming, and they say how to resume the session
- Improved artifacts with several views: Claude now routes each view on the link's `#name` and no longer says the address bar stays the same as you switch views
- Improved shell commands that reach their timeout: the result now shows the output so far and says the command is still running in the background
- Improved compaction: when the model's reply has no summary in it, Claude Code now usually asks for the summary once more before it replaces the conversation
- Improved the Artifact tool's choice between a page and a document: explainers and visual or interactive work become artifact pages; documents are for writing people keep editing or pass around
- Improved startup time for launches whose only arguments are options and their values, such as `claude --model opus`
- Improved the "Connection dropped" API error: it now says where to look first (the proxy or gateway in use, else VPN or firewall; Anthropic API only, Bedrock, Vertex and Foundry are unchanged)
- Improved screen reader mode: deleting a rule in /permissions says "Deleted allow rule …" right away
- Improved the message shown when a pasted sign-in code is refused: it now says the code may have expired or been used, and to sign in again
- Improved Slack connector sends: Claude now checks a channel's topic for posting rules before messaging a channel you didn't name
- Improved screen reader mode: Claude's questions are listed as "Questions: Color (answered), Pages", without arrows or symbols
- Changed `ultrathink` in the interactive terminal to run its turn at xhigh effort on Opus 5.5, Sonnet 5.5, Haiku 5.5 and Fable 5.1 through Anthropic's API; typed while Claude is working, it raises the rest of that turn
- Changed the `ultrathink` rainbow to appear only where the keyword can raise effort, and not when the word is quoted or part of a file path
- Changed Ctrl+D in agent view to match the prompt: on an empty input, pressing it twice exits
- Changed `--output-format json` and `stream-json` output to write DEL, C1 control and Unicode format characters inside strings as `\uXXXX` escapes; parsed values are unchanged
- Changed model names and IDs to drop the `[1m]` suffix and its label on models where the suffix has no effect; the suffix is still accepted
- Changed startup warnings about permission rules in settings files to show once per user until the rule changes
- Changed `/code-review` to tell Claude to put the effort level first and use max only when asked
- Changed `DISABLE_COMPACT` in settings files and in a mod's `$.env.set` so they can only turn compaction off, not back on
- Changed Claude Code on Bedrock, Mantle, Vertex, and Foundry to load model settings from a signed file on downloads.claude.ai; set CLAUDE_CODE_MODEL_CATALOG=off to turn this off
- Changed sessions that set `CLAUDE_CODE_SYNC_SKILLS` with feature-flag fetching off to reuse a claude.ai skills list up to 10 minutes old that another session on the machine fetched
- Changed clicks on scrollbar arrows and bars in fullscreen lists to act when the mouse button is released, so moving off the scrollbar before letting go cancels the click
- Changed `claude purge` to say it deletes data only on this computer, not anything stored by Anthropic
- [VSCode] Added syntax coloring to code blocks in Claude's replies, in light, dark and high contrast dark themes
- [VSCode] Added a "Running UserPromptSubmit hooks" spinner status and screen reader announcement for slow UserPromptSubmit hooks
- [VSCode] Fixed custom skills and custom slash commands sent from the VS Code or JetBrains panel leaving out the open file or selected lines that ordinary messages include (anthropics/claude-code#102799)
- [VSCode] Fixed the extension host freezing while the login shell ran its start-up files to read PATH on macOS and Linux
- [VSCode] Fixed clicking an image in a tool result, or closing its preview, also opening the result's text in an editor tab
- [VSCode] Fixed voice dictation continuing to record after a message was sent with the Send button; sending now stops dictation first, as pressing Enter already did
- [VSCode] Changed the extension to start Claude Code sessions with `DISABLE_TELEMETRY` set while VS Code's telemetry setting is off, so they send no usage metrics or error reports and fetch no feature flags
- [VSCode] Changed the session list side bar to load Web sessions when the Web tab is first opened, not at startup
- [Cloud sessions] Fixed routines in Anthropic-hosted environments staying locked after their owner left the organization and rejoined; the owner can now turn them back on
- [Cloud sessions] Fixed a failed routine API token delete or regenerate showing nothing if the edit dialog had already closed; it now shows an error toast
- [Cloud sessions] Fixed cloud environment dialogs, including the admin dialog, accepting duplicate names; they now refuse a name another listed environment already has
- [Claude Tag] Added a Skills view to Claude Tag analytics showing how often Claude runs each attached skill in Slack channels and which go unused, with Usage links in admin settings
- [Claude Tag] Improved Claude Tag routines that run in a new session: a run with nothing to report can now end without posting a throwaway message to the channel
- [Claude Tag] Changed Claude Tag admin settings to show a lock instead of # for private Slack channels that your own Slack account can see
- [Code Review] Improved Code Review's check run to say no further automatic review will start when the model still can't analyze a change on the automatic retry
- [Code Review] Improved Code Review reliability: a review whose session fails to start because of a transient server fault is now retried once automatically, and its check run says so

## 2.1.310

- Added the Monitor tool and plugin monitors on Bedrock, Vertex, and Foundry, and when telemetry or nonessential traffic is disabled; long foreground sleeps are now blocked there too
- Fixed requests failing behind some gateways and compatible servers that reject the `effort-2025-11-24` beta value or mid-conversation system messages; Claude Code now retries without them
- Fixed background cleanup deleting some recent files, such as pasted images, when `cleanupPeriodDays` is set to a very large value
- Fixed compaction after a "Prompt is too long" error keeping too much of a conversation with dense text, such as base64 or SVG, so the next request could fail again
- Fixed file read permission prompts not showing where a symbolic link leads
- Fixed a question's auto-continue timeout firing the moment the external editor closed after a long edit
- Windows: Fixed PreToolUse and PermissionRequest hooks letting a tool call through when Git Bash is missing and the hook's command is only quoted strings, such as a quoted path
- Improved auto mode's prompt before the first read outside the working directories: it now says when blocking those reads makes shell commands ask for permission
- Improved memory use of non-interactive sessions (`-p`, Agent SDK) during compaction when the transcript file is very large
- Improved a mod's `Image` to draw inside tmux with `allow-passthrough` and `focus-events` on, in kitty, Ghostty, and iTerm2 3.5+ with fullscreen rendering, where it showed only its `alt` text
- Linux: Improved `/sandbox` and the sandbox startup warning to name Ubuntu's AppArmor restriction on user namespaces, and how to lift it, when it keeps bubblewrap from starting the sandbox
- Changed the error for an MCP tool call that times out in a non-interactive session while the server's elicitation is unanswered: it now tells Claude that no answer came and not to repeat the call
- [VSCode] Fixed pressing Enter on the plan review card's "Send feedback and keep planning" button approving the plan instead of sending your comments back
- [VSCode] Fixed the panel showing "Something went wrong" after "Switch branch & continue" on a cloud session opened from Session history's Web tab
- [Cloud sessions] Added Claude Code cloud sessions and Remote Control permissions to Enterprise custom roles, so Owners can control access to each by role
- [Cloud sessions] Added a Choose file button to load a cloud environment's setup script from a file
- [Cloud sessions] Fixed failed saves and archives in the cloud environment edit dialog showing no error inside the dialog
- [Cloud sessions] Fixed failed routine API token actions showing only a toast; the error now appears in the routine edit dialog
- [Cloud sessions] Improved the session start checklist to show a cloud environment's setup script output in a scrolling box
- [Cloud sessions] Changed turning on Cloud sessions or Remote Control in admin settings to ask for confirmation and list the custom roles that have that permission
- [Cloud sessions] Changed the cloud environment dialog to open network access, setup script and environment variables from rows instead of listing every editor at once
- [Claude Tag] Fixed Claude Tag treating `!` commands such as `!restart` and `!help` as ordinary messages when sent in bold, italic or strikethrough
- [Claude Tag] Fixed Claude Tag admin channel and workspace pages being replaced by a load error when a background refresh of the bundle list fails
- [Claude Tag] Fixed Claude Tag's spend limits page in admin settings reporting that no channels match a filter while channel names are still loading
- [Code Review] Fixed the Code Review admin section hiding its repositories and switches after a failed refresh of the repository list
- [Code Review] Improved the Code Review admin section to retry the first load and show one Try again banner when it still fails

## 2.1.309

- Fixed sandboxed Bash commands on macOS and Linux running the shell's startup files outside the sandbox before each command
- Fixed macOS sandbox `denyWrite` glob patterns not applying at a path's real location when the pattern's folder is reached through a symlink
- Fixed sandboxed commands and auto-accepted edits being able to modify the MCP config file passed with `--mcp-config`
- Fixed a disabled MCP server being reconnected by a later permission prompt in print and SDK sessions
- Fixed the Bash permission check trusting a variable set by a command whose redirect can fail to open
- Fixed Bash permission checks not prompting for some compound commands that change directory before running git when the `cd` is wrapped or prefixed, as they do for a plain `cd`
- Fixed an `Edit(path)` deny rule not blocking a Bash redirect to that path in some commands that also held a subshell
- Fixed worktree-isolated sessions accepting some locale-prefixed commands the isolation guard should refuse
- Fixed worktree-isolated sessions on zsh accepting some arithmetic commands that the isolation guard should refuse
- Fixed worktrees and branch checkouts that Claude Code creates so they ignore git replace refs, as its other git operations already do
- Fixed profile store write protection not applying when the config directory is reached through a symlink
- Fixed sessions compacting repeatedly after reading files under a very large nested CLAUDE.md; a nested CLAUDE.md over the size limit now loads only its start
- Fixed ctrl+enter (send now) only queuing a message when pressed before the response had started, and restarting a prompt's hooks while leaving the message queued when pressed while those hooks were running
- Fixed key-bound slash commands running in the shell from `!` mode
- Fixed ctrl+o not showing messages from other agents and sessions that are still waiting to be delivered; they now appear in full under the transcript, marked as waiting
- Fixed long tool output previews being cut through an emoji, leaving session transcripts that `jq` could not parse
- Fixed Read reporting "File does not exist" for PDF page ranges in Linux sandboxes that share the parent's `/proc`
- Fixed messages from a Claude Desktop-hosted session sometimes being lost when its connection refreshed
- Fixed features missing from Claude Code sessions in the Claude desktop app when the terminal on the same computer was signed in to a different account or organization
- Fixed the `claude remote-control` status line showing `HEAD` as the branch for a folder that is not in a git repository
- Fixed split-pane agent teammates not inheriting the tool deny and `--tools` rules given on the leader's command line
- Fixed sessions renamed with `/rename` appearing to other sessions under a generated name after a VS Code window reload or a non-interactive `--resume`
- Fixed the `/rewind` list showing "No code changes" for a turn that changed checkpointed files through `/code-review --fix`, a subagent or a shell command
- Fixed `/privacy-settings` showing an out-of-date "Help improve our AI models" value; it now also says when the setting can't be fetched
- Fixed feedback saying "try again later" when your organization does not accept feedback; it now shows the server's reason and where to report a bug
- Fixed oversized /feedback reports failing instead of being resent without the transcript
- Fixed a skill in an `--add-dir` folder being unreachable when another skill already held its name; it is now offered as `<folder>:<name>`
- Fixed `/verify` and `/code-review` not finding a nested package's own skill when its files were changed from the shell
- Fixed the /claude-api skill saying that `ant beta:worker poll --on-work` passes trace context to the command
- Fixed the /claude-api skill's C# tracing setup missing spans from the cloud platform clients
- Fixed the /claude-api skill saying that API spans for requests to Claude Platform on AWS can't join the caller's trace
- Fixed hooks that run in PowerShell not blocking when the hook's program exits with code 2, and on Windows `PreToolUse` and `PermissionRequest` hooks with `"shell": "powershell"` failing open when Git for Windows isn't installed
- Fixed a mod's `turn.step` hook that names a model by alias, such as `haiku`, failing every request with a model error: the alias now resolves to its model
- Fixed plugins and skills synced from claude.ai being removed, sometimes mid-session, after a disk read error
- Fixed artifact publishes and updates being refused for some ordinary pages, such as pages with certain minified scripts or artifacts Claude could not read first
- Fixed Claude asking for permission on each artifact update for the rest of a turn after the conversation was compacted in that turn
- Fixed fine-grained tool streaming staying off on Amazon Bedrock when `ANTHROPIC_BEDROCK_BASE_URL` is set to the default `bedrock-runtime.<region>.amazonaws.com` endpoint
- Fixed the "Waiting for API response" hint flickering behind gateways that send only keepalive pings: routes off Anthropic's backend now wait 45 seconds
- Fixed Claude notifying unrelated GitHub users by writing role names and placeholders as mentions in PRs, issues and comments
- Linux: Fixed sandbox write denies lifting when a background command outlived the session
- Windows: Fixed PowerShell permission checks auto-approving some `Set-Location` or `cd` commands that target the current directory and carry extra arguments; these now prompt for approval
- macOS: Fixed the "Install Command Line Developer Tools" dialog opening each time Claude Code starts on a Mac without Xcode or the Command Line Tools
- Self-hosted runner: Fixed `--startup-timeout-min` stopping a session whose first prompt, such as `/code-review`, was still working in a subagent; a frozen process is still stopped
- Improved the speed of many git commands Claude Code runs for itself on Windows; on every platform, errors from those commands now show in English even when git is set to another language
- Improved the error when a hooks module is nested too deep to load: it now names the file instead of showing a bare stack-overflow message
- Improved disk-full handling: a Bash command cut off by a full disk now says so and names the folder to free up, and starting on a full temp volume prints a clear message, not a raw ENOSPC error
- Improved the /claude-api skill to offer API tracing alongside SDK tracing when asked to add OpenTelemetry
- Improved the /claude-api skill to check the live docs before saying a feature is unsupported
- Self-hosted runner: Improved sessions that move to a new runner: Claude now sees the tool call that was interrupted, marked as outcome unknown
- Updated the bundled dataviz skill to accept APCA as a text-contrast measure (keeping WCAG 2 ratios where AA conformance is required), add an `apca(text, background)` function to its palette validator scripts, and say whether a label inside a colored chart fill should be white or near-black
- Updated the /claude-api skill: service account keys and Workload Identity Federation tokens can now manage OpenTelemetry destinations
- Changed `sed -i` to get the standard Bash prompt and run as written, not a simulated file-edit preview; like other Bash edits, it is no longer restored by `/rewind`
- Changed `claude ultrareview` to require workspace trust: it asks on a terminal, else refuses; scripts pass `--trust-workspace`, which takes no value (put a PR number or base branch before it), or set `CLAUDE_CODE_DISABLE_ULTRAREVIEW_TRUST_CHECK=1`
- Changed the dangerous `rm` and `rmdir` prompt in bypass permissions mode in the Desktop app and VS Code to deny the command at once with a rewrite hint, so unattended sessions keep going
- Changed commands the settings exclude from the sandbox to ask before writing to its write-list paths while the sandbox is enabled but cannot run; the unsandboxed fallback is refused there
- Changed worktree creation and reuse so git no longer fetches objects on demand, in ordinary clones and in partial clones with a Bash sandbox configured; such a partial clone fetches them first
- Changed the `/claude-api` skill to build Managed Agents subagent teams on `multiagent_20261001` with dynamic workflows on by default, instead of `coordinator`
- [VSCode] Added a log warning that says what to do when dictation or the extension's own requests fail certificate verification, such as behind a TLS-inspecting proxy
- [VSCode] Fixed the Claude panel staying blank after the editor cached an incomplete copy of its files; it now recovers by itself, or says what went wrong and how to fix it
- [VSCode] Fixed Session history filling up with empty "Untitled" sessions each time you start a new session without sending a message
- [VSCode] Fixed long slash-command messages such as `/goal` filling the chat panel; they now fold behind Show more like other prompts (anthropics/claude-code#97469)
- [VSCode] Fixed long messages not folding behind Show more after the chat panel is made narrower
- [VSCode] Fixed Ctrl+J in the chat input always inserting a newline: it is now left to VS Code and the OS when "ctrl+j" is set to null in the Chat context of ~/.claude/keybindings.json
- [VSCode] Fixed a mod's "From the … plugin" label above the prompt being drawn over the slash command and @-mention menus (anthropics/claude-code#102981)
- [VSCode] Fixed an empty list item, paragraph or code block, and list items renumbered from 1, when pasting copied LaTeX math
- [VSCode] Fixed the feedback error showing only an HTTP status when your organization does not accept feedback
- [VSCode] Improved Edit and Write speed in the chat panel: the wait for new problems after each edit is now 0.75 seconds in most cases, down from 1 to 1.5 seconds
- [Cloud sessions] Fixed the Add connector list in routine forms saying no connectors were available while they were still loading
- [Cloud sessions] Fixed the cloud environment editor shuffling environment variables and adding backslashes to values that contain both kinds of quote
- [Cloud sessions] Fixed the self-hosted environment details dialog in admin settings so its title, tabs and buttons stay in view while only the content scrolls
- [Cloud sessions] Fixed the "read documentation" tool row in cloud sessions, which showed escaped JSON instead of a readable page
- [Cloud sessions] Improved a cloud session's Changes pane, which now says when it lists only pushed commits or only Claude's edits
- [Claude Tag] Fixed Claude in Slack posting a draft you approved for a channel into your DM by mistake; a post with no channel is now refused so it can go to the approved channel
- [Claude Tag] Fixed Allow and Deny on Claude's approval cards in Slack doing nothing when the session had stopped; your answer now restarts the session
- [Claude Tag] Fixed Claude ignoring untagged messages in a Slack channel after its workspace moved to a different Claude organization, including unshared channels on Enterprise Grid
- [Claude Tag] Fixed Claude in a Slack channel posting a threaded reply before reading a newer message someone had just added to that thread
- [Claude Tag] Fixed the Slack page in Claude Tag admin settings saying no workspaces were connected when the list failed to load; it now shows an error with a Retry button
- [Code Review] Fixed a finished review showing no check on the pull request when earlier tries to create it failed; a final try now adds a completed check
- [Code Review] Fixed a push queued behind a running review still starting a review after `@claude review stop`; its check now closes and says why

## 2.1.308

- Bug fixes and reliability improvements

## 2.1.307

- Added `/claude-api api-version` to move Claude API code to API version `2026-10-21`
- Added the `claude_code.safety_event` OpenTelemetry event for each tool call a permission rule, auto mode, a safety check, a hook or the sandbox stopped, prompted or sent back
- Fixed requests failing with a model-not-found error when `CLAUDE_CODE_DISABLE_1M_CONTEXT` is set and the model is an alias with the `[1m]` suffix, such as `opus[1m]`
- Fixed the `prompt-caching-scope` beta header being sent behind custom `ANTHROPIC_BASE_URL` gateways and on Foundry, where it has no effect
- Fixed MCP servers showing "needs authentication" in `claude -p` on macOS while the login keychain was locked; they now say why, and the next run after an unlock connects without a new sign-in
- Fixed MCP servers being reported as timed out, and staying failed in headless runs, when a macOS or Linux computer went to sleep while they were connecting
- Fixed HTTP MCP tool calls being sent twice when the connection closed mid-call; only read-only or idempotent tools are now retried
- Fixed a turn sometimes starting without an SDK MCP server's latest tools when a background task was running
- Fixed some "Autocompact is thrashing" errors in turns that read many PDF pages, images or other large tool results
- Fixed `/autocompact` in cloud sessions going back to the default window after the session restarted
- Fixed a conversation cleared with `/clear` sometimes coming back when a cloud or self-hosted runner session restarted
- Fixed `CLAUDE_STREAM_FIRST_BYTE_TIMEOUT_MS` being ignored in Claude apps gateway sessions
- Fixed telemetry from Claude Desktop sessions behind a Claude apps gateway being rejected when `OTEL_EXPORTER_OTLP_HEADERS` is set
- Fixed `/permissions` > Recently denied not showing the denied shell command, and auto mode's local classifier ignoring an approval from there when it checks a retried command; approving a row now names the command, not its description
- Fixed `/help` and the `/` command menu showing long model-facing descriptions for bundled skills such as `/claude-api` instead of their short descriptions
- Fixed subagent transcripts recording placeholder token usage and an empty stop reason for streamed responses
- Fixed model switches through the Agent SDK's `setModel()`, and apps built on it, being refused when the API took more than 5 seconds to confirm the model; Claude Code now waits up to 15 seconds
- Fixed a background command stopped through a connected app (such as the desktop app archiving an idle session) being reported to Claude as stopped by the user; the notice now names its output file
- Fixed WebFetch in Cowork cloud sessions reporting a tool error when a site answered with a 4xx status or a robots.txt refusal; it is now a normal result, as in local sessions
- Fixed write tools on a directly configured GitHub MCP server showing a form that closed without creating anything in the desktop app's Code tab
- Fixed Artifact tool reads failing with a connection reset when the server had closed a reused connection
- Self-hosted runner: Fixed sessions with `--use-anthropic-git-proxy` committing a `.claude/settings.local.json` left in the clone by an earlier session
- Self-hosted runner: Fixed archiving or requeueing a session, or stopping the runner, during its checkout hook leaving the hook's processes running and the runner's slot held
- Improved recovery from unparseable tool calls: Claude Code now retries the call up to twice before ending the turn with an error
- Improved fork subagents launched together: each is now told which launch is its own, so forks are much less likely to try to start each other's work
- Improved browser sign-in: the success page now appears as soon as sign-in completes, without waiting for your account profile to load
- Improved web search errors in cloud and self-hosted runner sessions: a search refused with a 403 that gives a reason now shows that reason instead of a generic "Authentication error"
- Improved the time to the first reply in cloud sessions when one of the desktop app's MCP servers can't connect
- Improved Remote Control connect time for sessions whose transcript contains large pasted images or PDF reads
- Changed the notice Claude gets when the WebSearch budget is used up to also tell it not to query search engines in a browser or through computer use
- Changed the `axScreenReader` setting and `CLAUDE_AX_SCREEN_READER` in a settings `env` block to apply only from user, managed or `--settings` settings (since 2.1.305)
- Self-hosted runner: Changed checkout hooks to be stopped after 30 minutes by default, failing the session's setup; if yours needs longer, raise `--checkout-hook-timeout-min` or set it to `0`
- Self-hosted runner: Changed the certificate file built for Anthropic-managed git to filter its trusted certificates as the CLI does; a `[runner:warn]` line gives the number left out
- [VSCode] Added a notice on the microphone button when voice dictation stops by itself (15 seconds without recognized speech, or the 2-minute limit), saying why and that the text so far is kept
- [VSCode] Fixed a long prompt expanded with Show more covering the whole chat panel: a pinned prompt is now capped at 40% of the panel and scrolls
- [VSCode] Fixed part of a list item or table cell with LaTeX math pasting as a new list or table in rich text editors
- [VSCode] Fixed dictation failing behind a TLS-inspecting proxy when `NODE_EXTRA_CA_CERTS` is set only in `~/.claude/settings.json`; it now also follows `CLAUDE_CODE_CERT_STORE`
- [VSCode] Changed the "still open somewhere else" notice to also cover a Claude process left over from an extension restart, which usually ends on its own within about 10 minutes
- [VSCode] Changed voice dictation to filter its trusted certificates as the CLI does
- [VSCode] Changed the extension's own requests to filter their trusted certificates as the CLI does, and to trust the `NODE_EXTRA_CA_CERTS` file named in the environment or in user settings
- [Cloud sessions] Fixed the repository picker saying "No repositories match" while a search was still running; it now shows "Searching…" until the results arrive
- [Cloud sessions] Fixed the "Waiting for a runner" status on self-hosted environments being cut off; with on-demand runners it now counts up from your last message and shows failed attempts
- [Code Review] Added `@claude review stop` (also `off` and `pause`) to Code Review, ending an `@claude review always` subscription on a pull request without starting a new review

## 2.1.306

- Fixed `claude -p` inside cloud sessions reporting "Not logged in" when started without the session's environment variables
- Fixed an API error being replaced by "prompt is too long", and an unneeded compaction, in sessions with many MCP tools

## 2.1.305

- Added `sandbox.allowNestedUserNamespaces` so sandboxed commands on Linux can create user namespaces (Chromium, rootless podman); this lets them get around the sandbox's file protections
- Added `CLAUDE_CODE_RETRY_WATCHDOG_USAGE_LIMIT_RECHECK_MS` so unattended retry mode (`CLAUDE_CODE_RETRY_WATCHDOG`) notices a usage limit that was lifted before its reset
- Fixed every request failing on Vertex, Bedrock and other providers when the endpoint or a gateway rejects tool search, and behind gateways with ToolSearch disallowed or left out of `--tools` (a 2.1.304 regression): Claude Code now retries without it
- Fixed `/effort` and `/autocompact` settings not applying when the model name differed from a `modelOverrides` value by letter case or a `[1m]` tag
- Fixed new worktrees in a bare repository sometimes starting from local HEAD instead of the default branch, and unchanged subagent worktrees sometimes not being cleaned up
- Fixed Bash commands on a full disk failing with a raw `ENOSPC` file path: the error now says the disk is full and that nothing ran
- Fixed an MCP server passed by a cloud session or by the SDK's `setMcpServers` being replaced later in the session by a same-named server from your own settings
- Fixed Claude naming the wrong model for a subagent's work after the subagent switched to a fallback model
- Fixed cloud sessions and teammates not telling Claude when a compaction had to leave the oldest messages out of its summary to fit
- Fixed more cases of scheduled Cowork cloud sessions waiting five minutes for each subagent whose WebFetch needed a URL approval that nobody was there to give
- Fixed Workflow resume re-running already-completed `pipeline()` and `parallel()` agents instead of serving them from the run's journal
- Fixed Remote Control leaving empty "(session)" entries in `/resume` after switching conversations with `/resume`
- Fixed `/usage` rows being cut off in narrow terminals
- Fixed startup warnings printing as raw text above the logo: they now go to the debug log, and permission rules that restrict nothing show as warning rows under the banner
- Fixed screen reader mode: search boxes now say "Search:" instead of a symbol VoiceOver read as "telephone recorder", and highlighted prompt text, such as Ctrl+R search matches and "ultrathink", no longer has spaces inside words
- Self-hosted runner: Fixed a start script that shares only its stdout with the runner or orchestrator failing with `Resource temporarily unavailable` when `TERM` is set (a 2.1.300 regression)
- Self-hosted runner: Fixed repository access failing since 2.1.296 when a git credential helper or askpass program reads its settings through `GIT_CONFIG`
- Self-hosted runner: Fixed the orchestrator reporting a spawn-runner hook as timed out when a runner it started in the background kept its output open
- Improved `/usage`: each warning is now a one-line fix that names its source, and `f` applies the fixes; the same fixes appear in VS Code and `/doctor`
- Improved MCP consent dialogs so an Enter meant for the prompt is less likely to be taken as Accept
- Improved a mod's `Image` to draw its picture in iTerm2 3.5 and later with fullscreen rendering, where it showed only its `alt` text
- Remote Control: Improved the spawn-mode messages: pressing `w` now says the new mode is saved for the folder, and a later `claude remote-control` start that uses the saved mode says where it came from
- Changed `allowedMcpServers` to stop filtering `managed-mcp.json` stdio servers that use `${VAR}` only in `env`: one your allowlist left out now loads on upgrade; use `deniedMcpServers` to keep it off
- Changed plugins that Claude Desktop mounts by path to no longer keep their `allowed-tools` when your organization's managed settings set `allowManagedPermissionRulesOnly`
- Changed the `/artifacts` delete confirmation to take 1 or Enter to keep, 2 to delete, and Esc to cancel; `y` and `n` no longer answer it
- Changed a mod's docked pane to stay within 45% of the terminal's width, including a width kept from a wider terminal
- [VSCode] Added a "Running start-up hooks" spinner status, with a screen reader announcement, while SessionStart or Setup hooks run
- [VSCode] Fixed the spinner cutting off "Compacting..." when your `spinnerVerbs` setting replaces the built-in verbs with short ones
- [VSCode] Changed the message shown when a session does not start in time and no hook is running: it now leads with the output logs and lists causes instead of pointing to sign-in and network first
- [Cloud sessions] Fixed the Cloud environments admin page wrongly refusing to save an existing environment with an "installs packages" error
- [Cloud sessions] Improved deleting a self-hosted environment so the dialog and error messages say what blocks the delete and what it will affect
- [Claude Tag] Added public Slack channels Claude hasn't joined to the Claude Tag admin Add place search, so admins can set one up from there
- [Claude Tag] Fixed Claude Tag access bundles so a repository that moved to another GitHub account can be added again
- [Claude Tag] Fixed a routine set up in a Slack DM thread no longer posting after another routine in that thread restarted the conversation; both now keep posting there
- [Claude Tag] Fixed routines set up in a Slack thread reporting success without posting after the conversation ended; those runs are now skipped and the creator is told
- [Claude Tag] Improved Claude Tag admin pages in large organizations so plugin, skill and bundle edits work while the channel list is still loading
- [Code Review] Fixed Code Review sometimes not reviewing the newest commit when several pushes landed on a pull request during a review
- [Code Review] Changed Code Review re-reviews so they no longer open with LGTM while earlier blocking findings are still open

## 2.1.304

- Added a transcript line when a plugin that runs first skips one of your mod's hooks, naming the event and the plugin
- Added `decider: "person"` to a mod's `tool.check` answer: only the permission dialog or a host's callback can approve the ask, and it is refused with the mod's reason where nobody can be asked
- Added `e.isReadOnly` to a mod's `tool.check` event, set when the tool call is read-only
- Added `/auto-mode-setup`: a guided setup that reads your project and recent sessions to teach auto mode about your environment, now also available on Bedrock, Vertex, Foundry, Claude apps gateway and telemetry-disabled sessions
- Added `/claude-api managed-agents-secure`, which compares a Managed Agents agent's settings with Anthropic's published security guide, without changing anything
- Added the names of the tools called earlier to the compaction summary in the transcript view (Ctrl+O)
- Added a warning on Pro and Max plans when resuming an inactive conversation would use a noticeable share of your 5-hour usage limit: resume anyway, or start a new conversation and Claude can look up the previous one if you refer to it
- Fixed the organization policy not refreshing until the hourly check after approving an `ANTHROPIC_API_KEY` at startup or switching "Use custom API key" in `/config`
- Fixed sandboxed commands failing to start on Linux when a `sandbox.filesystem.denyRead` glob contains brackets that are not a character class, such as a `[user-id]` route folder
- Fixed `rm -r` of a mounted drive or a folder at its top level (`/Volumes`, `/media`, WSL's `/mnt/c`) not getting the safety prompt that `rm -rf /Applications` gets
- Fixed `CLAUDE_CODE_TRANSCRIPT_LOCAL_GC` dropping messages from the saved transcript when the disk filled up while the file was being trimmed
- Fixed a plugin keeping a headless run going past `--max-turns`, Stop, or ended input by spawning subagents or re-running a finished one
- Fixed a failed mod reload removing the tools and commands of the version that stays loaded, and its messages being wrong or silent about whether the previous version is still loaded
- Fixed a click on a mod's button being lost when buttons with the same label and no `key` were redrawn unchanged
- Fixed mod sharing in the built-in `plugin-authoring` skill stopping at the secret scan on machines with managed settings and on Team and Enterprise plans
- Fixed scheduled Cowork cloud sessions waiting five minutes again for each subagent whose WebFetch needed a URL approval that nobody was there to give
- Fixed Write results and rejected edits showing a file outside the working directory as `../../…`; they now show `~/…` or the full path
- Fixed a claude.ai Directory plugin's skills not running as commands when picked from the "/" menu in Cowork cloud sessions
- Fixed Remote Control permanently withholding a desktop conversation's history when a different account was signed in to the terminal
- Fixed Remote Control failing to start from Claude Desktop when DISABLE_TELEMETRY or DO_NOT_TRACK is set on a paid plan
- Fixed model switches, messages and interrupts waiting behind a context usage check in SDK and desktop sessions
- Fixed `context_management: Extra inputs are not permitted` errors behind LLM gateways; Claude Code now resends the request without that field
- Fixed OpenTelemetry settings delivered through server-managed settings being ignored for the whole session after signing in during first-run setup or the first start after /logout
- Fixed unsandboxed Bash commands in Claude Desktop Code tab sessions on macOS and Linux not seeing environment variables exported in shell startup files such as ~/.zshrc
- Fixed the Consumer Terms notice being skipped for a day or longer after a server error
- Fixed `/privacy-settings` offering choices that may not apply to you after a network or server error
- Fixed a "Context limit reached" or "Prompt is too long" error after stopping a turn while Claude Code was compacting a conversation the API had rejected as too long
- Fixed subagents sometimes forgetting their most recent work when they were messaged or resumed right after finishing
- Fixed `claude --help` text for `--tools`, `--resume`, `--debug`, `--json-schema`, `--disable-slash-commands`, `--system-prompt-snapshot` and `claude update` to match actual behavior
- Fixed `claude --worktree` removing the worktree and its branch without asking at exit when HEAD was detached or on another branch, which could lose commits
- Fixed resumed and cloud sessions sending Claude the whole skill list again each time plugins reloaded at startup
- Fixed an interrupt not ending a Read that waits on an idle pipe or device named like an image
- Fixed `/effort status`, `/effort ultracode` and the prompt's effort indicator showing a guessed effort level when `CLAUDE_CODE_EFFORT_LEVEL` is `auto` or `unset` and no level is sent
- Fixed a PreToolUse hook's deny reason being replaced by a timeout error when an Agent SDK callback hook on the same tool call timed out
- Fixed Bash and PowerShell deleting a large command's output file when it could not be copied to the session's tool-results folder, unless the disk is full
- Fixed notes typed into a multiple-choice question with previews being cut off with "…" in terminals under about 100 columns, hiding what was typed (anthropics/claude-code#82768)
- Fixed self-paced `/loop` wakeups scheduled at the 1-hour maximum firing just after the 1-hour prompt cache expired, so those wakeups no longer re-read the conversation uncached
- Fixed agent teams: approving a shutdown request from the main session no longer exits the whole CLI
- Fixed a skill's `once` hook also removing another skill's identical hook after it ran
- Fixed transcript mode's `{` and `}` landing the prompt on an inconsistent row, or off screen, instead of the transcript's first row
- Fixed `CLAUDE_CODE_AUTO_COMPACT_WINDOW=200k` silently setting a 100K window: the variable now accepts `k` and `M` suffixes like `--autocompact`, and warns when a value is out of range or ignored
- Fixed Ctrl+C in the agents view clearing a text selection without copying it when pressed before the mouse button was released
- Improved `/usage` to say when a rate limit on usage data ends instead of "try again in a moment"
- Improved the lines shown when a mod written in the session loads, reloads or fails to load
- Improved artifacts with several views: when you ask for links to them, Claude now writes out each view's link and explains that the address bar stays the same as you switch views
- Improved cloud sessions: a new conversation's first turn no longer waits for the local (stdio) MCP servers of plugins synced from claude.ai, unless a server sets `alwaysLoad: true`
- Improved how a remote session recovers its status when the server refuses a status update that carried other session data
- Improved session file size in auto mode: the safety classifier's context is no longer stored with every request
- Improved the `claude -p` invalid-settings warning: a file that did not load lists only what stopped it, and long lists are capped per file
- Improved resume of large compacted sessions in SDK and headless mode: the first request after resuming is sent sooner
- Improved responsiveness and throughput when many subagents are running at the same time
- Improved memory use when sending requests in long or resumed conversations
- Self-hosted runner: Improved the error shown when the git host answers "not found" for a session's repository: it now names the repository and whom to ask
- Windows: Improved git command start-up with a standard Git for Windows install by running its git.exe directly instead of through its cmd launcher
- Changed mods' `settings.read` hooks to receive each settings layer and rewrite the merged settings, so a managed mod can make an organization's setting a ceiling, including the `cleanupPeriodDays` the retention sweep uses
- Changed the `/artifacts` delete confirmation to show numbered choices: 1 or Enter keeps the artifact, 2 deletes it, and y, n and Esc still work
- Changed the question that turns on the mods Claude writes in a session to plain text with no link or session id; it stays up when a new turn starts, and Claude tells you what loaded when you turn them on
- Changed tool search to be on by default behind a custom `ANTHROPIC_BASE_URL`; a 400 or 422 from the gateway is retried without it
- Changed compaction to send Claude the skill list again afterwards; `/reload-skills` now sends only new or changed skills
- Changed skill hooks: the skills of one source (a repo, your own folder, or a plugin) can register at most 1,024 hooks and 16,384 matcher characters per session
- Changed skills under a policy that allows hooks from plugins only: a skill used in the main conversation whose hooks are kept out no longer gets its `allowed-tools`
- Updated the /claude-api skill to use the `ant` CLI on Claude Platform on AWS instead of falling back to the SDK or curl
- Removed the notes from `claude plugin validate` that predicted where a mod's hooks would run
- Removed the "(research preview)" label from the `/fast` dialog title on Opus 5.5
- [VSCode] Added mod drawing in the chat panel for sessions on Amazon Bedrock, Google Vertex AI and Microsoft Foundry, behind an LLM gateway, or with telemetry turned off
- [VSCode] Fixed one cause of sessions failing to start with "Subprocess initialization did not complete within 60000ms": time a SessionStart command hook spends running no longer counts toward the limit, up to 10 minutes in total
- [VSCode] Fixed a session closed while it was starting keeping its Claude Code process running until the start ended
- [VSCode] Fixed a mod's drawings disappearing from a long-open panel until the next turn on machines that also run an older Claude Code
- [VSCode] Fixed Past conversations hiding sessions when `claudeCode.claudeProcessWrapper` is set
- [VSCode] Changed background sub-agents to show as one status line under their Agent card instead of streaming every step into the chat; the full transcript stays in /tasks
- [Cloud sessions] Fixed folders in the composer's @ list showing no name in cloud sessions, where picking one added only a space instead of a mention
- [Claude Tag] Fixed Claude going silent in a thread when its channel becomes shared across Enterprise Grid workspaces mid-task; it now posts a one-time note to @-mention it in a new thread
- [Claude Tag] Fixed `@Claude !fork` typed outside a thread getting no visible reply; Claude now shows you a private note saying to run it from inside a thread
- [Code Review] Added review levels to Code Review: Owners choose Quick, Standard (the default), or Deep for the organization, and can give individual repositories their own level
- [Code Review] Added an option in Code Review admin settings to review every repository in a GitHub organization, including ones added later, without selecting them one by one
- [Code Review] Fixed pull requests opened within a minute or two of an admin turning on Code Review being silently skipped; they are now retried and reviewed

## 2.1.303

- Bug fixes and reliability improvements

## 2.1.302

- Added `CLAUDE_CODE_AUTO_MODE_MODEL` to choose the model the client-side auto mode classifier uses; it does not change the model for server-side auto mode
- Added an `Idle compaction` row to `/config` for turning idle compaction off or back on; the notices shown after an idle compaction now say how to turn it off
- Added a notice to `/design-sync` and `/design-login` that standalone Claude Design (claude.ai/design) closes by December 14, 2026
- Fixed a "Prompt is too long" error when stopping a turn while the conversation was being compacted
- Fixed requests failing with "diagnostics: Extra inputs are not permitted" after switching to Vertex or Bedrock mid-session
- Fixed the Read tool loading an image file of any size, or a pipe or device named like an image, entirely into memory; image sources over 128 MB are now refused
- Fixed `/autocompact` and `/effort` saving to the wrong model when a gateway names Opus 4 or 4.1 with a prefix, such as `anthropic/claude-opus-4-1`
- Fixed a prompt cache miss when a tool added mid-session was loaded again through ToolSearch or after compaction
- Fixed `claude plugin` and other subcommands sometimes exiting before a queued settings or config write finished, which could lose the change or leave a `.tmp` file behind
- Fixed plugin marketplaces re-cloning on every refresh, and newly installed git plugins showing version "unknown", when git defaults to the reftable ref format
- Fixed the PowerShell tool not finding commands in a plugin's `bin/` folder, and reporting an error when a search that finds nothing (rg, grep, findstr, git grep) is piped into `Select-Object` or another formatting cmdlet
- Fixed Claude in the desktop app pointing you to claude.ai settings or `/mcp` to authorize or reconnect an MCP server where that option isn't available
- Fixed artifact publishes sometimes failing when Claude sent an empty list of edits, and Claude retrying an artifact update the wrong way after a newer version of the artifact turned it away
- Fixed `classifier_category` missing from OpenTelemetry `tool_decision` events for most auto mode classifier blocks, and new `tool_decision` attributes pushing out `tool_use_id`, `tool_source` and `tool_parameters` when `OTEL_LOGRECORD_ATTRIBUTE_COUNT_LIMIT` is low
- Fixed rows in the agents view staying blank after moving down a long list or folding a section
- Fixed `claude remote-control --help` not printing its usage and exiting when not signed in
- Fixed `/design consent` and `/design revoke` suggesting `/design-login` when they fail in a cloud session, where it isn't available; the message now points to claude.ai/design/settings
- Fixed MCP servers showing no tools, or every tool call failing, when the server negotiates protocol version 2026-07-28 but omits `resultType`, `ttlMs` or `cacheScope`
- Fixed prompt suggestions spending usage credits on models your plan pays for only with credits: they are now skipped after a reply billed to credits
- Fixed URLs written in backticks being clickable only on their first row when they wrap; the whole URL is now one link in terminals that support hyperlinks
- Fixed `claude plugin details <name>@builtin` suggesting `claude plugin list`, which never shows built-in plugins, when the plugin isn't found; it now points to `/plugin`
- Fixed an emoji that a link starts inside wrapping one column too wide, which hid it in question previews and turned tables into lists
- Fixed worktree isolation refusing to create or resume worktrees under git 2.56 or later when a stray `.git` file points at a directory that doesn't exist
- Fixed a cloud session's cost and usage restarting from zero after the session resumed in a new process
- Self-hosted runner: Fixed git fetches failing with "bad object refs/heads" in sessions that reuse a checkout stored in git's reftable format
- Windows: Fixed every file write being refused or asked about for projects on exFAT or FAT32 drives, including in sessions started with `--plugin-dir`
- Improved startup time with many plugins enabled: plugin command and agent files now take far fewer file system calls to load, most of all on Windows
- Improved auto mode with the server-side classifier: a conversation too long for the safety check is now compacted, instead of every checked tool call being denied
- Improved the message when a background session reopened from another folder has no LLM gateway: it now says why, instead of "Not logged in"
- Changed `claude -p` and Agent SDK sessions with no permission mode to start in `default` mode on third-party providers, with telemetry off or on a fresh install; `--permission-mode auto` keeps auto
- Changed fork subagents (`subagent_type: "fork"`) to be on by default in `claude -p`, the Agent SDK, the desktop app and VS Code, as they already are in the terminal; `CLAUDE_CODE_FORK_SUBAGENT=0` turns them off, and `claude mcp serve` never offers them
- Changed the desktop app and VS Code to always run the main conversation's subagents in the background, as the terminal does, rather than let Claude choose; a subagent's own Agent calls in `claude -p`, the Agent SDK, the desktop app and VS Code now run in the foreground by default
- Changed the `← for agents` footer hint to hide 10 seconds after a session opens; the count of agents waiting on you still shows
- Changed where the Claude in Chrome instructions sit in the system prompt so that new conversations can read them from the shared prompt cache
- Changed prompt and agent hooks so that at most 12 of one event run at a time; the rest wait their turn
- Changed the message shown when your organization's policy turns off `/feedback`: it now points to GitHub issues instead of an organization admin
- [VSCode] Fixed text after an unclosed code block in a list showing as plain text while a reply streams, then turning into code
- [VSCode] Fixed MCP server sign-in from the panel opening a broken authorization page when the server URL contains a query string
- [VSCode] Fixed the `@browser` banner saying "Browser connected" when no browser with the Claude extension can be reached
- [Cloud sessions] Added a banner on a routine's page that says why its last run didn't start, such as your organization reaching its limit on concurrent cloud sessions
- [Cloud sessions] Fixed "Rewind to here" failing on every message except the newest in cloud sessions; self-hosted runners need Claude Code v2.1.246 or later
- [Cloud sessions] Fixed the pull request status bar in cloud sessions flipping a pull request with merge conflicts back to ready while GitHub rechecked it
- [Cloud sessions] Fixed routine runs showing as Completed after their cloud session stopped unexpectedly, and as Cancelled when archived before they started, instead of failed
- [Cloud sessions] Fixed the diff view in cloud sessions missing changes or failing to load after the session's GitHub repository was renamed or moved
- [Cloud sessions] Fixed a scheduled routine run that failed partway being run again from the start an hour or more later, which could repeat work such as posting the same report twice
- [Cloud sessions] Fixed an open cloud session sometimes not showing messages sent from another device until you reloaded the page or clicked away and back
- [Cloud sessions] Improved the error shown when a cloud session fails to start: it now says "Connection lost" or "Server error" instead of "Something went wrong"
- [Remote Control] Fixed a subagent's pane spinning forever in a Remote Control session after your computer goes offline; it now says Remote Control is disconnected
- [Claude Tag] Fixed "is thinking…" staying up under a mention in a Slack channel or DM after Claude answered it by editing one of its earlier messages
- [Claude Tag] Fixed URLs in code blocks under a numbered or bulleted step of Claude's Slack replies being wrapped in angle brackets, which broke copied commands
- [Claude Tag] Fixed HEIC, SVG, TIFF and BMP images attached in Slack never reaching Claude; they now arrive as files in its working files, like other file types
- [Claude Tag] Fixed new channel managers losing access to Claude in Slack in organizations that restrict Claude Tag by role; the manager role now also grants Claude Tag in Slack
- [Claude Tag] Fixed custom connectors whose MCP servers share one host showing as a single connector in Claude Tag admin settings; each server is now its own connector
- [Claude Tag] Fixed Claude in Slack sometimes answering a direct message with "DMs are temporarily unavailable" and dropping it when a single Slack lookup stalled; it now retries first
- [Claude Tag] Fixed direct messages with Claude on a Slack Enterprise Grid ignoring Slack's workspace dropdown; they now run under the connected workspace you last opened Claude in
- [Claude Tag] Fixed Claude in Slack's notice for a channel's monthly spend limit saying a channel manager can raise it; it now names an organization owner and links the usage page
- [Claude Tag] Fixed links in Claude's Slack replies absorbing the closing bold or italic marks, or full-width punctuation, right after them, which broke the link and the formatting
- [Claude Tag] Improved repository search in Claude Tag admin settings to cover up to 100 connected GitHub accounts and find private repositories past the first 5,000 of a GitHub App install
- [Claude Tag] Improved Add place in Claude Tag admin settings to list a channel you type or paste right away, instead of only after your organization's full channel list has loaded
- [Claude Tag] Improved Add > Domain on a workspace's or channel's page in Claude Tag admin settings to be available once that page loads, not only after every channel has loaded
- [Claude Tag] Changed Claude Tag admin settings to organize Claude's access into four tabs: Bundles, Connectors, Skills and plugins, and Channels
- [Claude Tag] Changed the Roles page in organization settings to group the roles created for Claude Tag channel managers in a collapsed section below your organization's own roles
- [Code Review] Fixed Code Review setup not resuming after you leave to connect GitHub; back in admin settings, it now reopens at the repository picker

## 2.1.301

- Added `CLAUDE_CODE_RETRY_WATCHDOG_MAX_USAGE_LIMIT_WAIT_MS` so unattended retry mode (`CLAUDE_CODE_RETRY_WATCHDOG`) ends a request at a usage limit that resets too far away instead of waiting
- Added OpenTelemetry tracing guidance to the `claude-api` skill, including setting up trace destinations with the `ant` CLI
- Added the `%` motion to vim mode: jump to the matching bracket, alone or with d/c/y
- Added `rows` to a mod's `Input`: a text field of several lines in the terminal, where Enter submits and Shift+Enter or a backslash before Enter starts a new line
- Added `classifier_verdict` and `permission_mode` to OpenTelemetry `tool_decision` events, so auto mode classifier decisions can be told apart from permission rules
- Added `classifier_category` to OpenTelemetry `tool_decision` events, naming the built-in rule a classifier block matched, when `OTEL_LOG_TOOL_DETAILS=1`
- Fixed quitting removing a worktree made by a `WorktreeCreate` hook without asking when it may hold unpushed commits
- Fixed the `fable` (and `best`) model alias erroring on the Anthropic API when the newest Fable model is not available to your organization: Claude Code now retries once on the previous Fable model
- Fixed a misleading "Please run /login" error when a full disk keeps the login from being refreshed; the error now names the disk and says to delete files
- Fixed Grep and Glob reporting no matches when the search program failed unexpectedly before returning any results; they now return an error saying the search failed
- Fixed workflow agents sometimes skipping their step, and the run still reporting success, after reading the harness note that their task text carries no user authority
- Fixed artifact updates being refused where a PreToolUse hook covers Edit or Write; Claude now edits the file and then republishes instead of changing it in the publish call
- Fixed skills and commands with very many or very long argument names stalling for seconds when invoked; only the first 64 names, each up to 64 characters, are now filled in
- Fixed skills, commands and hooks using very large amounts of memory when their arguments fill many placeholders
- Fixed stray characters such as `>0q` covering the folder trust prompt, and `>4m` before the shell prompt at exit, in terminals built on VTE older than 0.53 such as MATE Terminal on RHEL 8
- Fixed stray `GOK` text appearing in the prompt at startup in some versions of iTerm2
- Fixed switching to a model whose name contains `application-inference-profile` running your `awsAuthRefresh` command and delaying model-switch hooks when the provider is not Bedrock
- Fixed sign-in refresh timeouts and unexpected sign-outs after a short command such as `claude auth status` or `claude plugin list` exited in the middle of a token refresh
- Fixed a tool call cut off by a message sent mid-turn during its permission check being reported to the model as rejected by the user
- Fixed a case where switching to a model with a smaller context window could spend usage credits on a summary by the previous model without asking first
- Fixed conversations being compacted over and over, on a model you didn't pick, behind an LLM gateway whose responses name a different model than the one requested
- Fixed vim mode sometimes staying in INSERT after Escape on a slow or busy machine
- Fixed Esc discarding a typed AskUserQuestion answer in vim mode: the free-text field now supports vim NORMAL mode, and Esc cancels only from NORMAL
- Fixed the Read tool reading binary files such as .xlsm, .parquet, .epub and .heic as text
- Fixed a Markdown table with only a header row drawing nothing when too wide for the terminal, including in plans on the plan approval card
- Fixed the /claude-api skill saying CMEK external-key endpoints aren't available on Claude Platform on AWS
- Fixed skills no longer being listed to the model after using `/rewind`
- Fixed the compaction row in a resumed session offering ctrl+o for history that is not loaded; it now says where the earlier messages are saved, and also shows in fullscreen
- Fixed the "new task? /clear to save tokens" hint coming back right after you interrupt a response
- Fixed the permission prompt for a plugin or skill hook's `ask` decision not showing which plugin or skill the hook comes from
- Fixed `/diff` not noticing a conflicted cherry-pick or revert in reftable repositories when one of its git checks timed out or failed
- Fixed workflow scripts asking for permission or being refused when read, edited or re-run after a Bash `cd` in the same session
- Fixed dim text on the dark ANSI theme and 16-color terminals: faint inside filled boxes, not faint under selection and search highlights, and list descriptions dimmed like other secondary text
- Fixed a mod's `$.model.fork` returning `nothing-to-fork` when called before the first response of a new Claude Code process had finished, as in `claude -p` runs and cloud sessions
- Fullscreen mode: Fixed `/compact` and auto-compact briefly freezing the UI while the visible transcript is rebuilt
- Self-hosted runner: Fixed sessions started from Slack being unable to find or attach a repository when managed settings restrict MCP servers; use `deniedMcpServers` to keep those tools off
- Self-hosted runner: Fixed sessions being reported as having a deleted source branch, and not retried, when an unrelated setup or session failure quoted git's missing-ref wording
- Self-hosted runner: Fixed the log promising a retry of a failed or declined session release for a session that is ending; repeated failures now show a count
- Windows: Fixed stopped background PowerShell commands missing the closing `[killed]` line in their output file
- Improved switching to a model with a smaller context window: a conversation too long for the new model is now summarized by the previous model first
- Improved rendering performance while a long-running subagent works: its progress trail now updates incrementally instead of being reprocessed in full on every render
- Improved artifacts: pages Claude writes now paint the band above a sticky header, so scrolled text no longer shows there in the mobile apps
- Improved mods: in VS Code and the desktop and mobile apps, a tree drawn above the question dialog can now hold Markdown and up to 48 rows; the terminal keeps 12 plain rows
- Changed a mod hook's `.catch` handler to run only when the hook throws or times out; events raised beneath the hook's own calls now skip that hook without asking its `.catch`
- Changed a mod's `$.env.set` to resolve with `{}` once the variable is set or unset, or with `{ deny }` saying why when the write is not made
- [VSCode] Added LaTeX math rendering in Claude's responses, including `$$` and multi-line `\[ … \]` blocks and inline `$…$` and `\(…\)` math
- [VSCode] Added a "Get more usage" link to the usage-limit banner for Pro and Max plans in the VS Code and JetBrains panels
- [VSCode] Fixed a conversation that crashes or freezes the panel being reopened on every reload
- [VSCode] Fixed the chat panel slowing down during long thinking: it no longer re-parses the whole thinking text on every update
- [VSCode] Fixed diagnostics showing "[object Object]" instead of the rule code (e.g. MD013) for some language servers
- [VSCode] Fixed the native dictation audio module being loaded, to check microphone permission, where dictation is not offered (non-claude.ai sign-ins, remote windows)

## 2.1.300

- Added `virtualText` to a mod's prompt decorations: text drawn in the prompt box that never enters the draft or the submitted prompt
- Added `cache_creation_5m_tokens` and `cache_creation_1h_tokens` to the OpenTelemetry `api_request` event, splitting cache writes by lifetime
- Added `$.ui.view({ agentId })` for mods: shows an agent's transcript in the main view when you ask, and `$.ui.view({})` goes back
- Added a `dir` prop on a mod's `Text` for right-to-left text: on Windows and in VS Code's terminal its rows read in that direction and sit flush right
- Added `/advisor` on Claude Platform on AWS; no advisor runs until you pick one with `/advisor`, `advisorModel` or `--advisor`, and `CLAUDE_CODE_DISABLE_ADVISOR_TOOL=1` turns it off
- Added OpenTelemetry GenAI semantic-convention attributes to trace spans, such as `gen_ai.provider.name`, `gen_ai.conversation.id`, `gen_ai.tool.name` and `error.type`
- Added support for rewriting a workflow agent's `prompt` and `model` in the `agent.spawn` mod hook, which could only refuse workflow agents before
- Added the `prompt.change` mod hook, raised when the prompt box's text changes without a typed edit: a recalled history entry, a clear, an undo, or a plugin's fill
- Fixed cloud sessions telling Claude that an organization policy blocked a host when the session's own network settings did
- Fixed `/autocompact` warning about high token usage when you choose a smaller auto-compact window
- Fixed SessionEnd hooks sometimes not running when you exit while a background command is still running
- Fixed `claude --help` naming a removed tool in its description of `--restricted`
- Fixed `claude agents` not refreshing any pull request's status when the data for one of them came back incomplete
- Fixed Claude being told a background agent was lost, not resumable, after a cloud session's container was replaced, when the agent had already been resumed once
- Fixed subagents you had typed messages to disappearing from `/tasks` shortly after finishing, leaving no way back to the conversation
- Fixed a completed parent agent dropping off the breadcrumb (its child shown re-rooted at top level) while you were viewing the child
- Fixed the agents view taking a typed word such as "up", "down" or "escape" for that key when input arrived in a burst, which could move the peek mid-reply or clear a draft
- Fixed automatic tool search (`ENABLE_TOOL_SEARCH=auto`) turning off part-way through a conversation, for example while MCP servers reconnect after a resume
- Fixed a login refused by `forceLoginOrgUUID` leaving the refused organization's token stored, or live after `/login`
- Fixed the diff view in Claude Desktop and Remote Control sessions not noticing a conflicted cherry-pick or revert in reftable repositories
- Fixed the Artifact tool's verbose and ctrl+o line reading `Artifact("(unprintable path)")` while a call's input arrives; its row now shows "Waiting…" and "Running…" as Bash's does
- Fixed the first transcript entry written after resuming a session being lost when a crash had cut the transcript's last line short
- Fixed `/branch` dropping messages, and `claude purge` skipping subfolder projects, when they contain a Unicode line or paragraph separator (U+2028, U+2029)
- Fixed plugin `WorktreeCreate` and `WorktreeRemove` hooks not running when Claude Code starts with `--worktree` (not yet with `--tmux`)
- Fixed OpenTelemetry `tool_result` events missing `git_commit_id` after `git commit -q` in repositories using reftable ref storage
- Fixed a prompt that a mod's `prompt.submit` hook rewrote or dropped still being recorded as typed in the OpenTelemetry `user_prompt` event and interaction span, and in session title requests
- Fixed a note meant for Claude about mod hot-reloading appearing in the transcript as if you had typed it
- Fixed agent hooks ignoring their `model`: aliases like `haiku` now resolve, a subagent's model no longer overrides it, and an unavailable model falls back to the caller's instead of allowing the action
- Fixed `--worktree` sessions sometimes starting from the wrong commit when a tag or branch was named like a commit ID, and their starting git status naming a branch other than the new worktree's
- Fixed the branch showing as ".invalid" and `--worktree` failing to reopen a worktree in repositories using git's reftable ref storage
- Fixed Claude naming files in the session scratchpad by a bare filename or relative path instead of their full path
- Fixed `claude remote-control` servers giving up on renewing their connection after a brief sign-in error, such as a locked keychain; they now retry, and warn when you need to run `claude /login`
- Fixed `--worktree` failing in a worktree of a bare repository when origin's default branch can't be fetched; the fallback base is now the current checkout's HEAD, not the main repository's
- Fixed starting Claude Code in a VS Code, Cursor or Devin Desktop integrated terminal launching the editor's command-line tool twice to check for the extension; it now launches it once
- Fixed a mod's `prompt.edit` hook not being raised for a newline entered with the `chat:newline` keybinding (Ctrl+J, or a rebound Enter)
- Fixed a conversation failing on every turn with a 400 error when the API rejected an MCP tool's input schema; Claude Code now sends that tool without parameters for the rest of the conversation
- Fixed resuming a headless or Agent SDK session losing the recent messages a compaction had kept, when the compaction followed a reply cut at the output token limit (compactions from this version on)
- Fixed Claude not being told about an MCP server's tools and instructions until its next tool call, when the server finished connecting after a compaction
- Fixed Remote Control sessions being marked stopped while still running, on a computer serving several sessions at once
- Fixed resuming a headless or Agent SDK session losing its compaction summary or bringing back pre-compaction history, when the compaction followed a retried or unfinished reply in the same turn
- Fixed Claude polling a background command's output file or sleeping while it runs
- Fixed feature flags and staged rollouts staying stale behind a TLS-inspecting proxy whose certificate is trusted only through the OS certificate store
- Fixed `claude daemon stop --any` printing "stopped" while a stuck background service kept running: it now waits, force-kills the service, and says so with exit 1 if it is still there
- Fixed `claude daemon stop` exiting with no output, and leaving sessions listed as running, when telemetry is turned off
- Fixed Write, Edit and NotebookEdit in Cowork cloud sessions reporting success for a path on your own computer, where the file never arrived
- Fixed Claude searching for deferred tools already loaded earlier in the conversation when a session resumes a history that never listed them
- Fixed secondary (dim) text looking the same as normal text under the dark ANSI theme and on 16-color terminals
- Fixed cloud sessions hanging 5 minutes per turn when the organization's policy can't be read; the turn now ends promptly and says why
- Fixed a cloud session sometimes running an already answered message a second time after the session restarted during a long reply
- Self-hosted runner: Fixed the runner and orchestrator freezing (no polls, `/healthz` or `SIGTERM` shutdown) while nobody reads their output; logs keep the latest 256 KiB and count drops (not on Windows)
- Improved WebFetch in Cowork cloud sessions to tell Claude that a page failed moments ago instead of fetching it again
- Improved mod sharing in the built-in `plugin-authoring` skill: Claude scans a mod's files for keys before opening them, and asks before scanning a folder outside the project
- Improved the note Claude 3 models get about an @-mentioned PDF, so they less often answer without reading it
- Improved artifact updates: Claude now applies a small change and republishes the artifact in one call, and makes larger edits and republishes within a single response
- Changed `CLAUDE_CODE_PROVIDER_MANAGED_BY_HOST` sessions to ignore CA-bundle, tool-proxy, git TLS and git config variables like `SSL_CERT_FILE` in settings; under Claude Desktop, only in project settings
- Changed exit to force-kill background commands still running 1.5 seconds after being asked to stop; in fullscreen mode they could previously be left running
- Changed Claude Desktop's Code tab to apply managed settings when `forceLoginGatewayUrl` names an Anthropic-operated gateway that serves the session's hostname; that gateway must be reachable at start
- Changed `claude gateway` to stop at start, naming the key, on a `desktop:` policy key that Claude Desktop cannot use from a gateway, where it earlier started with a warning
- Changed large requests to api.anthropic.com to use gzip compression even when telemetry is disabled; set `CLAUDE_CODE_GZIP_REQUEST_BODIES=0` to turn it off
- Changed the `claude-api` skill to leave Managed Agents sessions in place unless you ask to archive or delete them
- Changed background sessions to resume a carried workflow through the Workflow tool's approval instead of running it from the handoff file
- Changed local session transcripts to also record each API request's system prompt, tools and parameters, so a transcript you choose to share can reproduce a request exactly
- Changed the `/sandbox` mode options to read "Sandbox commands" instead of "Sandbox BashTool"
- Changed `PermissionRequest` hooks in Cowork cloud sessions: a `setMode` update in a hook's allow is now ignored; the rest of the approval still applies
- Changed hooks: `updatedInput` from PreToolUse and PermissionRequest hooks is now validated like Claude's own input: unknown keys are dropped, and input the tool rejects denies the call
- Removed the `--sandbox` and `--no-sandbox` flags from `claude remote-control`, which had no effect; passing either now exits with an error. Set `sandbox.enabled` in settings to sandbox sessions
- [VSCode] Added the `claudeCode.attachSelection` setting to stop text selected in the editor from being added to your messages
- [VSCode] Fixed fast mode staying on after usage credits ran out, which made each request be refused and re-sent; it now turns off until you turn it back on, with an error notice
- [VSCode] Fixed the Thinking toggle switching to Off on models that always think; the toggle is no longer shown for those models
- [VSCode] Fixed "Edit prompt" on a flagged message opening the file or command menu over the restored prompt; Enter now sends it as written
- [VSCode] Fixed Shift+dragging a file onto the prompt on Windows inserting an unreadable `/c:/…` path instead of a mention relative to the working directory
- [VSCode] Fixed changes to VS Code's chat font size settings needing a window reload or being undone by a theme change; diffs and the plan preview now follow them too
- [VSCode] Fixed "Resume session" and tabs restored after a reload opening an empty new conversation instead of one that had moved into a git worktree
- [VSCode] Fixed ↑ then Enter on a recalled slash command running it without its arguments; the command and file menus no longer open over a recalled prompt until you edit it
- [VSCode] Fixed Shift+dragging a file from the Explorer or an editor tab onto the prompt inserting nothing in WSL, SSH and Dev Container windows
- [VSCode] Fixed Ctrl+Alt+F toggling Focus view instead of opening Find in the Explorer, other tree views, or the Debug Console on Windows and Linux
- [VSCode] Fixed the check for sessions open in other windows or terminals creating extra processes on macOS: it now starts `/bin/ps` directly instead of searching PATH for `ps` on every check
- [VSCode] Windows: Fixed a conversation showing "still open somewhere else" after a crash or power loss, when Windows had since restarted and given the old process ID to another program
- [Cloud sessions] Fixed "Allow for this task" missing from Cowork's approval prompts for connector tools where an organization turns off "Always allow" (regression in 2.1.292)
- [Cloud sessions] Fixed most commands in the / menu losing their descriptions in cloud sessions once you sent a second message
- [Remote Control] Fixed the diff view in Remote Control sessions on claude.ai and the desktop app showing deleted and renamed files as modified; requires Claude Code v2.1.296 or later on your machine
- [Claude Tag] Added support for Slack Connect channels: an Owner or Claude Tag admin can let Claude in Slack answer in channels shared with another organization; it's off by default
- [Claude Tag] Added a private Allow once / Deny card in Slack threads for connector actions that need your approval, so Claude asks instead of refusing; others only see that it's waiting on you
- [Claude Tag] Added support for Slack voice clips in Claude in Slack: Claude reads Slack's transcript of a clip when Slack has one
- [Claude Tag] Fixed Claude in Slack not answering another app that tags it in a thread under a message Claude itself posted to the channel
- [Claude Tag] Changed access bundles an admin attached to a Slack channel to keep applying once the channel becomes a Slack Connect channel, with no need to remove and re-attach them
- [Code Review] Fixed Code Review ignoring `@claude review` comments from people with write access whose GitHub organization membership is private; their comments now start a review
- [Code Review] Fixed Code Review's "paused for this repository" comment sending admins to Code Review settings; it now says who can fix it and links the Git providers page

## 2.1.299

- Added `CLAUDE_CODE_DISABLE_FILE_MENTIONS` environment variable: Claude gets the paths of `@` file mentions to read with its file tools, not the files' contents
- Added idle compaction in the terminal: a 200K+ token conversation left idle for about 54 minutes is compacted before its one-hour prompt cache expires, so your next message doesn't reprocess it all
- Added `CLAUDE_CODE_IDLE_COMPACT_MIN_TOKENS` to change idle compaction's 200K-token minimum; `"idleCompaction": false` in settings.json turns it off. Both need v2.1.290 or later
- Added `$.prompt.media` so a `prompt.submit` hook of a mod installed by managed settings can read the bytes of an image or document attached to the prompt
- Added `$.session.identity()` for mods installed by managed settings: how the session is signed in, and its organization and email when managed `forceLoginOrgUUID` lists that organization
- Added `size`, `weight`, `mono` and `tabular` to a mod's `Text` and named spacing steps (`xs` to `xl`) to its `Box`; `bold` is deprecated in favor of `weight`
- Added `--shutdown-drain-sec` to `claude self-hosted-runner orchestrator`: on SIGTERM it stops polling and gives the poll in flight and running spawn hooks up to that many seconds to finish
- Added the skill's frontmatter, source, plugin name and file path to what a mod's `skill.prompt` hook receives
- Added `/effort` and `/fast` in agent view to set what new sessions start with; a bare `/model`, `/effort` or `/fast` there now opens a picker
- Added a "safe mode" line to the agents view peek panel for background sessions started with `--safe-mode`
- Added a one-time note when plan mode won't ask before most edits or commands because bypass permissions is available
- Added `--disallow-tools` and a `disallowed_tools` case field to `claude plugin eval` to keep specific built-in tools, such as Agent, out of eval runs
- Added support for turning off the attribution block in Claude Desktop's Code tab: set `CLAUDE_CODE_ATTRIBUTION_HEADER=0` in the `env` of a Claude apps gateway's `code` policy
- Added a field to the attribution block in Claude Code sessions behind a Claude apps gateway; remove the block with `CLAUDE_CODE_ATTRIBUTION_HEADER=0`
- Added a `queue` door to the `session.append` mod hook, so a mod can make the transcript's queue records differ from the prompt as sent
- Added a note in `/plugin` and `claude plugin validate` naming a mod's hooks that are skipped where an organization manages Claude Code
- Added `/usage` warnings for max effort, workflows, always-on context and large tool results
- Fixed the error for a denied cloud session, which could point to the wrong organization when a key from `apiKeyHelper` was in use
- Fixed sessions on a gateway-specific model name behind a custom `ANTHROPIC_BASE_URL` ending with "Prompt is too long · automatic compaction failed" near 200K tokens instead of sending the request
- Fixed a mod that submits a prompt at the end of every turn keeping a headless run going past `--max-turns`, `--max-budget-usd`, an interrupt, or the end of the host's conversation
- Fixed cloud sessions sometimes showing the model's follow-up text after a tool group's one-line label
- Fixed the Write and Edit tools creating a mod in a session's mods folder without asking in accept-edits mode when the config directory's path has no `.claude` in it
- Fixed installed mods that kept running in an open session after being turned off remotely; they now unload between turns
- Fixed Edit and Retry in Cowork and claude.ai cloud sessions failing on a message stopped while its `UserPromptSubmit` or mod `prompt.submit` hooks were still running (regression in 2.1.296)
- Fixed an agent teammate started without a description keeping part of a credential from its prompt in the task description shown for it
- Fixed the claude.ai view of a Remote Control or cloud session freezing when a large batch of events could not finish uploading over a slow connection
- Fixed a sandboxed shell command being able to write into a `--plugin-dir` folder, whose code Claude Code reloads and runs outside the sandbox
- Fixed memory growth under heavy debug logging (`--debug`, `--debug-file`), and a hang on exit when the debug log is on a disk or network mount that stops accepting writes
- Fixed memory growing without bound when debug output goes to stderr and the parent process stops reading it
- Fixed rm prompts on shell `-c` scripts that don't run `rm`. An rm built at run time in a script Claude Code can't read no longer prompts unless `CLAUDE_CODE_STRICT_INLINE_SHELL_RM_PROMPT=1`
- Fixed double-clicking a word in an expanded transcript row in fullscreen mode collapsing the row instead of selecting the word
- Fixed `claude mcp list`, `claude doctor` and `/status` reporting an empty `.mcp.json` as invalid
- Fixed `/btw` jumping the transcript to the bottom when asked while scrolled up in fullscreen
- Fixed sandboxed commands failing on WSL2 with `bwrap: Can't mkdir /mnt/c/Program Files/ClaudeCode` when the sandbox can write to the Windows drive
- Fixed scheduled wakeups (ScheduleWakeup) not firing while a background task was running in Agent SDK, IDE and `claude remote-control` sessions
- Fixed a mod's `prompt.submit` rewrite being silently dropped, sending the prompt as typed, for some prompts with a pasted image or an image that can't be read
- Fixed a Remote Control prompt being lost when another queued prompt in the same batch failed to deliver
- Fixed a Remote Control prompt that had passed its hooks being dropped from prompt history when Stop interrupted the next queued prompt's hook
- Fixed sign-in, MCP servers and project trust appearing lost on Linux after a sandboxed command left an empty `.config.json` in the config directory
- Fixed `/sandbox` reporting success when its setting could not be saved because the project folder is not writable; it now says nothing changed and why
- Fixed SDK and headless sessions staying in auto mode after the host switched to a model that doesn't support auto mode
- Fixed MCP servers named `constructor` or `prototype` in an MCP config never being connected
- Fixed tools of an MCP server named `constructor` or `toString` asking for permission in auto mode and bypass permissions mode
- Fixed a spurious "synced[0] commands path not found" plugin error at startup when another Claude Code process had just updated a claude.ai-synced plugin
- Fixed the Artifact tool advising a retry when a publish that requests connectors or other access was refused by the server or a proxy (HTTP 403); it now says so and what to tell the user
- Fixed Cowork cloud sessions staying on an old account plugin after a plugin reload that timed out or a restart that reused a recent sync
- Fixed document blocks being dropped from your own message sent while Claude is working
- Fixed Claude in Chrome asking for permission while no browser is connected; it now says the extension is not connected
- Fixed the fullscreen "Update installed" notice being hidden behind the idle "/clear to save tokens" hint; it now shows beside the hint
- Fixed a mod hook, with or without a `.catch`, being run again without end when it waits on another mod's noun that does its work outside the call
- Fixed the Claude apps gateway serving models that a policy's `availableModelsMatch: exact` or `deniedModels` blocks; it now answers 400 and leaves them out of its model lists
- Fixed the server-managed settings request to Anthropic carrying a third-party gateway's API key when a managed settings file sets `ANTHROPIC_BASE_URL`
- Fixed streams through a custom `ANTHROPIC_BASE_URL` being aborted after 180 seconds with no data arriving; they now wait 300 seconds, whether or not feature flags are loaded
- Fixed a mod's `tool.describe` or `prompt.section` answer that changed after `$.ui.invalidate` never reaching Claude; the new answer is now sent on the next turn
- Fixed a settings file being ignored when `enabledMcpjsonServers` or `disabledMcpjsonServers` held a single server name (letters, digits, - or _) as a plain string
- Fixed `claude plugin test` pausing a hook's time budget while a served `$` method it had called kept making `$` calls after answering
- Fixed high memory use after resuming a cloud or Remote Control session that had run many subagents
- Fixed plugin hooks being skipped when they pass a very deeply nested tool input or message on with next()
- Fixed a value a mod's hook passes to `next()`, returns, or sends to a `$` method being refused whole when one of its getters throws a `RangeError`; now only that key is refused
- Fixed `/usage`, the approaching-limit warning (terminal and VS Code) and the status line sometimes showing more than 100% used (anthropics/claude-code#92238)
- Fixed wrapped text mixing CJK or emoji with Latin words losing its last line or leaving a blank row at some terminal widths
- Fixed a cloud session sometimes ignoring the answer to a permission prompt or a question when the answer was given while the session's worker was being replaced
- Fixed bold, italic and other nested text styles running over table borders or being lost on wrapped rows
- Fixed Cowork cloud sessions running the old version of an account plugin changed, removed or disabled from another device until the session restarted
- Fixed deny and ask rules for an MCP server (`mcp__<server>`) not applying when the server's normalized name contains a double underscore
- Fixed long conversations losing newly attached images on every turn after one oversized image was refused by the API
- Fixed the `plugin_loaded` telemetry event reporting `has_hooks` as false for plugins whose hooks are a hooks module, built-in plugins included
- Fixed images attached while Claude is working (VS Code, desktop app, SDK) being sent at full size, which led to repeated image errors in long conversations
- Fixed the image coordinate hint being missing or slightly off for large near-square images on newer models
- Fixed feature flag, startup, fast mode, profile and feedback requests to Anthropic carrying the API key configured for a third-party gateway (`ANTHROPIC_BASE_URL`); Anthropic API keys are still sent
- Fixed a mod's hot reload ignoring a fix saved right after a failed reload; saving a mod file without changing it no longer reloads the mod
- Fixed mods loaded from source files being refused when a hook hands `$` to a function declaration imported from another file of the mod
- Fixed a regression in 2.1.296 where cloud and headless sessions could run an approved tool call twice if a new message arrived as the session resumed after a restart
- Fixed scheduled tasks being announced for the wrong minute: the scheduling tools now report each job's actual next run time
- Fixed mods' hooks being handed values with `__proto__` keys silently removed, which could skip a `tool.check` guard on a tool call another mod made
- Fixed `claude -p` saying nothing when a settings file fails validation: text-output runs now list the file and the invalid entry on stderr
- Fixed long pastes in terminals without bracketed paste losing all text after an invisible control character, such as a mis-decoded curly quote
- Fixed managed settings and organization policy not being fetched when the stored login's plan was changed locally on machines whose MDM or managed-settings file sets `forceLoginOrgUUID`
- Fixed MCP connections over HTTP hanging for 30 seconds and failing when a server never ends the body of its reply to a notification (anthropics/claude-code#99014)
- Fixed MCP servers added to a running headless or SDK session being connected before some policy checks ran; a blocked server is now reported as failed without being contacted
- Fixed `claude mcp list`, `claude mcp get` and subagent MCP servers starting a server that a policy check blocks; it is now reported as blocked without being started
- Fixed `/reload-plugins` not loading a plugin installed from another terminal a moment earlier
- Fixed blank rows appearing under CJK and emoji text squeezed into a one-cell column, as in a very narrow terminal
- Fixed text cut in the middle beside wide characters leaving a cell unused or being cut twice, and an emoji vanishing where a color changed inside it
- Fixed bare mode notices in background sessions telling you to restart without `--bare`, which keeps the mode; they now name `/stop` and `claude --resume`, as safe mode ones do
- Fixed `←` not saying why it stayed put over a queued message while Remote Control is on
- Fixed `$.http.fetch` in mods refusing a `304`, `204` or `205` response that declares a `Content-Length` over the 4 MiB body limit
- Fixed `/config` push notification toggles sending your account the previous setting instead of the one you just chose
- Fixed a cloud session leaving a reply unfinished when its worker was replaced just after the reply hit the output token limit
- Fixed Read failing on PDF page ranges in remote sessions on Linux that run without elevated privileges
- Fixed Enter answering a question or permission prompt that had been held back while you typed an unsent message
- Fixed a file attached to a message in a remote session being left out when its download stalled part way; the download is now tried again
- Fixed queued prompts sent as content blocks over `--input-format stream-json` running together without a line break when merged into one turn
- Fixed self-hosted runner sessions shutting down MCP servers added through an `--exec-path` wrapper's own `--mcp-config` when connectors change mid-session
- Fixed `claude plugin eval` passing runs that the API refused: a run that ends on an API error now scores 0 without grading and makes the suite exit 1
- Fixed permission prompts cutting off or wrapping too early when the reason text contains keycap or joined emoji
- Fixed `forceLoginOrgUUID` and `forceLoginMethod` from MDM or the managed-settings file being hidden or replaced by server-managed settings
- Fixed `--bare` sessions leaving out an MCP server named `constructor` or `prototype` that `--channels` asked for
- Fixed resuming a conversation from before `/clear` reattaching to the Remote Control session of the conversation after it
- Fixed a prompt starting with `/`, sent with the Agent SDK's `verbatimPrompts` option, running as a slash command when `CLAUDE_CODE_RESUME_INTERRUPTED_TURN` re-ran it after a restart
- Fixed background sessions started with `--safe-mode` silently leaving safe mode when the session was woken or restarted
- Fixed scheduled tasks and loops firing again after every turn, or firing early, during the repeated hour when daylight saving time ends
- Fixed the diff view listing a new file whose name begins or ends with a space under the wrong name
- Fixed MCP tool calls in headless and SDK sessions sometimes failing or running twice when a background reconnect closed the connection they were running on
- Fixed `/btw` side questions in non-interactive sessions not being cancelled when the session ends, and running a second time when the same request arrived again mid-run
- Fixed sandboxed commands on macOS being able to read or write a denied path by its real location when the denied path passes through a symlink
- Fixed sandbox `denyRead` and `allowRead` globs with braces, parentheses or backslashes in a folder's name being read differently by Claude Code's settings checks than by the sandbox
- Fixed sandbox glob `allowRead` and `allowWrite` entries not being re-checked when the directory they start from is replaced by a symlink
- Fixed worktree-isolated sessions accepting some awk programs the isolation guard should refuse
- Fixed `claude mcp add <name> -- <command> --background` being started as a background session
- Fixed a prompt or reply of `--bg` or `--background` to a background session being taken for the flag, which could start new sessions over and over instead of delivering it
- Fixed a custom slash command's embedded shell line running twice when a newer message interrupted the command while its prompt was being checked
- Fixed `--worktree` sessions leaving a folder behind in `.git/worktrees` in repositories using git's reftable ref storage
- Fixed `claude self-hosted-runner` sessions using Anthropic-managed git showing tracked files as staged deletions when starting in a reused clone whose remote is still empty
- Fixed Ultracode not being announced to scheduled tasks and other delivered headless turns when `ultracode` is on in settings
- Fixed MCP OAuth sign-in, token refresh and sign-out not sending configured `headers`/`headersHelper` values, which broke servers behind an authenticating proxy
- Fixed the Artifact tool reporting a spurious one-line difference against the live page, and refusing the publish, when a large page with a line break after `<head>` is published again unchanged
- Fixed `$.ui.open` reporting a mod's pane as placed in sessions where no surface draws it, such as Claude Code for VS Code and `claude -p`
- Fixed the `agent.spawn` mod hook not running when a finished subagent or a killed teammate is resumed: the hook's event now carries `resume`, and a mod can refuse it
- Fixed `claude plugin validate` rejecting a mod's `$.state` references when `plugin.json` has no `types` key and the contract is at `./types/index.d.ts`
- Fixed a mod's `dimColor` text looking the same as plain text under the dark ANSI theme and on 16-color terminals
- Fixed plan mode running a write (an MCP tool's, a file's, a shell command's) that a `PreToolUse` hook or a mod's `tool.check` hook allowed
- Fixed background subagents in auto mode sometimes sending their final report twice, once as the result and once as a message
- Fixed `SendMessage` not finding a subagent by name after the CLI restarted and resumed the session (names given before the last compaction still need the agent ID)
- Fixed replies cut off at the output token limit ending the turn silently, with no retry or error, after a request fell back to non-streaming mode
- Fixed Read garbling UTF-16LE files with a byte-order mark, and Write dropping byte-order marks or silently converting Windows-1252, Shift-JIS, GBK or UTF-16BE files to UTF-8 (now refused)
- Fixed cloud sessions sometimes leaving a message unanswered when the worker was replaced right after a compaction
- Fixed cloud sessions and `CLAUDE_CODE_RESUME_INTERRUPTED_TURN` sometimes answering a finished turn again after a restart, when a tool ended the turn and a skill loaded in the same step
- Fixed photos sent over Remote Control being dropped when their copy could not be saved on your computer; Claude now still sees the photo
- Fixed files sent over Remote Control sometimes not arriving in long-running sessions
- Fixed files of 30 to 35 MiB sent over Remote Control or to a cloud session not arriving
- Fixed a user-installed mod's `$.env.set` changing the environment or shell prefix that command hooks from managed settings start with
- Windows: Fixed the process-liveness check leaving orphaned PowerShell processes behind on busy machines until memory ran out
- Windows: Fixed PreToolUse and PermissionRequest hooks that set no shell failing open when Git for Windows isn't installed; a guard that fails now blocks the call
- Windows: Fixed Bash commands failing with "command not found" for a whole session when Git Bash did not report its PATH at startup
- Self-hosted runner: Improved what `setup` and `doctor` say when the runner's machine has no git credentials
- Self-hosted runner: Fixed sessions that wrote output before their first turn being left with no release timer, ignoring `--retire-at` and delaying shutdown
- Improved the error shown when a cloud session is refused because your claude.ai login was rejected or has expired: it now tells you to sign in again with `claude auth login`
- Improved enforcement of managed permission rules, managed hooks and organization MCP tool names against user-installed mods
- Improved memory and disk use when PDFs are @-mentioned: their bytes are no longer kept in the session transcript
- Improved sandboxed Bash on Linux: Esc and Ctrl-C now work while wildcard read rules are being expanded for a command
- Improved the startup warning for an unrecognized model ID: it is now one short line under the welcome banner with a docs link, instead of a long raw message
- Improved the plugin-authoring skill's steps for sharing a mod: Claude asks public or private and checks the files before creating a GitHub repository
- Improved the Skill tool's "Unknown skill" error to suggest a skill's listed name when Claude wrongly adds the `anthropic-skills:` prefix to it
- Improved `/reload-skills` to say it re-sends the full skill list to Claude, which is how to get skills back after compaction
- Improved the error shown when a worktree cannot be created because its base commit does not resolve: it now says how the lookup ended and the likely reasons, such as a repository without a commit
- Improved the error for creating a worktree at a bare-repository layout's root: it now explains the layout instead of an unrelated git error
- Improved artifact watching: a local session can now watch up to 25 published artifacts at once, up from 10
- Improved background agent notifications: they now say when an agent is only waiting on its own background work, got a message too late for its result, or was stopped by a usage limit
- Changed plugin hooks and workflow scripts to refuse values they hand back that nest deeper than 28,000 levels, with an error naming the limit (workflow scripts allowed 100,000)
- Changed actions a plugin hook can block to be refused, not let through, when the hook cannot be handed them or cannot hand back its answer; a tool that already ran has its result withheld
- Changed requests to claude.ai's connector proxy and to Anthropic-hosted MCP servers to no longer follow HTTP redirects; redirects by a connector's own server are unaffected
- Changed MCP requests in cloud and self-hosted runner sessions to no longer follow HTTP redirects from the session's MCP proxy
- Changed skill and command loading: one whose file or folder name has hidden, direction-changing or blank-like characters, `<` or `>` is no longer offered until renamed; such a `name:` is ignored
- Changed `ui.render` trees in `claude plugin test`: each mod's Box or Text root now carries `part: { plugin }` naming the mod, so exact-tree assertions must include it
- Changed WebFetch page reads to pick their effort as web searches do: the caller's level on the caller's own model, otherwise the level settings give the small model
- Changed `claude plugin test` to fail a call to a mod's served `$` method that has not answered within ten seconds, as a session does
- Changed MCP allow rules to reach only the server they name: `mcp__a` no longer allows a server named `a__b` or `a_`; write `mcp__<server>__*` with the server's whole normalized name
- Changed agent `tools:` lists to take only the named MCP server's tools; list a server whose name contains `__` as `mcp__<whole name>__*`
- Changed Claude in Chrome in Cowork cloud sessions outside auto mode: an approved-site action the safety classifier flags now asks you instead of being refused, unless managed settings apply
- Changed cloud session and Remote Control MCP connectors to negotiate MCP protocol version 2026-07-28 by default on installs that fetch no flags; `MCP_PROTOCOL_NEGOTIATION=legacy` opts out
- Changed MCP tool descriptions and server instructions from Anthropic's first-party MCP servers at `api.anthropic.com` to reach Claude in full instead of being cut at 4,096 characters
- Changed auto mode in Cowork cloud sessions: a `PermissionRequest` hook can no longer approve shell commands or subagents; those prompts wait or are denied
- Changed the resume command printed at exit: it names the session by its ID and no longer by its name, so that nothing in a session name can run when the line is pasted
- Changed the resume command printed at exit of a worktree session: it uses `-w` and `-r` if the long flags do not fit the terminal. If neither fits a kept worktree, rows above it say where to run it
- Changed `/btw` side questions in non-interactive sessions to return a timeout error when still unanswered after 11 minutes
- Changed `UserPromptSubmit` hooks to run before a skill or custom slash command expands, so a hook that blocks the prompt now also stops its embedded shell commands
- Changed a skill's own front-matter `UserPromptSubmit` hook to first run on the prompt after the one that invokes the skill
- Changed the `turn.start` mod hook to also hear subagents' and teammates' turns, not only the main loop's; tell them apart by `e.agentId` (absent on the main loop)
- Changed the errors shown when `/ultrareview` can't upload a repository to stop suggesting `git add .`, which could stage or commit untracked files such as `.env`
- Changed the cyber safeguard notice to no longer ask people to apply to the Cyber Verification Program
- [VSCode] Fixed an unsent prompt and its attachments being lost when switching to another session and back
- [VSCode] Fixed unused blank chats keeping a background Claude process running after starting a new conversation
- [VSCode] Fixed the mic button showing an internal error message when you are signed out of claude.ai; it now offers to sign you in
- [VSCode] Improved startup time in workspaces without a Python environment by starting Claude while the Python extension loads
- [VSCode] Improved startup: the model picker and slash command menu now fill in right away in a new window on a folder you've opened before
- [Cloud sessions] Fixed a memory spike that could crash a session when many of its existing output files were re-sent to it at once
- [Cloud sessions] Fixed saving an edited routine silently moving it to a different environment when its own had been deleted or wasn't in the list; the routine now keeps its environment
- [Cloud sessions] Fixed Sessions search in a self-hosted environment's admin details finding nothing when you paste the session ID from a session's link
- [Cloud sessions] Fixed the Sessions and Runners lists in a self-hosted environment's admin details saying the list is empty when a search just has no matches
- [Cloud sessions] Improved the deploy command shown when you create a self-hosted environment or environment key: it shows in full, wraps between arguments, and has a visible copy button
- [Cloud sessions] Changed deleting a self-hosted environment to turn off its routines right away, with the reason shown on each routine, instead of leaving their runs to fail
- [Remote Control] Fixed Remote Control sessions whose computer can't be reached still appearing to send your messages; your text now stays in the box and Send is off until it reconnects
- [Claude Tag] Added the ability for Claude in Slack to delete a canvas it created in a channel when someone asks it to
- [Claude Tag] Fixed Claude in Slack staying silent on untagged posts that a channel's own instructions tell it to answer, such as posts that tag someone else, in channels with guests
- [Claude Tag] Fixed Claude in Slack reporting a reply to another channel's thread as posted when it isn't a member there; it now says the reply wasn't delivered and how to fix that
- [Claude Tag] Fixed Claude in Slack sometimes ending a turn without posting its answer when a self-hosted runner's image has no python3
- [Claude Tag] Changed how Claude in Slack corrects a message it got wrong: it edits the message in place and adds a short "Edited" note instead of striking through the old text
- [Claude Tag] Changed Claude in Slack to join channels with more than 100 members quietly, with no intro message
- [Code Review] Fixed Code Review's monthly spend-limit comment and check-run card sending admins to Claude Code settings; they now link the Usage page, where that limit is set

## 2.1.296

- Added a `code` key to the Claude apps gateway's `managed.policies[]`: the same settings as `cli`, also applied in Claude Desktop's Code tab; beside `desktop`, it turns on Claude Desktop's gateway mode
- Added `autoCompactWindow` to subagent frontmatter and `--agents` definitions, so a subagent can auto-compact earlier than the main conversation's window
- Added `CLAUDE_CODE_WORKFLOW_SUBAGENT_MODEL` to run every workflow agent on one model while other subagents keep theirs
- Added `CLAUDE_CODE_OVERLOADED_RETRY_MAX_DELAY_MS` environment variable to set a longer maximum delay for the backoff when retrying an overloaded (529) request
- Added a note in `/plugin` on a plugin whose hooks are left out because another enabled plugin has the same name
- Added an `allow_large` option to the Read tool so Claude can read a text file past the usual size limits in one call when it needs the whole file and the context has room
- Fixed managed-settings `PreToolUse` hooks that deny a tool call with `"continue": false`, and managed `prompt` hooks that block one, refusing the call but not ending the turn
- Fixed PostToolUse hooks in managed settings not applying `updatedMCPToolOutput` in some sessions
- Fixed headless sessions starting a folder's `.mcp.json` or plugin MCP server that was switched off for that folder, after changing directory or reloading plugins
- Fixed a Claude apps gateway that serves `allowedProviders` with `"gateway"` locking out laptops that name that gateway in user settings
- Fixed a saved Claude apps gateway sign-in being ignored on machines whose managed settings set `forceLoginMethod` to `gateway` with no `forceLoginGatewayUrl` (regression in 2.1.295)
- Fixed `--teleport` opening an empty conversation when the session's history could not be read
- Fixed token counts for Haiku 5.5 and other models that take only adaptive thinking, which failed behind some gateways and were counted with budget thinking elsewhere
- Fixed resumed subagents being told that the user rejected a tool call that a session shutdown had interrupted
- Fixed hook output being altered when it contained text resembling a plugin hint tag
- Fixed secret redaction in shared transcripts and debug logs missing some values that follow a key with no value, including in JSON written inside a shell string
- Fixed a stray `52;c;…` escape sequence printed on screen after copying in older VTE-based terminals such as MATE Terminal
- Fixed toasts and notifications waiting unseen for as long as the `/diff` panel or dialog was open
- Fixed Esc or an interrupt during a `UserPromptSubmit` hook or a mod's `prompt.submit` hook ending headless sessions, clearing the typed prompt, or letting the unchecked prompt through
- Fixed SessionStart hooks of a plugin loaded after a headless session starts being skipped when a different plugin with the same name, or another spelling of it, had already run
- Fixed `claude self-hosted-runner` printing misleading errors when registration is refused: it now names the org admin setting, or says a restarted on-demand runner needs a fresh work order
- Fixed a self-hosted runner session's git fetch, pull and push failing while another session of the same repository starts on a runner with `--capacity` above 1
- Fixed workflow scripts silently truncating results, agent options and other values nested deeper than about 20,000 levels, and deeply nested results writing huge task output files
- Fixed a plugin's served `$` methods running in the main session's working directory instead of the calling agent's, and ignoring the turn their calling hook holds
- Fixed `$.agent.register` succeeding from a mod's hook that was still running after the mod was reloaded or removed; the call is now refused
- Fixed `$.http.fetch` in mods refusing a `HEAD` request when the response declares a `Content-Length` over the 4 MiB body limit
- Fixed `claude plugin marketplace add`, `marketplace update` and `plugin install` failing with an internal error for a marketplace named like `constructor`; `add` now refuses such names clearly
- Fixed a plugin secret named `constructor` or `prototype` being deleted by the next save of that plugin's options
- Fixed cloud sessions skipping auto mode's checks on Claude in Chrome actions that a saved permission allows when their feature flags had not loaded
- Fixed `CLAUDE_CODE_RESUME_INTERRUPTED_TURN` re-running a finished turn after a restart when an MCP tool result had ended that turn
- Fixed Bash permission checks auto-approving some commands that assign the `BASH_ARGV0` shell variable and then use it; these now prompt for approval
- Fixed Edit and NotebookEdit replacing every non-ASCII character in files that are not valid UTF-8 (Windows-1252, Shift-JIS, GBK); such edits are now refused
- Fixed a prompt sent just after `←` being run twice, once unseen in the foreground, when the background service was slow to answer
- Fixed a prompt sent while SessionStart hooks were still running vanishing when `←` moved the session to the background; it is still not sent, but `↑` now brings it back
- Fixed a late-loading plugin's SessionStart hook output reaching the new conversation after `/clear` in headless sessions
- Fixed PowerShell commands not seeing variables that hooks write to CLAUDE_ENV_FILE (when the file holds only plain assignments)
- Fixed Claude calling cloud sessions non-interactive and suggesting `/mcp` or `claude mcp` when an MCP server needs authentication
- Fixed `/code-review` ending on a raw JSON array in cloud sessions, the Agent SDK and IDE integrations; the findings now print as a numbered list
- Fixed auto mode occasionally refusing one update to your own artifact, saying its sharing had changed when it had not
- Fixed skills synced from claude.ai never finishing their install, and being downloaded again at every sync, when several sessions share a config directory
- Fixed a plugin synced from claude.ai being disabled when the marketplace dependency it declares was also synced from claude.ai
- Fixed a startup hang on macOS when plugin paths copied from a Linux machine pointed under /home
- Fixed the Workflow tool refusing script files with CRLF line endings, such as files checked out on Windows
- Fixed OpenTelemetry `tool_result` events missing `git_commit_id` after `git commit -q` or `git -C <dir> commit`
- Fixed `CLAUDE_CODE_TRANSCRIPT_LOCAL_GC` dropping a message from the saved transcript when its text held a Unicode line or paragraph separator (U+2028, U+2029)
- Fixed `claude purge` leaving a prompt in the history file when its text held a Unicode line or paragraph separator (U+2028, U+2029)
- Windows: Fixed PowerShell commands longer than about 1 KB always asking for permission, so allow rules and read-only detection now apply up to 32 KB
- Windows: Fixed stdio MCP servers being force-killed at shutdown; stdin now closes first and the process tree is killed only if the server is still running after 300 ms
- Windows: Fixed `claude plugin install` failing for GitHub `owner/repo` plugin sources on machines with no GitHub SSH key; the clone is now retried over HTTPS
- Windows: Fixed `rm -rf /c/Users/<name>` in Git Bash not asking in bypass permissions mode
- Improved fullscreen mode: the link under the mouse pointer is now underlined to show it can be opened
- Improved transcript toggle (ctrl+o) responsiveness in code-heavy conversations by caching syntax-highlighted code blocks
- Improved Claude Desktop's Code tab behind a Claude apps gateway: when a session can't start, including on a machine not set up for the gateway's `code` settings, the reason shows as a reply
- Improved the errors for a refused cloud session: they now say why your organization's policy couldn't be loaded, and name an API key or auth token that overrides your claude.ai login
- Improved `--debug` output to name unrecognized frontmatter fields in custom agent files, with a hint for likely typos
- Improved auto mode: a tool call that wasn't run because auto mode's check had no usable answer now shows as a dim "Not run" row instead of a red error
- Improved `--debug` output for hooks: command hooks on tool calls, prompts, SessionStart and Stop now log their command, plugin, outcome and duration when they finish, so a slow hook is identifiable
- Improved `CLAUDE_CODE_TRANSCRIPT_LOCAL_GC`: a large transcript file is no longer rewritten when that would free under 10% of it
- Updated `/cost`, the status line, `--max-budget-usd` and the SDK's cost figures to price Sonnet 5.5 cache reads at $0.10 per million tokens (was $0.20)
- Updated the bundled dataviz skill: lighter violet for the seventh series in light mode, softer primary text in dark mode, and compact y-axis labels like 1K
- Changed the default limit on MCP tool descriptions sent up front and on MCP server instructions from 2,048 to 4,096 characters
- Changed `←`: a turn or `!` command started while the session moves to the background is now stopped instead of finishing out of sight
- [VSCode] Fixed `claudeCode.spinnerVerbs` missing from the extension's settings, so settings.json now completes and validates it; a malformed value no longer breaks the chat panel
- [VSCode] Changed Claude in Chrome to ask before browser actions in every session, including one connected with `@browser`, as the terminal does; allowing a site for the session stops repeat asks
- [VSCode] Fixed chat links written as a full Windows path, such as C:\repo\file.ts or file:///C:/repo/file.ts, not opening the file on Windows
- [VSCode] Fixed the working indicator still animating when reduced motion is turned on in your OS, in VS Code, or with the `prefersReducedMotion` setting
- [VSCode] Fixed the prompt cache clock reading warm after the panel caught up on messages late, such as after the display was off or a remote window reconnected
- [Cloud sessions] Added a status filter to the Sessions and Runners lists on a self-hosted environment's Activity tab in admin settings; you can pick several statuses at once
- [Cloud sessions] Fixed every cloud session waiting for a self-hosted runner showing the same queue position; each now shows how many sessions are ahead of it
- [Cloud sessions] Fixed a message you send while Claude is still replying in a cloud session jumping above that reply when it finishes; it now stays below it, including after a reload
- [Claude Tag] Changed Claude in Slack to show the footer with the session link, model and cost only on its newest reply in a thread; the reply before it drops the footer
- [Claude Tag] Fixed links to URLs that contain parentheses breaking in some of Claude's Slack replies and task checklists, which showed stray bracket text and opened the wrong page
- [Claude Tag] Fixed Claude's Slack replies drawing color swatches beside codes that only look like hex colors, such as six-digit pull request numbers
- [Claude Tag] Added creating, editing and deleting workspace and channel memory files on the Activity page's Memory tab for members with the Claude Tag Admin permission
- [Claude Tag] Fixed the plugin confirmation card Claude posts in a Slack channel showing a plugin's ID instead of its name
- [Claude Tag] Fixed Claude in Slack posting a card to remove a plugin the channel's own settings don't include; it now explains where the plugin comes from instead
- [Claude Tag] Fixed Claude in Slack sometimes losing its reply when a session in a self-hosted environment moved to a new runner partway through a task
- [Code Review] Fixed the Code Review check sometimes staying "in progress" on a pull request after the review finished; it now shows the review's result
- [Code Review] Improved Code Review admin settings to say why a setting couldn't be saved, such as a policy restriction, instead of a generic failure message

## 2.1.295

- Added `onFailure: "block"` for command and HTTP hooks: a hook that can't start, times out, or exits with an unexpected code blocks the action instead of letting it through
- Added Program Status Protocol (OSC 7501) support: terminals that implement it can show whether Claude Code is working, waiting on you, or done
- Added quoted text to the `/copy` picker, so a drafted message copies without its `>` markers
- Added a warning to `claude plugin install`, `enable`, `disable` and `marketplace add` when the settings file they write to does not load
- Added a line on stderr, when it is a terminal, that says what a `claude -p` run is waiting for when it stays open after its last turn
- Added support for `timeouts.upstream_ttfb_ms` on the Claude apps gateway's Bedrock, Vertex, Foundry and other cloud upstreams: a value you set now limits how long a stream may take to start there, after which it fails over or gets a 502
- Added a "Backgrounding cancelled" message when you stop the turn while `←` is waiting for the current tool to finish
- Added an optional `models` list to every Claude apps gateway upstream: only the listed models are sent there, on failover too, and one `*` in an entry is a wildcard
- Added support for `forceLoginMethod: "gateway"` and `forceLoginGatewayUrl` in your own user settings on machines with no managed settings, so `/login` opens on that Claude apps gateway
- Added advice to `claude plugin validate` when a plugin's README has no install line: it prints the line to paste and never changes the exit code, even with `--strict`
- Added `upstream_request_id` to the Claude apps gateway's `inference` audit event: the request ID from Amazon Bedrock, the Anthropic API or another upstream, for support cases
- Added `$.ui.notify` for mods: raises a native notification through your own notification setting and says which channel sent it
- Added children to a mod's `Button`: strings and `Text`, so a row of a list is one pressable with a chip or a dim detail inside
- Added `CLAUDE_CODE_RETRY_WATCHDOG_MAX_WAIT_MS` to limit how long unattended retry mode (`CLAUDE_CODE_RETRY_WATCHDOG`) waits out 429 and 529 errors
- Added a `request-id` header to the Claude apps gateway's successful inference responses, so `request_id` in Claude Code telemetry matches the gateway's audit log
- Fixed every request failing on a `[1m]` model when a gateway, Bedrock, Vertex or Foundry refuses the context-1m beta; Claude Code now resends without it
- Fixed `claude -p` text output dropping earlier responses when background work started another turn; each turn's response now prints when the turn ends
- Fixed remote MCP servers in headless and SDK sessions staying disconnected after an outage longer than 15 seconds, or reconnecting in a tight loop to a server that drops each connection right after it connects; repeated drops now back off, up to 30s
- Fixed remote MCP connections being dropped when a server's error reply happened to contain a network error name
- Fixed MCP servers that repeat a pagination cursor being asked for the same page up to 20 times at every connect
- Fixed CSS, JavaScript and XML files returned by MCP tools being saved as .bin, which the Read tool refuses; font and icon files now get their own extension too
- Fixed Bash tool calls failing when the model passes `command_description` instead of `description`
- Fixed Claude in Chrome not applying a site deny rule written with port 80 (`host:80`) to plain `http://` pages on that host
- Fixed `/plugin`'s Errors tab removing a marketplace that failed to load, and uninstalling its plugins, on Enter without asking first
- Fixed `claude plugin marketplace add` reporting success for a marketplace whose name no plugin can be installed under; such an add is now refused
- Fixed `CLAUDE_AUTO_BACKGROUND_TASKS` moving a subagent to the background while an edit or shell command waited behind it, which started that call before the subagent finished
- Fixed PushNotification saying a push was not sent in `claude remote-control` sessions right after a phone message, without the `/config` toggle, or when started from inside Claude Code
- Fixed files sent from remote sessions being refused as "could not be vouched for" when more than 256 were sent at once
- Fixed a rare failure to load managed settings at startup right after a login refresh
- Fixed `/tui` exiting without a message, or with a raw system error, when Claude Code could not be started again
- Fixed a link address shown as text being hidden by a colour or conceal style a reply left on, including where it wraps in a table or a question preview
- Fixed Fable models listed in `availableModels` not appearing in the `/model` picker for sessions signed in to a Claude apps gateway; such a model now shows its built-in row in place of a `modelPicker` row added for the same model
- Fixed the Claude apps gateway's admin spend view showing a developer's old groups and group cap after their session stopped carrying groups
- Fixed `CLAUDE_CODE_DISABLE_NONESSENTIAL_TRAFFIC` hiding the Claude apps gateway spend limit in `/usage` and the status line. The spend limit request goes to the gateway the session is signed in to
- Fixed subagents in their own linked worktree being shown the parent session's git branch, status and recent commits
- Fixed Claude stopping at the end of the current tool when text typed in the prompt cancelled backgrounding with `←`; Claude now keeps working in the foreground
- Fixed `--tools` and `--restricted` not applying to built-in tools that register after launch, and deprecated tool names reaching tools outside the caller's tool set
- Fixed an interrupt not ending the turn until a timeout while Claude waited for an MCP server's resource list
- Fixed a mod's hook being handed a deeply nested tool input cut short with no error, so a guard could pass content it never saw
- Fixed Esc not stopping a self-paced `/loop` that was moved to the background with `←`; cancelling a pending wakeup now shows a notice
- Fixed commands and hooks in background sessions inheriting `FORCE_COLOR=3`, which put color escape codes into the output Claude reads
- Fixed `claude agents` starting a new background service as it exited when both were stopped with a session open (for example at a reboot), which could delay shutdown and restart an interrupted session
- Fixed a custom agent named `worker` being shown as "Agent" in auto-mode denial notices and in the activity lists of task detail views
- Fixed Bash permission checks for for-loops over glob patterns, improving permission-check accuracy
- Fixed forked skills invoked from Workflow subagents delivering their results to the main conversation instead of the invoking agent
- Fixed in-process agent teammates failing their first SendMessage call until they loaded the tool through tool search
- Fixed Claude being told on resume that an unfinished background workflow may have been stopped by `TaskStop`, which can never be the cause
- Fixed Claude not being told when you stop a long-running MCP tool call from the tasks panel or a connected client
- Fixed a background session's `/loop` stopping without notice when its next wakeup came due while the session's process was down; the session now says so and Claude is told
- Fixed raw terminal hyperlink bytes in a reply or a teammate's message being drawn as a clickable link with a hidden address
- Fixed plugin marketplaces whose repository has large git submodules failing to add or refresh: only the submodules that hold plugin files are now fetched
- Fixed the `/advisor` dialog showing a checkmark on a saved advisor model that is no longer available; it now opens on "No advisor"
- Fixed the notification for an MCP tool call that moved to the background showing a shortened task id
- Fixed vim mode's `~` moving the cursor past the last character of a line, so `x` after it did nothing, and `3~` running on into the next line
- Fixed the cursor landing one character too far after pasting accented text copied from macOS (such as a file name) into the middle of the prompt
- Fixed the terminal freezing, with ctrl+c ignored, when a response ran to tens of thousands of lines
- Fixed calls a mod makes while it reloads during a plugin hooks worker restart getting past another mod's guard hook that has a `.catch`; such calls are now refused
- Fixed plugins whose hooks module nests code thousands of levels deep failing to load or validate with a bare stack-overflow message
- Fixed `claude plugin test` passing a `session.append` hook that removes tool call, tool result or thinking blocks that a real session keeps
- Fixed Claude not being told it can resume background subagents with SendMessage after a session was killed and resumed a second time
- Fixed a file being treated as already read after a Bash command such as `cat` ran without printing it
- Fixed plugin options named `constructor` or `prototype` always reading as their default and never reloading the plugin when edited
- Fixed a mod's hot reload missing a save made while `/reload-plugins` or session start was reading the mod's files
- Fixed the mod hot-reloading question being asked again every turn for the whole session when it is approved without picking an answer
- Fixed `/model`, `/fast` and `/output-style` saving their setting without asking a plugin's `config.set` hook
- Fixed bold text being drawn faint in piped output when it directly follows dim text
- Fixed replies whose quotes nest deeper every few lines freezing the terminal for seconds and using gigabytes of memory
- Fixed a mod's hot reload missing a save made within a few milliseconds of its last reload, which left the mod on its old version until the next save
- Fixed `claude mcp serve` background Bash results not naming the output file, and its tool description promising a notification that never arrives
- Fixed an async SessionStart hook's unchanged context being added to the conversation again on every resume
- Fixed variables a SessionStart hook writes to `CLAUDE_ENV_FILE` not reaching the Bash tool after an in-app `/resume` or `/branch`
- Fixed a skill's `allowed-tools` and `effort` being dropped when the Skill tool finished before the response stream ended, which denied the skill's Bash commands in `-p` runs
- Fixed a tampered cache of server-managed settings making a person's own plugin count as organization-managed on machines whose managed settings list or enable plugins
- Fixed Claude 3 Opus and Claude 3.x Sonnet sessions being offered tool search, which those models reject, where feature flags are unavailable
- Fixed generated type files being written into a `--plugin-dir` plugin's folder in `-p` and SDK sessions; they are now written only where a mod is being developed
- Fixed text with tabs or bidirectional control characters losing its end at the edge of the screen or drawing over nearby rows
- Fixed `/model` saying a Max effort pick was saved as your default for new sessions; Max applies to the current session only
- Fixed an async hook's JSON output being ignored when it is printed over several lines
- Fixed the Read tool rejecting calls with an empty `pages` parameter instead of treating it as omitted
- Fixed project-scope plugins not loading in VS Code on Windows due to drive-letter casing (anthropics/claude-code#74612)
- Fixed `plugin install` and `uninstall` at project or local scope on Windows missing the install record, or adding a second one, when only the drive letter's case differs
- Fixed a queued message being lost when pulled back into the prompt with `↑` or `Esc` just after `←`: prompt history now keeps it
- Fixed mod hot-reloading turning off for the whole session when an SDK host closed its enable question before anyone answered; the question is now asked up to three times
- Fixed a prompt that a mod's `prompt.submit` hook rewrote or dropped still being saved as typed to prompt history and to the transcript's queued-prompt records
- Fixed non-interactive sessions telling you about MCP servers that need authentication when your request doesn't use them
- Fixed the `claude_code.auth` OpenTelemetry login event not being emitted on Claude apps gateway sign-in. The event is exported when OpenTelemetry is configured on the machine or the session is already signed in to the gateway
- Fixed a plugin that adds very large interfaces getting another plugin unloaded when the plugin hooks worker stalls
- Fixed Edit treating a file as fully read when its contents changed without its modification time advancing
- Fixed short command output with Windows line endings (CRLF) being drawn on a single line
- Fixed a stopped scheduled task coming back on resume after a rewind, and a scheduled task being lost on resume after Esc or a rewind following a compaction
- Fixed the terminal freezing for seconds or minutes while syntax highlighting code with very long lines, long runs of blank lines, or unclosed strings and heredocs
- Fixed temporary files left under `~/.claude/seed-admin` by an interrupted `/ultrareview` upload never being removed by the retention cleanup
- Fixed Desktop and SDK sessions refusing to switch back to auto mode until restart after `disableAutoMode` was removed from settings
- Fixed claude.ai-synced plugin hooks failing with "Plugin directory does not exist" in long-running sessions after another session synced a plugin update
- Fixed the prompt sent after a `/rewind` being lost, and the removed turns coming back, when the session was moved to the background or resumed after being killed
- Fixed cloud sessions hanging when a mod's `session.receive` hook asked for permission before passing a message on
- Fixed macOS background sessions that restart together after an update sometimes running outside the stable app wrapper, so folder-access prompts could reappear
- Fixed an MCP sign-in or reconnect that finishes late in headless and SDK sessions relisting a server set with `setMcpServers()` as your own
- Fixed changing the auto-update channel in `/config` saving before a plugin's `config.set` hook was asked
- macOS: Fixed a file count at session start that could reach other apps' data and raise the "access data from other apps" prompt when a session starts in the home folder or above it
- Improved token counts behind a Claude apps gateway on Amazon Bedrock, which `/context` and large file reads use: the gateway now gets them from AWS's CountTokens API instead of a one-token model request. Grant `bedrock:CountTokens` to use it
- Improved the Claude apps gateway to log a warning every 30 seconds while its PostgreSQL database is read-only, saying what fails and how to recover
- Improved the status shown in Remote Control, claude.ai and the desktop app for a session waiting on a permission prompt to name an MCP tool by its server and readable name instead of its `mcp__server__tool` identifier
- Improved background requests behind a Claude apps gateway to use Haiku 4.5 instead of the session's model, falling back to the session's model where the gateway does not serve Haiku 4.5
- Improved how the Claude apps gateway handles models not listed under `models:` in Amazon Bedrock regions outside AWS's US geography. AWS always refused those requests; the gateway now tries the model in your own region, and a refusal names the model to add
- Improved headless `rate_limit_event` usage-limit warnings to say whether the account has extra usage turned on
- Improved the built-in `plugin-authoring` skill: it no longer tells a session with no terminal to run terminal commands, and explains sharing a mod only when asked
- Improved Grep input handling: a search sent with grep's `-l`, `-c` or `-r` flag now runs instead of failing the call
- Improved `claude plugin validate` and plugin loading: when a hooks module is refused over a rebound top-level `var`, the error now names the line that rebinds it, the cause, and a fix
- Improved the Workflow tool's `scriptPath` refusal: it now says to pass the script inline via `script`, the route that works in sessions without a Read tool
- Improved what Claude is told when a large file it sends fails to upload with no reason given, so it reports the failure instead of shrinking the file
- Changed MCP tool descriptions the model loads through tool search to be cut at 16,384 characters instead of 2,048
- Changed subagents to preload at most 32 skills from the `skills` field, each once; a subagent with the Skill tool can still invoke the rest
- Changed Ctrl+C at the idle prompt of an attached background session to leave a pending `/loop` wakeup alone, so pressing it twice detaches and the loop keeps running; press Esc to stop it
- Changed `claude agents` stopped with its background service (macOS, or Linux without the service installed): running sessions now stop in about a minute unless it is run again, and a notice says so
- Changed claude.ai connectors to negotiate MCP protocol version 2026-07-28 by default on installs that fetch no flags; `MCP_PROTOCOL_NEGOTIATION=legacy` opts out
- Changed Artifact pages with no background of their own to show on white instead of off-white
- Changed what Claude and you read when a mod denies a tool call after the tool ran: it now says the tool ran and a plugin withheld its result
- Changed tab stops to count from where a text starts instead of from the screen's left edge: an answer indented by 2 has its first stop 8 cells in, where it was 6
- Changed the Artifact tool's permission prompts with telemetry disabled to the same five questions other installs get, instead of asking before each read of someone else's artifact and each data edit
- Changed scheduled and Run now routine runs in installs with telemetry disabled to publish new private artifacts, and update your own, without asking, as in other installs
- Changed toasts from your organization's mods to show ahead of other mods' toasts instead of waiting behind them
- Changed the Claude apps gateway to start with a warning and serve a `desktop` policy key its bundled Claude Desktop schema doesn't know, so new Desktop settings need no gateway upgrade
- Changed WebSocket (`ws`) MCP servers: a message over 16 MiB is no longer parsed and closes the connection, the limit the other transports already have
- [VSCode] Added a chat row for files Claude sends you: click a file's name to open it in the editor; Claude's caption shows underneath, and the row stays visible in Focus view
- [VSCode] Fixed "Fork conversation from here" and Rewind's conversation restore failing with "Message not found in session" after a background agent's activity or one of the panel's own status lines
- [VSCode] Fixed Ctrl+Shift+Tab, Cmd+Shift+Tab and Alt+Shift+Tab in the chat input also switching the permission mode, and Ctrl+Tab accepting the suggested prompt
- [VSCode] Fixed keyboard focus bouncing between two Claude views visible at once, which could send typed text to the wrong conversation
- Self-hosted runner: Changed the runner to stop passing `CCR_AUTO_MODE_ALLOW`, `CCR_AUTO_MODE_ENVIRONMENT` and `CCR_AUTO_MODE_SOFT_DENY` into a session's environment
- Self-hosted runner: Fixed git fetches being cut off while the git server was still reporting progress on a large repository; `CLAUDE_RUNNER_FETCH_SERVER_PROGRESS_CAP_MS` tunes or turns off the wait
- [Cloud sessions] Fixed a message sent right after unarchiving a cloud session sometimes getting no reply because no container could start for it
- [Cloud sessions] Fixed some older routines starting their runs without ever giving Claude their saved prompt; those routines now run their prompt again
- [Cloud sessions] Improved how quickly a cloud session catches up after its connection drops: activity you missed now appears all at once instead of row by row
- [Cloud sessions] Improved the setup script box in the cloud environment form: it starts taller, grows with your script, and can be resized by dragging
- [Claude Tag] Changed the settings confirmation cards Claude posts in a Slack channel to stay open for 30 minutes instead of 10
- [Claude Tag] Changed Claude's notice that a channel shared across Enterprise Grid workspaces uses organization defaults to post only when someone mentions Claude, at most once a month
- [Claude Tag] Fixed channel links and @-mentions in a forked thread's "Continued from" card showing as raw Slack codes
- [Claude Tag] Fixed Slack's Working status spinning on under a thread after `@Claude !restart` had already confirmed the restart
- [Claude Tag] Fixed another app's or bot's @Claude going unanswered in a busy channel where Claude had stopped reading untagged messages
- [Claude Tag] Added a confirmation in Claude Tag admin settings before adding a channel manager moves that member to Custom roles, which can remove their other access
- [Code Review] Fixed Code Review re-reviews saying no issues were found while earlier findings were still open; the comment now says how many remain open
- [Code Review] Fixed Code Review still skipping a large CLAUDE.md's rules when the pull request edits that file
- Fixed web searches and `agent` hook evaluations taking much longer at `xhigh` and `max` effort

## 2.1.294

- Fixed `prompt` and `agent` hooks written as instructions (such as "Block commands that...") allowing what they should block
- Improved how `prompt` hooks on Stop and SubagentStop written as instructions (such as "Carry on if the build is broken") are judged, so Claude is less likely to stop early

## 2.1.293

- Added Claude Haiku 5.5 (`claude-haiku-5-5`), now the default Haiku model on the Anthropic API — 1M context, $0.10/$0.50 per Mtok ($0.50/$2.50 for prompts over 100K)
- Added `agentType` to the `subagentStatusLine` payload, so scripts can tell custom subagent types apart
- Added `isDeferred` to `$.tool.register` for mods: `false` lists the tool's schema in the prompt from the start instead of behind tool search
- Fixed Claude sometimes treating its own last actions before a context compaction as done after it, and retracting or redoing finished work
- Fixed a memory leak where an HTTP MCP connection kept every request it had sent until it closed
- Fixed a message sent while Claude was working being lost when `←` moved the session to the background; if a queued message can't move, `←` now stays put and says so
- Fixed `/model` effort ←/→ wrapping past the highest or lowest level, which could accidentally save Low as a model's default effort
- Fixed `/tui` disconnecting Claude in Chrome in a session started with `--chrome`, and ignoring `--no-chrome`
- Fixed Claude being told to continue or message subagents with `SendMessage` in sessions, including resumed ones, where a host, a permission rule or a `--tools` list removed that tool
- Fixed subagents and `--agent` sessions being told a built-in tool was disabled for the whole session when only their own tool list left it out
- Fixed a claude.ai-synced skill's edited description sometimes not reaching the model until a new conversation or `/clear`
- Fixed `claude logs`, `stop`, `kill`, `rm` and `claude daemon status`, `stop`, `uninstall` sometimes signing you out when your login had expired or was about to
- Fixed the footer's agents count disappearing after a momentary failure to read the sessions folder (for example, too many open files)
- Fixed a custom agent named `worker` being shown as "Agent" when it starts, and the agent detail dialog's title losing the agent type once the agent finishes
- Fixed the Artifact tool's transcript row briefly reading `Artifact("(unprintable path)")` while a publish call was still streaming in
- Fixed the `/ultrareview` upload on Linux wrongly refusing some repositories, such as one inside another checkout, over a settings file that "could not be parsed" while a sandboxed command was running
- Fixed the `/ultrareview` upload's refusal over split-index files advising a git command that could leave git unable to read its index
- Fixed replies in very long Remote Control and cloud sessions that could still appear a block at a time instead of streaming in
- Fixed Remote Control uploading a session's starting history again after every credential recovery
- Fixed PushNotification reporting "Remote Control inactive" in sessions started with `claude remote-control`
- Fixed a mod's hooks on `classic.*` events being skipped while the plugin hooks worker restarts, which left settings hooks to answer without them
- Fixed `claude plugin test` failing for mods that call `$.session.append`; tests can read the appended rows back with the new `mock.session`
- Fixed `claude plugin eval` refusing every Bash-granting run on Macs with Docker Desktop (links under `~/.docker/bin`); the refusal now names which part of a credential store held the link
- Fixed the Claude apps gateway refusing to start when a `desktop` policy sets Claude Desktop's built-in browser keys, such as `builtinBrowserEnabled`
- Fixed `claude agents` offering bypass permissions that background sessions then ignored when consent was saved only in `.claude/settings.local.json` or a `--settings` file; it now asks for consent first, and a session that ignores bypass shows a short notice that stays
- Fixed `←` backgrounding a session after 10 seconds while the prompt held unsent text (it now cancels the move) or a question was waiting for your answer
- Fixed Esc, or No without feedback, on a permission prompt not stopping the turn when `←` had just been pressed to move the session to the background
- Fixed the agents view briefly replacing the session list with placeholder rows when the sessions folder could not be read (for example, too many open files)
- Fixed path-scoped rules and nested CLAUDE.md files not loading when Claude views a file with a single-file cat, head, tail, sed -n or grep command in the Bash tool instead of the Read tool
- Fixed pasted text that begins and ends with the same words sometimes being sent to Claude as if it had been typed
- Fixed a skill name in pasted text being treated as typed when an accent typed or pasted right after the paste merged into its last letter
- Fixed `/feedback` returning to the drafts list after Ctrl+O or Ctrl+Z while a report was sending, leaving the send impossible to cancel
- Fixed `claude purge` stopping silently (exit 0, or a hang in a terminal) when a file or folder could not be deleted; it now deletes the rest, lists what it could not delete, and exits 1
- Fixed keybindings.json checks: a lone " " (space key) is no longer reported as an error, and keys like "ctrl+ k" now get a warning
- Fixed vim mode `>>` and `<<` on a line of only spaces leaving the cursor past the end of the line, where a following `x` deleted nothing
- Fixed vim mode: after deleting whole lines in Visual mode (`V` then `d`) the cursor lands on the first non-blank, and `.` after it acts on the cursor's line
- Windows: Fixed stopping a status line, hook, or shell command sometimes terminating an unrelated process that had been given the same process ID
- Reverted the auto mode denial message change from 2.1.281 that told Claude a denial covers the outcome, not only the exact command
- Reverted the 2.1.290 fix for cloud sessions staying asleep after a container restart lost a pending `/loop` wakeup or scheduled task; Claude is no longer told, and the session stays asleep
- Improved startup for Team and Enterprise organizations: policy and managed settings are fetched earlier, and a stalled request is retried after 3 seconds
- Improved Claude in Chrome: fewer page actions are refused when the browser is slow to report its tabs
- Improved the Claude in Chrome message in cloud sessions when the browser can't be reached: if you belong to more than one organization, it now says the extension must be signed in to the same one, and how to change that
- Improved the Bash edit diff note to say the listed files changed while the command ran, which can include writes by other processes
- Improved artifacts: Claude pins libraries to exact versions two weeks old or older
- Changed claude.ai skill syncing to check for changes about every 40 minutes, instead of every 10, while no session is in use
- Changed the order of agent lists and of MCP servers announced to the model: names with non-ASCII characters now sort after ASCII names
- Changed OpenTelemetry `claude_code.at_mention` logging to emit at most 100 agent and 100 MCP-resource events each time a prompt is read
- Self-hosted runner: Changed the orchestrator to sleep 4 to 6 seconds between polls instead of a constant 5, so several replicas for one environment stop polling at the same moment
- [Claude Tag] Fixed Claude in Slack saying a workspace isn't set up in Enterprise Grid channels shared across workspaces when Slack labels a message with a workspace that isn't connected
- [Claude Tag] Fixed Claude in Slack stopping mid-task in a channel when an admin changed the channel's connectors, plugins, skills or rules; the change now applies once Claude finishes
- [Claude Tag] Fixed asking Claude in Slack to run a thread's routine now with extra notes starting a separate run that couldn't post back; the run now continues in that thread
- [Claude Tag] Fixed an access bundle's Add a connector dialog in Claude Tag admin settings showing every Google connector as connected after one Google sign-in
- [Claude Tag] Improved Claude Tag admin settings to list an Enterprise Grid that isn't connected yet, with a Connect button
- [Claude Tag] Changed Claude in Slack to join announcement channels, where only admins can post, without posting its intro
- [Claude Tag] Changed the limit on channel rules in Claude Tag admin settings from 20 to 50 for each workspace and for the organization-wide Slack page
- [Code Review] Improved Code Review's Add a repository dialog to list each repository that couldn't be added and why, such as missing GitHub write access

## 2.1.292

- Added `--marketplace <source>` to `claude plugin install`: adds the marketplace if needed, under the same policy checks as `claude plugin marketplace add`, then installs the plugin from it
- Added an `effort` parameter to the Agent tool, so Claude runs a sub-agent at the effort level you ask for
- Added `CLAUDE_CODE_OVERLOADED_RETRY_BASE_DELAY_MS` environment variable to set a longer base delay for the backoff when retrying an overloaded (529) request
- Added `prompt.autocomplete`, an event a mod hooks to add its own rows to the prompt box's autocomplete list
- Added prompt caching to `$.model.complete` for mods: `prompt` and `system` take blocks of text, and `cache: true` on a block caches the request up to it
- Added workflow agents to the `agent.spawn` mod hook, with their run and index, so a mod can refuse them
- Fixed subagent definitions with `permissionMode: auto` entering auto mode when auto mode is unavailable (disabled by settings, circuit breaker, or a model that doesn't support it)
- Fixed sandboxed commands being able to read the staged file copies of `/ultrareview` uploads under `~/.claude/seed-admin`
- Fixed a managed sandbox read-deny path (and user ones beside it) that appears or re-points mid-session not dropping project grants inside it or ending credential injection from files it covers
- Fixed a notebook or PDF read on macOS and Windows being able to return a file outside what was approved, through a link swapped in mid-read
- Fixed a tampered on-disk cache of server-managed settings being able to switch off or unseat the built-in policy plugin while the settings fetch failed
- Fixed `rm -rf` on the 8.3 short name or another alternate Windows spelling of the home folder or a drive not being treated as removing it
- Security: Fixed PreToolUse hook approvals and auto mode bypassing the permission prompt for file reads from network (UNC) paths
- Fixed a skill's or slash command's `allowed-tools` rule coming back in a later turn when you leave auto mode or plan mode partway through that turn
- Fixed `NO_PROXY` being ignored for Claude Code's own API requests (sign-in, policy, feedback, artifacts) when `HTTPS_PROXY` is set
- Fixed an MCP tool with a name longer than 128 characters making every request fail; that tool is now left out and an MCP error names it
- Fixed `claude plugin` commands such as `marketplace add` and `install` running before an organization's managed settings had loaded on a first run
- Fixed one-shot `claude -p` and Agent SDK runs stopping a background command 5 seconds after the final result, and one-shot `claude -p` runs dropping a scheduled wakeup; both are now waited for
- Fixed plan mode not being restored when resuming a session from the `claude --resume` session picker or with `/resume`
- Fixed saved scheduled tasks created after `/resume`, `/branch` or `/clear` never firing, and saved tasks ignoring later creates and deletes after two writes to the tasks file milliseconds apart
- Fixed a background session's `/loop` silently stopping when the session's process restarted (for example after a crash), because its pending wakeup was lost
- Fixed Grep and Glob reporting no matches when the file or folder they were given could not be read; Claude now retries once or tells you
- Fixed the Read tool returning only the first entry, with no error, when a PDF's `pages` was a list such as "6,9,15"; it now returns an error saying to read each page or range separately
- Fixed @-mentioned text files over 256KB being left out silently: Claude is now told the file's size and to read it in portions
- Fixed the usage limit alert repeating once per background agent when agents failed on a limit that had already stopped the main conversation
- Fixed Remote Control viewers seeing an empty subagent pane for background subagents in sessions hosted by the desktop app or an IDE
- Fixed cross-session delivery notices showing two sessions with similar names as one recipient, and the expiry notice blaming the desktop app when a terminal session let the message lapse
- Fixed Send now in the desktop app ending the subagent a turn was waiting on when another message was already queued
- Fixed `/bug`, `/share` and `/feedback <text>` starting over after Ctrl+O or Ctrl+Z while a report was being sent, and closing as cancelled after it had been sent
- Fixed `/remote-env` replacing your saved default environment when you pressed Enter right away: the list now opens on your default, and no row has a check mark when no default is in effect
- Fixed some pasted text reaching Claude as typed text when several pastes overlapped in one prompt
- Fixed vim mode leaving the cursor past the end of a line, j/k losing their column on shorter lines, and `f`/`t`/`F`/`T`/`;`/`,` jumping to, or deleting up to, a match on another line of the prompt
- Fixed `/add-dir` path box letting Shift+Enter or a paste add a line break, and treating fast-typed "tab", "up" or "down" as those keys
- Fixed fast typing, input-method text and decomposed accents being dropped while a prompt footer row was selected, and `!` leaving the row selected
- Fixed fullscreen mode sending a full-screen clear on every window resize and Ctrl+L when iTerm2 is detected, which may be what filled iTerm2's scrollback with stale pages
- Fixed a spurious "could not be examined" note for @-words that name no file when a Read deny rule is set and the working directory is under a symlink
- Fixed "instruction file not loaded" lines going stale or missing after `/cd` or a permission change, and added a transcript line when a nested one isn't loaded
- Fixed a compaction summary that repeated `/name` letting Claude invoke a skill that is reserved for the user
- Fixed Write, Edit, NotebookEdit and LSP rows, and single Read, Grep and Glob rows, hiding why a mod denied the call: the row now shows the reason
- Fixed a cloud session showing a turn that never ended when its worker was stopped just as the turn finished
- Fixed cloud sessions with a large transcript sometimes asking for a permission again after it was approved
- Fixed scheduled tasks and other queued notifications being lost in cloud sessions when a message was retried or edited while Claude was reading them
- Fixed cloud sessions forgetting the thinking setting chosen in the client when the session's container restarted
- Fixed Cowork cloud sessions saying a proxy blocked artifacts when Anthropic couldn't confirm the organization's settings
- Fixed plugins whose hooks module makes many `$.state` calls through one const taking minutes to load or validate
- Fixed `claude plugin validate` listing a matcher or state value for a hooks module that the engine reads from elsewhere
- Fixed `claude plugin validate` listing a `$.state` value read through a top-level `var` that was declared again or reassigned; such a module is now refused
- Fixed a plugin's served `$` method restarting the hook origin, which could run a guard hook with a `.catch` above it again without end
- Fixed plugin interface calls made while the plugin hooks worker restarts running without the hooks other plugins put on them
- Fixed a mod's `config.set`, `state.set`, `env.set` or `agent.spawn` hook that denies after calling `next(e)` being answered as a refusal: the hook is now reported as failed, by name
- Fixed `/theme`, the `/config` Theme menu and the first-run theme step saving a theme before a plugin's `config.set` hook was asked
- Fixed a plugin's `tool.check` hook answering allow running a tool that requires your answer (a question, a plan approval) without showing its dialog
- Fixed a mod's start-up prompt, command or subagent being queued a second time when the hooks worker was replaced
- Fixed a mod's hook that called `next(e)` and then failed while the turn was interrupted letting the call through; the call is now rejected
- Fixed a plugin's prompt drop or setting deny being ignored when its reason was longer than 4,096 characters
- Fixed an organization's plugin being unloaded on its own reload, or after another plugin crashed, when it returned a `$` name that a user-installed mod had added; the mod is now unloaded instead
- Fixed tool calls made while the plugin hooks worker restarts being answered without the plugins' permission hooks
- Fixed plugin `tool.call` hooks seeing some tool calls before misnamed parameters were repaired; a hook now sees the arguments the tool will run with
- Fixed a mod's guard hook with a `.catch` being skipped silently for calls another mod's hook makes beneath the guard's own `$` call; its `.catch` is now asked
- Improved startup of `claude -p` and SDK sessions: the first turn no longer waits for HTTP and SSE MCP servers to answer `resources/list`
- Improved rendering speed of long bulleted or numbered replies: they stream, resize and re-open in the transcript (ctrl+o) much faster
- Improved Ctrl+C draft recovery: a cleared prompt now stays reachable with Up after a slash command or a sent message
- Improved hook output handling: `<system-reminder>` tags written in a hook's output are escaped before they reach Claude
- Improved tool input handling: Grep accepts `file_path` for `path`, and Write, WebFetch and Read ignore a few stray parameters instead of failing the call
- Improved the steps shown when a marketplace declared in a settings file has a name that looks like an official Anthropic marketplace
- Improved sandbox auto-allow: with strict sandbox mode set in user, managed or --settings settings, an interpreter command with an env var prefix like `FOO=bar python3 app.py` runs unprompted
- Improved the Artifact tool's listing: Claude now sees how many published artifacts you have and can list up to 200 at once instead of 50
- Improved cloud sessions after a restart: Claude is now told which stopped background agents it can resume by id
- Improved the Claude in Chrome message in claude.ai cloud sessions when the browser can't be reached: Claude is now told it may continue with alternatives if the user prefers
- Improved the /focus tip: it now invites you to try focus view mid-turn and shows how to switch back
- Improved startup with local (stdio) MCP servers that ignore the newer protocol check: after one slow connect they are remembered for 7 days and connected the older way without the wait
- Changed local (stdio) MCP server connections to negotiate protocol version 2026-07-28 by default on every install, including Bedrock, Vertex and Foundry; `MCP_PROTOCOL_NEGOTIATION=legacy` opts out
- Changed `claude plugin test`: a failed `expect` inside a hook the test registered, or a stub answer the engine refuses, now fails the test instead of passing silently
- Changed usage limit messages to write claude.ai settings links with https:// so terminals and apps can make them clickable
- Changed scheduled and Run now routine runs to publish a new artifact only you can see without asking for approval; artifacts that request connectors or other access still ask
- Changed agent names to allow at most 256 characters: a longer one is rejected, and a skill's or a plugin file's `name` longer than that is ignored
- [Cloud sessions] Fixed routine runs occasionally staying listed as running for hours after they had finished
- [Cloud sessions] Fixed editing or duplicating a routine turning off its push notifications when the routine had no saved notification setting
- [Cloud sessions] Fixed SVG, HEIC, TIFF and other less common image files failing to attach; they now attach as regular files
- [Cloud sessions] Fixed approval prompts offering "Always allow" for connector tools that an organization set to require approval; the choice had no effect
- [Remote Control] Fixed the first message of a new Remote Control session started from claude.ai/code accepting only images; it now accepts PDFs and other files like later messages
- [Claude Tag] Added an Edit button to the Allowed domains card on a channel's Configure page, so Enterprise admins can open the access bundle that sets the channel's domains
- [Claude Tag] Fixed replies sent in a Slack thread while Claude was still on its first request there being held until that request finished, or missed when sent seconds apart
- [Claude Tag] Fixed Slack threads woken only by GitHub pull request activity or a routine staying on their original model after an admin changed the channel or workspace default model
- [Claude Tag] Fixed Claude sometimes posting a spend limit notice in Slack when the real cause was that your organization had run out of usage credits
- [Claude Tag] Fixed a session hanging until interrupted when a permission prompt that can't be answered from Slack was denied automatically
- [Claude Tag] Improved `@Claude !status` in a channel to say when Claude has stopped reading its untagged messages, why, and that an @-mention starts it reading again
- [Claude Tag] Changed the first message of a Slack thread continued with `!fork` to a card showing where it came from, the request, and who asked, with a link to the original thread
- [Claude Tag] Changed the organization-wide and default spend limit boxes on Claude Tag's spend limits page in admin settings to save only when you press Save or Enter, not when you click away
- [Code Review] Added the period's total with its change from the previous period, and a breakdown by repository, to the PRs reviewed chart in Code Review analytics
- [Code Review] Fixed a queued review failing when the pull request moved to a new base branch and the old one was deleted; the commit is now re-queued for review
- [Code Review] Fixed reviews ignoring a CLAUDE.md's rules when the pull request edits that file; reviews now use its version from the base branch

## 2.1.291

- Fixed a regression in 2.1.290 where cloud sessions could drop answers to permission prompts
- Fixed a regression in 2.1.288 where the last messages of a session could be lost when quitting

## 2.1.290

- Added `serverToolUses` to the result of a mod's `turn.step` hook: the tool calls the API ran itself (the advisor), each with its id, name, input, start and end
- Added `agentId` to the `tool.check` event of plugin hooks, so a hook can tell a subagent's permission check from the main session's
- Added `ceiling` to the question and verdict a mod's `tool.check` hook reads, naming the approval an organization requires for a tool
- Added `ThemeKey` and `Color` types to the plugin hooks typings, so an editor lists the theme colors a mod's drawing can name
- Added to `claude plugin validate`: each hook a mod registers at a gating site is listed with whether it has a `.catch` (`gatingHooks` under `--json`)
- Added a Deny button to the Claude apps gateway's sign-in approval page: it ends the pending sign-in, so the waiting terminal stops within seconds
- Added `claude attach <name>` and `claude logs <name>`: part of a session name works in place of the id
- Added `/claude-api managed-agents-onboard <url>` to set up the Managed Agents pattern a page describes as `ant apply` files
- Added `/claude-api managed-agents-onboard <quickstart-name>` to build a Console quickstart template, such as `deep-researcher`, with the `ant` CLI
- Added a warning when a managed settings file is a link to a file outside the managed settings folder
- Added a /status and doctor warning when managed settings ignore user-configured sandbox allowRead paths or allowed domains
- Fixed requests failing behind proxies and gateways that reject one of Claude Code's beta headers with a status other than 400, or together with a second beta
- Fixed long sessions with hundreds of images getting stuck on "Request rejected as unprocessable by the model" errors
- Fixed a turn ending at once when the API's output content filter stopped a reply while Claude was still thinking; the request is now retried once before the error is shown
- Fixed resumed subagents and teammates losing their earlier thinking and prompt cache after receiving a message mid-run
- Fixed WebFetch silently dropping page text past 100,000 characters; it now says how much was unread and takes an `offset` to read on
- Fixed a crash ("Maximum call stack size exceeded") when a response nested lists or quotes thousands of levels deep
- Fixed `/rewind` not listing a prompt sent while Claude was still working
- Fixed scheduled tasks (`/loop` with an interval, reminders) silently not coming back on resume once the conversation was compacted; covers compactions made from this version on
- Fixed scheduled tasks set in the foreground never firing after a ← or `/background` hand-off, and recurring ones firing an extra run on every resume, respawn or fork
- Fixed headless `--json-schema` runs exiting non-zero with `is_error: true` on a `success` result when the connection dropped after the structured output was already delivered
- Fixed plan mode letting the auto mode classifier approve non-read-only connector tools that carry a server-pushed ask policy
- Fixed a project `CLAUDE.md`, rule or `AGENTS.md` symlinked outside the working directories loading under `permissions.blockReadsOutsideWorkingDirectories` or a `Read` deny rule
- Fixed URL allow and deny patterns with a wildcard inside an `xn--` host label matching differently from one process to the next
- Fixed an MCP server provided by your organization being relisted as your own after signing in or reconnecting, including from a late result in headless and SDK sessions
- Fixed `/ultrareview` dropping uncommitted changes without a warning on Windows when `git stash create` failed, and refusing them after a `git add -N` file was deleted or moved
- Fixed the `plansDirectory` setting's project-root check for paths that contain a backslash on macOS and Linux
- Fixed replies in very long Remote Control and cloud sessions that could appear a block at a time instead of streaming in
- Fixed the background daemon's log passing terminal control characters to the screen under `claude daemon run` and `claude daemon logs`; they now show as `\uXXXX` escapes
- Self-hosted runner: Fixed a crafted, very long line of a session's error output freezing the runner for several seconds
- Fixed a plugin hook with a `.catch` being unloaded, and its `.catch` skipped, when the hook kept the hooks worker busy on a prompt or tool call
- Fixed a mod's `turn.step` result listing a tool call that a mid-response model fallback had discarded
- Fixed a Cowork cloud session's reply sometimes never finishing when its container restarted just after Claude sent a message or a file
- Fixed `claude plugin validate` and plugin loading refusing a hooks module that destructures an option named like one of its top-level functions
- Fixed `/ultrareview` failing to upload uncommitted changes when `core.safecrlf=true` is set in git's configuration
- Fixed the effort level changing when a flagged message is retried on a fallback model that has a different level saved in settings
- Windows: Fixed multi-line `!` shell blocks in skills and commands failing when the file is saved with CRLF line endings
- Fixed Claude Code hanging until killed when a `/permissions` tab was clicked while searching in fullscreen mode
- Fixed conversation compaction sometimes failing with a "null is not an object" error
- Fixed plugin hooks reading an empty `answer` on `turn.complete` for a subagent that hands its report back in auto mode
- Fixed a mod being unloaded without a message when a refresh followed its failed reload; its failure line now says the version loaded before is unloaded
- Fixed a mod's `prompt.submit` hook that drops a prompt after calling `next(e)` being ignored silently: the hook is now reported as failed, by name
- Fixed a mod's pane or band being redrawn without end when it followed its end over a tree that changed height at every drawing
- Fixed an image read on macOS and Windows being able to return a file outside what was approved, through a link swapped in mid-read
- Fixed a case where a user-installed mod could get an organization's plugin unloaded; the mod is now the one unloaded
- Fixed `disableClaudeAiConnectors` and `allowedMcpServers` URL rules not being applied to some MCP entries declared in `.mcp.json`, plugins or agents
- Fixed a mod's inline pane being redrawn without end when its tree changed height at every drawing
- Fixed an `@`-mention under the read block or `--restricted` being able to read a file outside the working directories through a link changed mid-read
- Fixed Esc in the agents view confirming "Press enter again to restart this session — it isn't responding"; Esc now just reopens the session
- Fixed agent view losing a background session's `/loop` run count, countdown and live status line after the session enters a worktree that it creates
- Fixed `claude agents` sessions in manual permission mode asking for approval to read an image pasted into a reply or a new agent's prompt
- Fixed a deny or ask rule missing a command or path whose name came from a variable set as a prefix on `declare`, `typeset`, `export` or `readonly`
- Fixed Read deny rules not applying to image paths pasted or dragged into the prompt, or to file names listed for an @-mentioned folder
- Fixed a case where a user-installed mod could make an organization's guard skip its check; such a mod is now unloaded
- Fixed plugin hooks stalling each redraw when a mod draws a long multi-line text holding non-Latin characters
- Fixed repeated Ctrl+X in the agents view deleting the whole next section after the bottom session of a section was deleted
- Fixed You should know writing its notes in English regardless of the `language` setting
- Fixed a freeze after sending some very long messages
- Fixed a slowdown when expanding the transcript (ctrl+o) or resizing over large tool output that contains non-ASCII characters such as arrows, dashes or box-drawing
- Fixed `claude respawn` re-sending an earlier message to a backgrounded session that has no saved transcript instead of starting it with an empty conversation
- Fixed Esc after an `n:` or Ctrl+F search in the agents view moving focus to a section header, where Ctrl+X twice would delete every session in the section
- Fixed `claude agents` saving a slash command it could not deliver to a stopped session and then running it by itself the next time that session restarted
- Fixed `/ultrareview` uploading uncommitted changes unfiltered for files under a git filter driver named `unset` or `unspecified`; the upload now stops and asks you to rename the driver
- Fixed auto mode denials suggesting a permission rule that would skip the classifier for a whole tool or that Claude Code would ignore
- Fixed `claude --teleport` and `/teleport` deleting the files in a folder that had replaced a tracked file of the same name when you chose to stash: the stash is now refused, and says why
- Fixed Esc confirming agent view's "Press enter again to restart this session fresh" prompt
- Fixed agent view's `/loop` run count freezing and its countdown disappearing after `/clear`; the count now restarts with the new conversation
- Fixed `--channels` permission relay: a reply ID that repeats within a session is now ignored instead of approving a different prompt
- Fixed `/chrome` "Reconnect extension" not restoring browser tools after a failed Chrome connection, and added an explanation when it can't (anthropics/claude-code#98135)
- Fixed mods staying off for people who reach Claude through a gateway (`ANTHROPIC_BASE_URL` with `ANTHROPIC_AUTH_TOKEN`) and have no Anthropic account
- Fixed replies sent from `claude agents` just after a background session crashed being refused after 2 seconds: they are now retried for up to 12 seconds while the session restarts
- Fixed slash commands and answers to a multiple-choice question that `claude agents` could not deliver to a running session being saved and sent by themselves the next time it was restarted
- Fixed sandboxed commands that pipe a heredoc into another command (`cat <<EOF | python3`) asking for approval on every run
- Fixed `claude agents` failing with "Couldn't restart the background service" and background sessions stopping after a Homebrew upgrade (takes effect from the upgrade after this one)
- Fixed agent view's "restart this session fresh" re-sending an earlier message from the session instead of starting with an empty conversation
- Fixed Bash permission checks auto-approving some read-only commands (such as `rg` or `git grep`) whose arguments the shell would still expand as wildcards; these now prompt for approval
- Fixed `claude plugin test` refusing to run after an upgrade because of an out-of-date saved setting
- Fixed Bash permission checks auto-approving certain commands whose variable names zsh reads differently from bash; these now prompt for approval
- Fixed a short form of a `git clone` option keeping the sandbox exemption from a git pattern such as `git *` in `sandbox.excludedCommands`; it is now treated like the long form
- Fixed the first feature-flag request of a session ignoring a proxy or API endpoint set in a project's settings
- Fixed `/ultrareview` of a local branch silently leaving uncommitted work out of the upload in a repository that keeps its branches outside `.git` (git 2.54+); it now refuses with an explanation
- Fixed cloud sessions staying asleep after a container restart lost a pending `/loop` wakeup or scheduled task; Claude is now told and can schedule it again
- Fixed the Claude apps gateway's retention sweep deleting a returning developer's identity row refreshed at the same moment, on PostgreSQL versions without the November 2025 fixes
- Fixed sandboxed Monitor tool commands skipping the permission prompt under sandbox auto-allow; they now follow your permission rules
- Fixed the Claude apps gateway failing to start when the certificate it presents to the identity provider has an empty subject
- Fixed the Claude apps gateway exiting with a bare "Invalid URL" when `store.postgres_url` can't be parsed; the error now names the setting and says what the URL may hold
- Fixed background agents failing with "Agent stalled" and Workflow tool subagents restarting from their prompt when a Mac woke from sleep
- Fixed slow or failed startup since 2.1.285 under SDK hosts such as the VS Code extension when managed settings deny reads of many paths on a slow filesystem (notably Windows drives under WSL)
- Fixed a response interrupted by computer sleep being treated as a stalled stream on Bedrock, Vertex, Foundry, and custom gateways
- Fixed a freeze before the first request and in the `/sandbox` Config tab on Linux and WSL when a sandbox read rule such as `~/**/.env` covers a large folder
- Fixed skills not being found when asked for by the name in SKILL.md when their folder has a different name (for example a non-English name): the skill listing now shows both names
- Fixed a plan written in plan mode being lost when a cloud session's container restarted before the plan was presented
- Fixed the Bash tool occasionally losing shell aliases, functions and plugin PATH entries for a whole session when its first command ran seconds after startup on a new config directory
- Fixed unbounded memory use when an HTTP MCP server sends a very large response
- Fixed artifact operations failing in a Claude Code run started from inside a cloud session (for example `claude -p` run from the Bash tool)
- Fixed files sent from remote sessions sometimes being refused as "not the one approved" when four or more were sent at once
- Fixed plan mode not being restored when resuming a session with `--continue` or `--resume <session-id>` in the terminal
- Fixed a marketplace named after another GitHub marketplace's download folder stopping that marketplace from downloading
- Fixed automatic compaction giving up with "Prompt is too long" when a Mac went to sleep while it was running
- Fixed the rewind menu (Esc Esc / `/rewind`) freezing for hundreds of milliseconds per keypress when the conversation contains a very large pasted stack trace or source file
- Fixed a subdirectory's AGENTS.md not being attached when a file under it is @-mentioned
- Fixed self-hosted runner sessions resumed after a stopped runner failing with "missing but already registered worktree" when the sessions folder is a relative symlink
- Fixed a freeze when the secret scan or a permission prompt met long token-like text
- Fixed Bash permission checks not applying Read deny rules or the outside-directory read block to a wildcard in some option values of read-only commands
- Fixed `CLAUDE_CODE_USER_DIALOG_TIMEOUT_MS=5m` being read as 5 ms and cancelling remote dialogs at once; values with a unit suffix now fall back to `dialogExpiry`
- Fixed a stall when an MCP server's tool listing contains very long runs of combining characters
- Fixed two pastes that overlap in one prompt being sent to the model partly as typed text instead of as one pasted block
- Fixed Claude in Chrome's browser picker showing a message meant for Claude when the chosen browser is no longer connected, and the VS Code dialog's list going stale after a switch
- Fixed background subagents losing write and Bash access in their worktree after the main session enters or exits a different worktree
- Fixed background commands, the agents view and daemon workers sending telemetry and a feature-flag request to Anthropic behind a Claude apps gateway when no managed settings on the machine force gateway login
- Fixed `--restricted` (and `CLAUDE_CODE_RESTRICTED=1`) sessions opening the cross-session messaging socket
- Fixed sessions moved to the background while idle reopening as "no saved transcript" after a restart or idle cleanup; they now resume their conversation
- Fixed background workers honoring `--allow-dangerously-skip-permissions` on respawn without the bypass-permissions disclaimer having been accepted
- Fixed Claude replying in an endless loop when a plugin's async Stop hook passes an unquoted script path under a folder with a space, such as Application Support
- Fixed a freeze of several seconds when secret masking met very long unbroken text
- Fixed some permission rules and safety checks not being applied to a tool call after a PreToolUse hook rewrote its input
- Fixed first launch asking to pick a login method again after `claude auth login` or with a credentials file already in the config directory
- Fixed file names containing line breaks being displayed incorrectly in file tool errors and permission prompts
- Fixed a large paste expanded in place being sent to the model as typed text after the next keystroke when it held accents stored as separate characters, as macOS file names do
- Fixed macOS `/login` reporting success when the keychain refused the new login and kept an old one it could not remove
- Fixed SDK hosts using `--include-partial-messages` seeing a reply stay open after the turn ended when its stream was cut, interrupted or fell back to non-streaming
- Fixed sandboxed Bash commands on Linux running `ConfigChange` hooks and reloading settings mid-command when `.claude/settings.json` or `.claude/settings.local.json` does not exist
- Fixed errors reading "Premature close" instead of naming the missing program when a tool Claude Code runs, such as git or gh, is not installed (macOS, Linux)
- Fixed `/loop` and other recurring session-only scheduled tasks running an extra time after a sandboxed Bash command on Linux or after `.claude/scheduled_tasks.json` was deleted
- Fixed edits to the file a symlinked settings file points at running without the settings-file permission question
- Improved MCP startup behind a network proxy: a server the proxy blocks (HTTP 403) is no longer retried three times
- Improved permission prompts from background agents to show the Ctrl+X Ctrl+K shortcut that stops all background agents
- Improved the built-in `plugin-authoring` skill: Claude now gives the one command another person runs to install a mod you made, and writes it in a README's install section
- Improved the reply to `/plugin` in the desktop app's Code tab: it now says where to install and manage plugins there
- Improved the Bash changed-files view: when a chained command includes git merge, pull or checkout, it lists the files without full diffs
- Improved the Claude apps gateway's log when an upstream's cloud credentials or connection fail: the warning now ends with the underlying cause
- Improved the error shown when a cloud session is started without a claude.ai sign-in: it now names `claude auth login` and /login and no longer blames API-key authentication
- Improved the Read tool's message for binary files: it now points Claude to a skill or a shell command that can read the format
- Improved the error shown when a git config file stops the `/ultrareview` upload: it is about half as long and says what kind of file is the problem
- Improved the errors shown when the `/ultrareview` upload refuses a checkout: each known cause now has its own message, with a way to fix it
- Improved the Claude apps gateway to log a warning during the last 30 days before the certificate it presents to the identity provider expires
- Improved Claude in Chrome: a `browser_batch` call now gets 90 seconds, up from 60, before it is reported as timed out
- Improved the Claude apps gateway's browser sign-in pages: brand fonts, centered layout, and dark mode
- Improved responsiveness while resuming large sessions: timers, input and rendering keep running while the transcript loads
- Improved the / and @ suggestion lists: the selected row now starts with a ❯ pointer, so you can see it without color
- Changed `CLAUDE_CODE_DISABLE_NONESSENTIAL_TRAFFIC` to also skip the startup connection warm-up
- Changed Claude in Chrome so that a project's settings files can no longer turn it on; use `--chrome`, `/chrome` or your user settings
- Changed the Bash tool to ask for permission before running `pyright`, which is no longer treated as a read-only command
- Changed what a mod's `$.process.spawn` rejects with when another mod denies it after the child ran: it now says the call ran and a plugin withheld its result
- Changed the background daemon's log to write a multi-line message as one JSON-quoted line
- Changed skills and custom commands to refuse a `!` shell command that contains raw control characters other than tab and newline, with a message that shows where they are
- Changed `/artifacts`: opening an artifact in your browser now closes the list
- Changed Bash permission checks so that more forms of the `ps` command ask for approval instead of running without asking
- Changed plugin hooks so long text is clipped and logged instead of being refused or dropped silently
- Changed background sessions whose scheduled task is gone: they now move to Completed about 20 seconds later and can be updated or shut down when idle
- Changed the "Press ← again" confirm on a just-cleared prompt: a second ← no longer has to wait a second before it switches, and holding ← down now switches too
- Changed the errors shown when the `/ultrareview` upload fails at a git step: they name the step and what to try, and no longer repeat git's own error text
- Changed `/code-review` at medium effort to also report cleanup and CLAUDE.md conventions findings on models without tuned review settings, including Opus 5.5 and Sonnet 5.5
- Changed an in-process teammate's `agent_id` in Agent results to its agent ID (its `name@team` address stays in `teammate_id`); TeammateIdle hooks no longer fire from its subagents or forks
- Changed background sessions waiting on a scheduled wakeup (`/loop`): they are now left running through updates and low memory, where being restarted or shut down could silently lose the wakeup
- Changed `/model`, `/effort` and `/rename` sent from `claude agents` to a busy background session to apply right away, without a confirmation, instead of when the turn ends
- Changed the Claude apps gateway's minimum supported PostgreSQL version from 14 to 11
- Changed the interactive session's WebSearch budget to refill over time (100 calls/hour; `CLAUDE_CODE_WEB_SEARCH_REFILLS_PER_HOUR` sets the rate, 0 turns it off) instead of ending after 200 calls
- Changed `CLAUDE_CODE_DISABLE_ATTACHMENTS` so a repository's `.claude/settings.json` or `.claude/settings.local.json` can no longer set it; shell, user and managed settings still can
- Changed `claude plugin update` on a plugin loaded from a directory to print just its reason, without the "Failed to update plugin" prefix, as for built-in plugins
- Changed the built-in `gh api` in cloud sessions: a host other than github.com set in `GH_HOST` or `GH_REPO` is now refused (use `--hostname` or a full URL), and stderr notes requests to other hosts
- Changed the `claude-api` skill's Managed Agents examples to turn off the web tools unless the agent needs them and to use the `auto` permission policy
- Self-hosted runners: Changed `claude --environment <id>` to create its session through the current Sessions API; printed and JSON session ids keep their session_… form
- [VSCode] Added a screen reader announcement, "Message queued.", when you send a message while Claude is working
- [VSCode] Added a way to review and run a plugin marketplace's install or update command from the Manage plugins dialog
- [VSCode] Fixed a blank chat you never typed into keeping a background Claude process running after you open a saved conversation in its place
- [VSCode] Fixed settings dialogs blaming a timeout when Claude Code stopped unexpectedly during a save
- [VSCode] Fixed the branch switch dialog offering to switch when it could not check for uncommitted changes
- [VSCode] Fixed a permission prompt that arrived behind an open dialog taking keyboard focus, so a key pressed in the dialog could answer it
- [VSCode] Fixed sign-in and new sessions giving no clear reason when Claude Code cannot find or start its program
- [VSCode] Fixed the agent map showing a nested sub-agent with "Tool calls (0)" and placing the agents it starts under the main agent
- [VSCode] Improved Continue After Reload: tabs reopened after VS Code restarts its extensions now also finish a step the restart interrupted
- [VSCode] Improved file pills in messages: hovering one now shows the file's path from the project folder, so same-named files can be told apart
- [VSCode] Changed message timestamps to show by default (turn them off with the Claude Code: Show Message Timestamps setting)
- [Cloud sessions] Fixed turning off prompt suggestions through a cloud environment's environment variables having no effect in new cloud sessions
- [Cloud sessions] Fixed the working indicator in a cloud session spinning on for several seconds after Claude's reply had finished; it now stops with the reply
- [Cloud sessions] Fixed History on a never-run routine's page still saying "No runs yet" after you pressed Run now; it now shows the new run
- [Cloud sessions] Fixed an unarchived cloud session looking as if Claude were still working until you sent another message
- [Remote Control] Fixed a computer that just started Remote Control taking up to a minute to appear in the Remote Control menu of a new session; it now appears within seconds
- [Claude Tag] Added fast mode in Slack: mention Claude with `!fast` to switch a thread to fast mode, moving it to Opus if needed, and `!fast off` to switch back; replies show (fast) while it's on
- [Claude Tag] Added the optional Path prefixes field when creating a custom connection in an access bundle, so its allow rule can cover only those paths instead of the whole host
- [Claude Tag] Fixed members with the Claude Tag Admin permission getting "Couldn't load memory files" on the Activity page's Memory tab; they can now read workspace and channel memory
- [Claude Tag] Fixed a workspace guest's Confirm on a Claude settings card in Slack removing its buttons for everyone; only the guest sees the refusal, and members can still confirm or cancel
- [Claude Tag] Fixed scheduled routines in Slack channels running on a model other than the channel's default; each run that starts a new session now uses the current default model
- [Claude Tag] Fixed GitHub repositories in an access bundle attached by a channel-name rule being refused in the channels the rule covers; Claude can now add, list and clone them there
- [Claude Tag] Improved Claude's notice in your direct messages when your own Claude plan's usage limit is reached: it shows within seconds and says when the limit resets
- [Claude Tag] Improved the earlier Claude in Slack app's reply when it can't start a session: it now says what failed and who can fix it, in full only once per thread
- [Claude Tag] Changed the channel instructions limit to 8,192 characters instead of bytes, so non-English text gets the same room, and added a character count beside Save on the Configure page
- [Code Review] Fixed blocking review comments sometimes opening with a "nit" label that contradicted their severity
- [Code Review] Fixed tips to comment "@claude review" being posted on fork and Manual-mode pull requests in organizations that have turned Code Review off

## 2.1.289

- Fixed a deny or ask rule on a nested part of a compound shell command not holding over a user-installed mod's approval on managed machines
- Fixed the terminal freezing on short code blocks with many unclosed `<script>` tags or deeply nested `${` substitutions
- Fixed `Read` deny rules not applying to files @-mentioned, changed, or selected in the IDE through a symlink
- [VSCode] Reverted a 2.1.288 change to `claude auth status` that may have made sign-outs more frequent
- Improved how quickly large files open in a plugin code pane by laying the highlighted view out once at its final width
- Fixed `plugin list`, `plugin eval` and `plugin update` showing a stale copy of a plugin installed from a local folder marketplace, and hot reload for a symlinked `--plugin-dir`
- Fixed installed mods not loading in the first session after an upgrade
- Fixed a plugin's rows above the prompt showing a stale row while the Background tasks dialog was open in fullscreen
- Fixed plugin panes drawing nothing when a link used a localhost address, an `@` in its path, an uppercase host or a `file:` path
- Fixed a user-installed plugin being able to rewrite the descriptions of an organization-managed MCP server's sign-in tools
- Fixed a freeze or forced quit at launch when a plugin drew a Box with a border style the terminal does not know
- Fixed supervised and background sessions ending when a plugin's on-screen handler threw asynchronously
- Fixed sessions ending with an interface error when a plugin region with no height kept growing
- Fixed Bash deny and ask rules missing a command behind an environment variable prefix with an expanded value (e.g. `TZ="$HOME" rm -rf build`) when the sandbox auto-allows commands
- Fixed a Bash deny or ask rule being skipped under sandbox auto-allow when a bare variable assignment came before the command
- Fixed `claude plugin validate` skipping the plugin when the folder also holds a marketplace manifest
- Added `agent.spawn` for teammates, one agent id across plugin hook events, and idle and waiting states in `$.agent.list()`
- Fixed sessions ending with "unrecoverable interface error" when a value a mod's `ui.render` hook wrote made a row throw while drawn; the engine now draws its own row instead
- Fixed text with a tab, a stray escape and a C1 control, or a short text with a tab and CRLF line endings, drawing over the rows below it
- Fixed right-aligned content in a mod's pane or band drawing under the close mark or `[-]`, which now also keep one column in from the terminal's edge
- Fixed a mod's `Client` that fails while drawn taking down everything the mod drew around it; it now fails alone and raises `ui.fault`
- Fixed `claude plugin validate` failing an Anthropic marketplace's own plugin and listing a clean `plugin.json` in `--json`
- Fixed a mod's band that fails to draw briefly telling the cards under it to step aside
- Fixed a failed plugin component showing `Error` or nothing as its reason when the failure carried no message
- Improved the line a mod's author sees when its band or pane fails to draw: it names the mod and says nothing was drawn
- Fixed published artifact pages freezing or crashing the reader's browser tab on short code blocks with many unclosed `<script>` tags
- Fixed a mod's Client region staying failed for the whole session after the terminal threw while drawing it

## 2.1.288

- Added `$.ui.selection()` for mods: returns the text you last selected in fullscreen mode and, when the selection lies within one transcript row, that row
- Added a built-in `gh api` to cloud sessions whose image has no GitHub CLI, and fixed the built-in sending control characters from file names, jq filters or GitHub errors to the terminal
- Added recovery for a prompt cleared with Ctrl+C: pressing Up on the empty prompt brings the draft back, including pasted text and images
- Added a re-authenticate prompt when an MCP server asks for more OAuth scope during a tool call
- Added `--max-findings <n>|all` to /code-review to report more or fewer findings than the usual limit; the choice is reused until you pass `--max-findings default`
- Added Ctrl+F to find a session by name and Alt+↑/↓ to jump between groups in the agents view; both, and rename, can be rebound in keybindings.json
- Added a screen reader mode announcement of the new permission mode when you approve a plan, including with Shift+Tab
- Fixed mid-response API timeouts failing the turn: non-interactive sessions and subagents now continue from the partial response, and thinking-only responses are retried
- Fixed long conversations failing with "Prompt is too long" instead of auto-compacting when the last reply reported zero token usage
- Fixed `--resume` sometimes dropping files and other context that a compaction had just restored
- Fixed a resumed session sometimes not saving the last response of a turn, so that the next `--resume` showed the prompt unanswered
- Fixed resume occasionally loading a transcript cut short when the same session rewrote the file during the load
- Fixed resuming a conversation started on 2.1.286 or earlier dropping the model's earlier thinking
- Fixed session titles, memory recall and prompt hooks failing on Mantle or behind gateways that reject structured outputs; added `CLAUDE_CODE_DISABLE_STRUCTURED_OUTPUTS` to turn structured outputs off
- Fixed auto mode denials pointing Claude at a Bash permission rule when the blocked tool was not Bash
- Fixed auto mode on Bedrock and Mantle switching to the local classifier for the rest of the session after a request to an older model, such as a WebFetch summary or a `sonnet` subagent
- Fixed cloud sessions that restarted on a newly picked model replying with that model after the server refused it
- Fixed Cowork cloud sessions staying marked as waiting for input after a WebFetch permission prompt for an unapproved URL went unanswered for five minutes
- Fixed prompt suggestions not appearing on a phone that joins a Cowork cloud session started on another device
- Fixed a mod's button sometimes running a different button's action when pressed on a view drawn before Claude Code restarted
- Fixed a plugin's pane showing nothing when one `Code` element held a diff that does not parse; it now draws as plain code
- Fixed plugin LSP servers receiving literal `${user_config.*}` and `${CLAUDE_PLUGIN_ROOT}` placeholders in `initializationOptions` and `settings` instead of substituted values or manifest defaults
- Fixed a plugin's `tool.call` hook making Bash fail and file searches read the wrong folder in subagents that run in a worktree
- Fixed `git-subdir` plugin installs failing, or caching an incomplete plugin, on older git (before 2.39, e.g. Ubuntu 22.04's 2.34)
- Fixed plugins loaded with `--plugin-dir` not showing "Configure options" in `/plugin`
- Fixed background sessions ending when a plugin was reloaded or disabled while one of its timers or reads was still running
- Fixed sandboxed heredocs with an unquoted delimiter (`python3 <<EOF`) asking for approval on every run under sandbox auto-allow when the body holds only plain text and simple `$VAR` references
- Fixed Bash tool permission check to prompt before a `BASHPID` assignment whose value the shell would evaluate as arithmetic, instead of allowing it silently
- Fixed fullscreen sessions exiting with "unrecoverable interface error" when opening the background tasks dialog while a plugin or mod showed rows above the prompt
- Fixed Claude reporting a message to another session as delivered when that session held it: the notice now says it wasn't delivered and names the session, and in SDK sessions Claude can now learn of it mid-turn
- Fixed OpenTelemetry `claude_code.tool.blocked_on_user` spans reporting `unknown` source or decision in `-p` and SDK sessions and for PreToolUse hook approvals
- Fixed permission asks that ended unanswered, in `-p` or on an interrupted turn, emitting no `tool_decision` event
- Fixed Edit and Retry in Cowork cloud sessions refusing a message sent before `/compact` even though its history was still saved
- Fixed unattended sessions (`CLAUDE_CODE_RETRY_WATCHDOG`) retrying for hours after a very long response stream failed; Claude Code now streams again, and gives up after three timeouts
- Fixed `/login` reporting "Login successful" when credentials could not be saved to secure storage; it now shows the failure, and offers a retry when the new login didn't take effect (anthropics/claude-code#73861)
- Fixed a Stop during Bedrock credential lookup sometimes moving the session to a fallback model instead of ending the request
- Fixed a second `gcpAuthRefresh`/`awsAuthRefresh` browser sign-in opening when a laptop wakes from sleep while another Claude Code process is signing in
- Fixed agent teams: a plugin-defined agent spawned by name now runs with its own prompt, tools, disallowedTools and effort instead of the defaults
- Fixed headless (`-p` / SDK) sessions occasionally ignoring SIGTERM when a supervisor such as `timeout` or systemd sends SIGCONT alongside it
- Fixed restarted cloud sessions restoring a model that the organization's enforced model list refuses
- Fixed MCP tool calls sometimes running twice when a remote server's result was over 16 MB or could not be parsed
- Fixed subagents in Claude Desktop's Code tab getting none of the tools of a user-configured MCP server named `memory`
- Fixed Claude in Chrome asking before every screenshot and page read on a site you allowed when auto mode is unavailable (such as with `disableAutoMode` or an older model); typing, navigation and JavaScript still ask
- Fixed `claude plugin install` failing for GitHub-source plugins on macOS and Linux machines with no GitHub SSH key: the clone now falls back to HTTPS and prints a notice
- Fixed `sandbox.credentials.files` entries on git config files not taking effect while `permissions.blockReadsOutsideWorkingDirectories` is on
- Fixed Claude leaving out your organization's design systems when starting slides or a design with the Artifact tool on Team and Enterprise plans or machines with managed settings
- Fixed the keyboard not working on Windows after Claude Code restarts itself (first sign-in to a Claude apps gateway, provider setup, `/tui`)
- Fixed a stall when launching an agent whose `tools:` lists very many `Agent(...)` entries
- Fixed sessions on Claude 3 Opus and Claude 3 Sonnet failing on every turn after a whole PDF entered the conversation
- Fixed the npm auto-updater reporting success when the platform-native binary failed to download and only the placeholder `claude` stub was installed
- Fixed Remote Control cleanup archiving a session that is still connected or was just re-attached by another Claude Code process
- Fixed `owner/repo` plugin marketplaces showing only the second attempt's error when both the SSH and HTTPS fetch fail; both errors are now shown, with the transport tried first on top
- Fixed path-scoped `.claude/rules` and nested CLAUDE.md files not loading when Write or Edit creates or changes a file in their scope (previously only Read loaded them)
- Fixed a dangerous `rm` (such as one on `/` or the home directory) inside a `bash -c` or `sh -c` script running without a prompt in bypassPermissions mode or under a shell allow rule (anthropics/claude-code#96300)
- Fixed LSP tool calls hanging indefinitely when a language server uses dynamic capability registration or stops responding; requests now time out after 60s (per-server `requestTimeout`)
- Fixed `idle_prompt` notification hooks firing while background agents are still running (anthropics/claude-code#93672)
- Fixed PreToolUse and PermissionRequest hooks being skipped when matching them failed or the tool's input could not be serialized to JSON; the call is now blocked
- Fixed the first request in a fresh environment or after a model switch using the built-in output limit and auto-compact window, not the server's; that request may now wait up to 1.5 seconds
- Fixed the "What should Claude do instead?" hint showing on the Interrupted row after sending queued messages with ctrl+enter
- Fixed `/login` in a `--bare` session running a sign-in the session never reads, which could replace your saved login; it now says which credentials work
- Fixed the InstructionsLoaded hook omitting agent_id and agent_type when a subagent's file access loads a rule or nested CLAUDE.md; rules and nested CLAUDE.md files loaded on file access now also report effort
- Fixed the Agent tool in `claude mcp serve` always reporting no available agents and rejecting every subagent_type
- Fixed the terminal cursor not following the typed text in the fullscreen transcript viewer's search and in `/theme`'s custom color search
- Fixed `/permissions` in screen reader mode: typing a rule's number now picks it instead of opening the search box
- Improved auto mode: when a conversation grows too long for the client-side safety classifier to review, it is now compacted instead of prompting for, or failing, every tool call
- Improved screen reader mode: short announcements, such as a deleted word, now stay on screen until your next key press or until something above them on screen changes
- Improved screen reader mode: answered questions in question dialogs now say "answered" beside their box
- Improved the `/usage-credits` message shown to Team and Enterprise members whose organization has turned off usage credit requests
- Improved cloud sessions: a new conversation's first turn no longer waits for a stdio MCP server whose config sets `alwaysLoad: false`
- Improved "You should know" notes to say "we", "the main agent" or "you" depending on who was responsible for a decision
- Improved the error for an artifact database write refused at the database's size limit: it now states the limit and what frees space
- Improved Bash permission prompts to give a shorter reason when part of a command can't be checked before it runs
- Self-hosted runner: Improved the built-in `gh api`: a refused gh command now prints its `gh api` equivalent, `--paginate` follows every page of a repository's lists, and a nested `claude` no longer removes it
- Improved Remote Control's recovery from an expired server credential: sessions stay connected during renewal and are kept if it gives up after a server outage
- Changed the background command time limit to apply only in unattended sessions (`-p`, Agent SDK, CI, cloud); terminal, desktop app and VS Code sessions have no limit
- Changed the client-side auto mode classifier to ignore an `ANTHROPIC_DEFAULT_SONNET_MODEL` pin that names Claude Sonnet 5.5 or Opus 5.5 and use Claude Sonnet 5 instead
- Changed `claude project purge` to `claude purge`; the old name still works and prints a notice
- Changed the agents view `n:` filter (and Ctrl+F search) so Enter opens the session whose name matches best instead of the top row
- Changed `/autocompact` to save the auto-compact window per model, so each model keeps its own setting when you switch
- Changed MCP URL prompts from servers that can't report when you're done to wait for "I'm done, continue" before the tool call continues, so you can finish in the browser first
- [VSCode] Fixed a claude.ai connector staying on "Needs authentication" after you authorize it: the MCP servers dialog now offers Check connection
- [VSCode] Fixed the opt-in New Conversation shortcut (Cmd/Ctrl+N) starting a conversation in every visible Claude view instead of only the one you are in
- [VSCode] Fixed the chat view resuming the next saved session after you archive the one it shows; it now starts a new conversation instead
- [Cloud sessions] Fixed the Cloud sessions switch in Claude Code admin settings staying locked off while an unrelated security setting was loading or had failed to load
- [Cloud sessions] Fixed pressing Stop while a self-hosted runner was still starting not cancelling the queued message, which could then run once the runner was up
- [Claude Tag] Fixed Claude Tag admin settings offering a "Remove this scope" option, which always failed, on channels whose settings were created automatically
- [Claude Tag] Improved Claude to also follow a related Slack thread in another channel that it only read, so updates there reach the conversation that depends on them
- [Claude Tag] Improved save errors on a channel's Configure page: too-long channel instructions now say to shorten them, and a save refused for lost access no longer says to try again
- Fixed `claude plugin test` reporting mods as turned off remotely when it had only read an out-of-date saved setting

## 2.1.287

- Added Claude Mods: plugins may now modify deeper behavior
- Added You should know, a built-in mod where a side agent watches your back and flags things you or Claude might miss. Turn it on with `/plugin enable cc-plugin-you-should-know@builtin` (for first-party sessions with telemetry on)
- Added an `n:<text>` filter to the agents view that matches session names and tasks; a filter now shows matches in collapsed sections and Enter opens the first match
- Added `prompt_text` to the OpenTelemetry `user_prompt` event, a copy of `prompt` for backends that nest dotted keys; drop or mask it wherever you drop or mask `prompt` (anthropics/claude-code#70763)
- Added URL prompts from MCP servers on the 2025-11-25 protocol, for example to sign in. If a server no longer connects after this update, add "bareElicitationCapability": true to its MCP config entry
- Windows: Added a startup warning when denying the Bash tool also turns off the PowerShell tool, so Claude has no shell tool
- Self-hosted runner: Added a built-in `gh api` (REST only) for sessions that use Anthropic-managed git on macOS and Linux machines where the GitHub CLI is not installed
- Fixed fast mode staying off in remote sessions owned by an agent with no user account, even when the organization allows it
- Fixed Remote Control not receiving messages for minutes at a time when a reconnect request got no response; it now gives up after 30 seconds and retries
- Fixed hooks configured with `asyncRewake` waking Claude over and over with "found issues" notifications when the hook's script file is missing; the broken hook is now reported once
- Fixed tool heartbeats not reaching SDK hosts while the model's response stream was stalled with no data arriving
- Fixed Bedrock and Vertex startup model checks ignoring an enforced `availableModels` list, which could collapse `/model` to one Opus row
- Fixed the Claude in Chrome browser picker showing a JSON parse error when Chrome could not be reached
- Fixed picking Fable in `/model` on a claude.ai login saving the current version's id, so your saved default now follows the newest Fable like Opus and Sonnet do
- Fixed switching between Opus 5.5 and Sonnet 5.5 (`/model`, `opusplan`) rewriting earlier MCP tool announcements, which could drop earlier extended thinking
- Fixed Amazon Bedrock Guardrails blocks that arrive mid-response ending the turn with an API error instead of the guardrail's message when the reply began with thinking
- Fixed a dangerous `rm` (such as one on `/` or the home directory) losing its always-ask safeguard when the same command also redirected output to a `~` or wildcard path
- Fixed `claude -p` and SDK sessions repeating a model fallback on every later message after the model was switched while a reply was running
- Fixed a folder's CLAUDE.md being attached a second time after resuming a session or after a compaction
- Fixed background sessions that could not be reopened from `claude agents` after the agent exited and removed the worktree the session was started in
- Fixed `/advisor` pairing checks: Sonnet 5.5 can now advise Opus 4.7 and 4.8, and advisors the API would refuse are flagged up front instead of being silently dropped
- Fixed Bash permission prompts showing internal parser names such as "Contains simple_expansion" instead of a plain explanation
- Fixed a cause of fullscreen sessions on slow or busy machines exiting with "Claude Code exited after an unrecoverable interface error" while a scroll key was held in a long conversation
- Fixed organization per-tool permission ceilings being silently dropped for an MCP tool named `__proto__`
- Fixed Claude being told to page large MCP results saved as JSON with Read's offset and limit, which cannot split one long line
- Fixed the commit attribution reminder being delivered inside a tool result after a compaction
- Fixed screen reader mode leaving the cursor away from the typed text in search boxes (such as /resume and /permissions) and sign-in code fields
- Fixed screen reader mode refusing Enter with nothing typed on /rewind's summarize options, whose added context is optional
- Fixed screen reader mode showing a "Tab to amend" hint on approval prompts, where Tab does nothing
- Fixed screen reader mode listing arrow keys that do nothing in /permissions and /mcp, and saying "Select with numbers" in empty menus or while a search box has the keys
- Fixed screen reader mode leaving out the changed lines in file edit approval prompts and other diffs
- Fixed screen reader mode sending the `claude --teleport` progress screen, and an MCP form field while it is being checked, to the screen reader again on every spinner frame
- Fixed `CLAUDE_CODE_DISABLE_EXPERIMENTAL_BETAS` not removing the structured-output format from session-title and prompt-hook requests, which Bedrock-backed gateways reject
- Fixed screen reader mode leaving out the top lines of a second approval prompt, a changed /config row or the rejected-plan line when the previous screen was taller than the terminal window
- Fixed `--include-partial-messages` sending a cut-short reply's `message_stop` late or never, so apps could show the reply as still in progress
- Fixed `claude agents` sometimes not showing the permission prompt a background session is waiting on
- Fixed `/ultrareview` giving advice about `.git/info/attributes` when the upload stops on a committed `.gitattributes` it cannot read, such as one saved as UTF-16
- Fixed `claude remote-control` failing to register behind an HTTP proxy with a misleading "Check your organization permissions" error (anthropics/claude-code#97352)
- Fixed sandboxed Bash commands on Linux inheriting an open handle on the Claude Code executable
- Fixed the running-tool dot and three spinners still moving with the "Reduce motion" setting on, and /rewind's confirm screen updating its "ago" time while you type a note
- Fixed times in `claude agents` changing every second in screen reader mode; they now change at most every 10 seconds
- Fixed a revoked claude.ai login showing a generic `API Error: 401` instead of "OAuth token revoked"; in `-p` mode the error now starts with "Failed to authenticate"
- Fixed `/ultrareview` upload refusals advising you to copy a variable named by a repository's settings file into your own user settings
- Fixed `--output-format stream-json` and the SDK not streaming the turns of a `context: fork` skill run by typing `/<skill>` as the prompt, as they do for the Skill tool's fork
- Fixed /feedback and /bug: the pre-filled GitHub issue no longer includes your recent error messages, and the confirmation screen now lists them as part of the report
- Fixed `claude plugin marketplace add --sparse` and `git-subdir` plugin installs failing with "transport 'http' not allowed" when the repository is served over plain http
- Fixed cloud sessions sometimes losing the earlier conversation when the session restarted while it was being compacted
- Fixed a plugin reload that overlapped the startup `--plugin-url` download corrupting the session's cached copy of the plugin archive
- Fixed `/desktop` quoting partial output when opening Claude Desktop timed out or printed too much output; the error now names the cause
- Fixed an MCP connector tool call occasionally running twice, or the connector's calls failing until restart, when its server changed which MCP protocol version it supports
- Fixed SessionStart hooks from synced plugins not running in new cloud sessions
- Fixed the transcript's "N hooks ran" summary and the verbose debug log's matched-hooks count including Claude Code's internal callbacks, so one configured hook no longer shows as two
- Fixed files Claude sends from cloud and Remote Control sessions failing when the upload finished just after the 30-second timeout; it now waits 35 seconds
- Fixed repositories added mid-session in cloud and SDK sessions not loading their skills and plugins, and loading CLAUDE.md late, after Claude changed directory
- Fixed PNG, JPEG and WebP images over 8,000 pixels on a side failing to send from a remote session; Claude now sends a scaled-down copy
- Fixed messages sent from the Claude apps with 17 to 20 attached files delivering only the first 16
- Fixed headless sessions reporting an MCP server as needing authentication after one refused call, even though later calls succeed
- macOS: Fixed Remote Control sessions started with `claude remote-control` stopping mid-turn when the Mac went to idle sleep
- Windows: Fixed interactive `claude` hanging or crashing with "Raw mode is not supported" when its input is piped or redirected; it now says why and exits (use `-p` for piped input)
- Bedrock, Vertex, Mantle: Fixed model availability checks under `CLAUDE_CODE_SKIP_*_AUTH` sending a different `Authorization` header than real requests when `ANTHROPIC_CUSTOM_HEADERS` repeats it
- Improved `/config`: settings that cycle show ‹ › and step both ways with ←/→, narrow terminals stack each value under its label, and PgUp/PgDn page the list
- Improved plugin marketplace errors to say in plain words why a marketplace was ignored or refused, and what to do
- Improved plugin listings to note when a plugin's dependencies were not installed, and updating a plugin now retries an install that did not finish
- Improved the Claude apps gateway's error when Amazon Bedrock rejects a model ID: developers now see which model is unavailable, and the gateway log names the ID that was sent
- Improved SDK sessions so a message sent with priority "now" no longer cancels a running web fetch or web search; it keeps loading in the background
- Improved `/memory`: the left and right arrow keys now flip its on/off settings, such as Auto-memory
- Improved `/skill` names typed mid-message: Claude is now told they are skills, including `disable-model-invocation` ones
- Improved the contrast of the prompt input border in light themes and of the ❯ before your earlier messages
- Improved delivery of files Claude sends from cloud sessions and Remote Control: an upload that fails on a timeout, a network error or a 502, 503 or 504 is now retried once
- Improved what Claude says when a file cannot be sent for a reason that may be temporary: it now mentions that you can ask for the file again in a few minutes
- Improved the prompt for a held message from another session to show the message between dashed lines, matching other permission prompts
- Improved MCP and other tool permission prompts to show the tool call between dashed lines, matching file edit prompts
- Improved MCP startup in headless mode: a remote server whose first connect fails transiently is now retried without waiting for the slowest server to finish connecting
- Improved files Claude sends from a remote session: large files now stream from disk instead of being read into memory, and a file over the size limit is refused with the server's limit named
- Improved the explanation Claude gives when the server refuses a file it sends from a Remote Control or cloud session, such as an oversized image
- Improved handling of large MCP tool results: less memory, smaller session files, and no extra upload to count tokens for results far over the limit
- Windows: Improved Bash tool speed by removing a subshell that ran before every command
- Changed a shell write through a repo-committed symlink onto a sensitive file or out of the working tree to name where it lands and wait for a person, on lines with a `~` target too
- Changed Opus 4.7+ and Fable to use a 1M context window by default on Bedrock, Vertex, Foundry and the Claude apps gateway, with no `[1m]` suffix (`CLAUDE_CODE_DISABLE_1M_CONTEXT=1` keeps 200K)
- Changed replies from `claude agents` to arrive as queued messages; slash commands other than `/stop` sent while a turn is running now run when it ends
- Changed whole-tool `Bash` allow rules and allowing hooks to prompt for, not run, shell writes to files Claude Code's file tools refuse outright (the Anthropic profile store, the host credentials file)
- Changed right-click paste on Windows and Linux, and middle-click paste on Linux, to happen when the button is released; moving the pointer away before releasing cancels it
- Changed MCP server `alwaysLoad: false` to defer all of that server's tools behind tool search
- Changed screen reader mode to write new or changed lines without first pausing with the cursor at the start of the line; set `CLAUDE_AX_PREPARK_MS=50` to restore the pause
- Changed automatic model switches after a flagged message to keep your current effort level instead of the new model's default
- Changed waiting permission prompts to show oldest first, so a new prompt no longer covers the one you're reading (prompts with a countdown still open on top)
- [VSCode] Added "Run in background" to a running command or sub-agent, to move it to the background and keep working
- [VSCode] Added the output of background shells and Monitors to their cards in the agent map
- [VSCode] Fixed settings dialogs blaming a timeout when Claude Code's reply was too large to confirm a save
- [VSCode] Fixed reopening a cloud session that the side bar already brought to this machine opening it again in a new tab; the side bar is shown instead
- [VSCode] Fixed the side bar's Web tab not listing cloud sessions started after the window loaded; a failed load now says "Remote server is not connected" instead of "No web sessions yet"
- [VSCode] Fixed a tab restored after a reload starting a second Claude process on a conversation the side bar already has open; it now shows the "still open somewhere else" notice
- [VSCode] Fixed tool-row file links, session-list links and two hints showing in plain text
- [VSCode] Fixed a background agent's still-running command showing as failed once the main turn ended
- [VSCode] Fixed a user's own `/usage` or `/context` command opening the extension's dialog instead of running when picked from the command menu
- [VSCode] Fixed file links in the plan preview tab doing nothing when clicked; they now open the file like links in chat replies
- [VSCode] Fixed opening a tool's input or output in an editor tab failing with "Timeout waiting after 1000ms" on remote hosts such as WSL when the tab is slow to appear
- [VSCode] Improved the Manage plugins dialog: a failed marketplace add, remove or refresh now says what went wrong
- [VSCode] Changed the Claude in Chrome "Enabled by default" switch to also connect the editor's own sessions, which still ask before browser actions
- [Cloud sessions] Fixed occasional failures to fetch from or push to GitHub when GitHub briefly refused a newly issued access token
- [Claude Tag] Fixed Claude posting a failure warning, such as a spend limit notice, in a Slack thread when a background event like GitHub activity woke it and nobody was waiting on a reply
- [Claude Tag] Fixed Claude Tag's spend limits page in admin settings leaving out recently created and private channels in organizations with many channels
- [Claude Tag] Improved Claude's task list in long Slack threads: background work no longer reposts it as a new message on its own, so people following the thread aren't notified
- [Code Review] Fixed finding comments and their "Why this was flagged" text stopping mid-sentence; they now end on a complete sentence
- [Code Review] Fixed Code Review skipping a pull request after a new push when its review had failed twice on the previous commit; it now reviews the latest commit
- [Code Review] Improved the failed-review card on a pull request whose conversation is locked: it now says the lock blocked the review and that nothing was posted or charged

## 2.1.286

- Added a count such as "2 of 5" to the permission prompt when several permission requests stack up
- Added mouse support for the "N more" rows of lists in fullscreen mode: click one to jump to that end of the list, with hover and pressed states
- Fixed several Claude Code processes and IDE extensions each opening a login browser when gcpAuthRefresh or awsAuthRefresh credentials expire
- Fixed `claude --resume` and `--continue` sometimes losing every turn after a batch of parallel tool calls when the earlier session crashed or was killed
- Fixed API 400 errors after a tool or hook returned an object, number or boolean instead of text, including in resumed sessions
- Fixed cloud sessions with very large histories never waking up because the container was stopped while the transcript was still loading
- Fixed the Claude apps gateway's spend meter pricing 1-hour prompt cache writes at the cheaper 5-minute rate, and counting only the first model call's input tokens on streamed turns that run a server-side tool such as web search
- Fixed macOS sessions still showing "Not logged in" or "Login expired" after `/login` succeeds in another Claude Code window when a leftover `~/.claude/.credentials.json` exists
- Fixed every turn failing when the Anthropic API refuses the model your default or a model alias resolves to: Claude Code now retries once on the previous model of the same tier
- Fixed Remote Control sessions (including `claude remote-control`) staying connected after your organization's policy turns Remote Control off; they now disconnect with a notice
- Fixed refusal and `--fallback-model` retries failing when the fallback model can't run fast; they now run at standard speed, with a one-time notice in interactive sessions
- Fixed headless sessions repeating the "MCP servers require authentication" reminder after a successful re-authentication when the MCP discovery cache is enabled
- Fixed `claude auth status` reporting a Console sign-in's stored API key as `claude.ai`; it now reports `api_key`, and the VS Code extension treats that session as an API key session
- Fixed `/status` listing an Anthropic profile beside an API key as if both were in effect; the profile is now marked as not in use
- Fixed Claude not being told when a file attached to a message sent over Remote Control did not arrive, and a file sometimes getting only 10 seconds for its last download try
- Fixed a Remote Control message that arrived while Claude Code was exiting being marked delivered and then never answered; it now stays queued for the session's next run
- Fixed MCP error messages showing a credential's value when "Bearer" or "Basic" came before its key name
- Fixed percent-encoded Bearer tokens being only partly masked in error messages
- Fixed redacted logs and transcripts showing a secret whose key name has an invisible character inside, such as a zero-width space
- Fixed logs and transcripts showing part of a URL password that contains punctuation such as `)`, quotes, `]`, `&` or a second `@`, or that runs past a `/` to a bracketed host such as `[::1]` in an ssh URL
- Fixed the session transcript in the zip that `/feedback` saves to disk containing invalid JSON lines after secret redaction
- Fixed MCP connectors listing no tools for up to a day after their server dropped the older MCP handshake
- Fixed a repeat MCP sign-in request from Claude replacing the pending sign-in link, which could stop that link from working
- Fixed `/usage` not crediting an MCP server for a tool call made while that server was still connecting or had only just connected, such as right after a restart
- Fixed plugins enabled on claude.ai occasionally going missing from Claude Code for a session after a transient server error
- Fixed a message typed into a running subagent showing twice in its transcript after the subagent read it
- Fixed subagent hand-back messages showing a raw task id instead of the agent's name when the subagent had no registered name
- Fixed foreground subagents sometimes missing the task-tracking tools (TaskCreate/Get/Update/List, TodoWrite) in sessions that have them enabled
- Fixed subagents spawned with worktree isolation loading the project CLAUDE.md and its imports a second time from the worktree copy on their first file read
- Fixed Workflow tool subagents being restarted from their original prompt when a connection stalled for a few minutes mid-response
- Fixed `/compact`, `/clear`, and `/rewind` typed while viewing a background agent's or teammate's transcript silently acting on the main conversation: a dialog now names the target and asks first
- Fixed background jobs showing done while waiting for your approval
- Fixed the commit attribution reminder being re-sent inside tool output when a model fallback lasts only one turn
- Fixed a click on the space between words of a collapsed row (such as "Thought for 4s") highlighting the row without expanding it in fullscreen mode
- Fixed a row with no details, such as an action row with a long name, pushing every other row's details to the right in list screens
- Fixed files with very long names not reaching a cloud session when attached to it
- Fixed plugin errors for a marketplace Claude Code refuses to load: they now say why and how to fix it instead of "not found"
- Fixed `/plugin`'s Discover tab showing a marketplace name unquoted in its "Checking … for new plugins" line when its rows already show that name in quotes
- Improved commit guidance: when your project or user skills include one named `verify`, Claude is now told to run it right before committing, except for docs-only and tests-only commits
- Improved send now (ctrl+enter) in a subagent's view: it now moves the subagent's running command to the background so your message is read right away
- Improved replies from background agents to your messages so they no longer open with a separate recap of what you said
- Improved claude.ai artifact link reads: WebFetch now asks the same questions as the Artifact tool's read (no artifact prompt while the session's network access is on, one per artifact while it is off), and an auto-mode yes no longer counts where only you can answer
- Improved fetch, skill, file read, sandbox network, Claude in Chrome, workflow script and notebook edit permission prompts to match the look of file edit prompts
- Improved Bash, PowerShell and Monitor permission prompts to show the command between dashed lines, matching file edit prompts
- Improved list scrollbars in fullscreen mode: in most lists the bar no longer shifts as the "N more" rows come and go, and it now has ↑/↓ arrows you can click or hold to scroll
- Improved the external editor (Ctrl+G): editors that take a line number now open on the line your cursor is on in the prompt
- Improved slash command suggestion responsiveness while typing when many skills or plugin commands are installed; command descriptions now match by word prefix
- Improved the output style picker: it now opens on your current style instead of Default, with each style's description on the line under its name; number keys no longer pick a style
- Improved `/hooks`: the closing line of a hook's detail screen now says "this hook" instead of "it"
- Improved the model fallback notice and the autocompact-thrashing error to say when a fallback dropped the context window from 1M to 200K tokens
- Improved responsiveness of SDK and `-p` sessions when a host re-sends an MCP server enable for a server that is already connected
- Improved the protocol page a Claude apps gateway serves at `/protocol`: it now says not to reject unknown input and matches what Claude Code sends today
- Changed prompts sent while nothing is running or queued to show in the normal text color right away instead of gray
- Changed how failed API requests are retried: one limit now covers a whole model call, so with the default retry settings a failing call sends at most 14 requests
- Changed `--bare` to connect only the MCP servers named on the command line, send the model no system reminders, and start no background tasks; under `--bare`, a shell command that reaches its timeout now stops instead of moving to the background
- Changed the send-now key (ctrl+enter) to move a skill's own shell command to the background instead of ending it
- Changed the WebFetch error for a rate-limited domain safety check to tell Claude not to retry it in a loop
- Changed plugin installs to refuse npm sources that are git repositories or folders, and to install plugin dependencies only from registry packages
- Changed list screens (`/artifacts`, `/mcp`, `/skills`, `/hooks` and others) to always line up each row's details in one column after the names
- Changed the overflow rows of lists to read "↑ N more" / "↓ N more" instead of "N more above" / "N more below"
- Changed `/hooks` to open on one list of your configured hooks grouped by event, so viewing a hook takes one Enter instead of three
- Changed the theme picker to a scrolling list that fits your terminal instead of pushing the preview off screen; number keys no longer pick a theme
- Changed `/exit`'s Remove worktree to run after Claude Code stops the servers and shells it started there, which on Windows could keep the folder from being deleted
- Changed the `claude-api` skill's Managed Agents examples to create environments with limited networking
- Removed the browser link from `/ultrareview` and `claude ultrareview` output
- Windows: Fixed `claude --bg` and the agents view refusing a folder that `claude` already trusts when its trust record was saved with different letter case
- [VSCode] Added bookmarks: save Claude's responses and keep them in view in a Bookmarks side panel
- [VSCode] Added the questions Claude asks and your answers to the conversation: after you answer a question card, a Questions row shows each question with your picks
- [VSCode] Added option previews to question cards in the chat panel: the highlighted choice's mockup or snippet shows beside or under the options
- [VSCode] Added rows under a message that open to the terminal output, browser tab, browser instructions and selected code sent with it
- [VSCode] Fixed a second copy of a conversation opening in a tab when it was already open in the side bar; the side bar now switches to it
- [VSCode] Fixed settings dialogs reporting a failed save, without re-checking, when Claude Code printed more than 1 MB of output
- [VSCode] Fixed an endless "Teleporting session…" spinner when the extension stops responding
- [VSCode] Improved the Manage plugins dialog: it says when a turned-off plugin is still on because of other settings, and explains a plugin folder clash
- [VSCode] Changed Stop and Escape to end only the current turn; background agents keep running and can be stopped one by one from the agent map
- [VSCode] Changed the "✻ Claude Code" status bar item to show in every window, so you can open Claude when no file is open
- [Cloud sessions] Fixed an answered question card or approved tool call getting no reply when the session had gone idle after Claude sent a message
- [Cloud sessions] Fixed clearing an organization environment's setup script in admin settings leaving new cloud sessions still running the old script
- [Cloud sessions] Fixed the Runner actions menu on the self-hosted environments admin page closing on its own a few seconds after it opened
- [Cloud sessions] Fixed routine runs whose cloud session never started showing as Succeeded in the Runs pane, the routine's page and the sidebar; they now show as Failed
- [Cloud sessions] Fixed clicking an audio or video file in a cloud session's Outputs card opening an empty file search instead of playing the file
- [Cloud sessions] Changed a routine's page to read "Due" with the scheduled time, instead of a next run time in the past, when a scheduled run is late and hasn't started
- [Claude Tag] Added an Add channel button to Claude Tag's spend limits page in admin settings, so a limit can be set on any channel, including a private one, from its channel ID or Slack link
- [Claude Tag] Fixed memory recall finding nothing in organizations that cannot use the default Sonnet model
- [Claude Tag] Fixed a Slack channel losing its Claude settings when an Enterprise Grid admin moves it to another workspace and the first post afterward doesn't mention Claude
- [Claude Tag] Fixed Claude in a Slack thread occasionally starting over on a fresh machine, losing work it hadn't pushed, when your reply answered a question it had just asked
- [Claude Tag] Fixed public channel names on Claude Tag's spend limits page in admin settings showing as raw Slack IDs in larger organizations
- [Claude Tag] Improved the titles of sessions started from Slack as shown on claude.ai: they now read as the words you typed, without Slack user IDs or escape codes

## 2.1.285

- Added `CLAUDE_CODE_DISABLE_WEB_FETCH` environment variable to turn off the WebFetch tool
- Added `claude --desktop` to open the Claude desktop app on the current directory, or on a session with `--continue` / `--resume <id>`
- Added `claude plugin configure <plugin>` to show a plugin's options and which are unset, or save new values read from stdin with `--values-stdin`
- Added `<server>.<key>=<value>` to `claude plugin install --config`, so a bundled `.mcpb` MCP server's own settings can be set at install time and it starts without visiting `/plugin` → Configure
- Added `allowedProviders` managed setting to limit which API providers a machine may use (Anthropic API, a custom endpoint, Bedrock, Mantle, Vertex AI, Foundry, Claude Platform on AWS, or a Cloud gateway)
- Added `CLAUDE_CODE_NONSTREAMING_TIMEOUT_RETRIES` environment variable to cap re-sends of a non-streaming fallback request that timed out
- Fixed `claude -p` with `CLAUDE_CODE_FORK_SUBAGENT=1`: a subagent's own Agent call now runs in the foreground, so the subagent gets the child's result
- Fixed plugin and marketplace installs and updates over SSH ignoring the ssh program set in `GIT_SSH` or in your git config's `core.sshCommand`
- Fixed Claude Code refusing to start when the OS denies reading the managed settings file; it now warns and starts without that file's policies. Other read errors and unparseable files stop every session
- Fixed cloud sessions that restarted after their conversation was compacted refusing the next update to an artifact the session had already read or published
- Fixed `claude plugin disable` and `enable` with a full `name@marketplace` id changing a settings entry in another letter case instead of the installed plugin's own
- Fixed files attached to a message sent over Remote Control being left out after a single failed download; a network error, timeout or server error is now retried up to twice
- Fixed switching models mid-session with a `set_model` request (such as the Agent SDK's `setModel`) leaving the new model on the built-in output-token limit and auto-compact window until restart
- Fixed redacted logs and transcripts showing part of a URL password that contains `@`, or all of it when the URL writes its `@` as `%40`
- Fixed SSH passphrase and new-host prompts from worktree and `/teleport` fetches taking over the terminal; these fetches now fail fast instead of asking
- Fixed switching off an MCP server added mid-session in SDK and `-p` sessions leaving its tools available
- Fixed `claude -p --permission-prompt-tool`: a background subagent's permission request now goes to the prompt tool instead of being auto-denied
- Fixed `claude mcp list` and `claude mcp get`, and the not-found error of `claude mcp remove`, `login` and `logout`, printing line breaks and terminal escape sequences from MCP server names and values
- Fixed sandbox auto-allow asking for approval on every run of many inline scripts (`python3 -c`, `node -e`) just because they contain `=`
- Fixed fork subagents not keeping the session's plan mode or `dontAsk` mode: a fork now runs under its parent's permission mode and cannot exit plan mode
- Fixed `claude remote-control --help` saying `--[no-]chrome` defaults to the machine's `/chrome` setting; spawned sessions keep Claude in Chrome off unless `--chrome` is passed
- Fixed background subagents in auto mode prompting a second, redundant reply after each report
- Fixed cloud session creation and `/remote-env` reading only the newest 20 of an account's environments
- Fixed Remote Control marking a message as read as soon as it arrived instead of when Claude started on it, and losing a message still queued when the terminal quit (it now arrives on the next resume)
- Fixed installing a plugin with `claude plugin install` or `/plugin` putting it into an installed plugin's cache or data folder when their ids differ only in `.`, `-`, `@` or (macOS, Windows) capitals; the install is now refused
- Fixed hooks and SDK permission callbacks seeing a missing or outdated plan on ExitPlanMode when the plan was written in the same response
- Fixed the first reply in cloud sessions arriving tens of milliseconds late, a regression in 2.1.283
- Fixed sessions that authenticate with `ANTHROPIC_AUTH_TOKEN` against the Anthropic API never loading the organization's policy
- Fixed a failed `agent()`, `parallel()` or `pipeline()` call that a workflow script awaits later, or not at all, being treated as an unhandled promise rejection, which could end a background session
- Fixed synchronous hooks hanging Claude Code while a background process the hook started (for example `some-daemon &`) kept its output open; the hook now finishes shortly after its own process exits
- Fixed WebFetch reporting a rate-limited domain safety check as a network or enterprise policy block
- Fixed the fullscreen ctrl+o transcript freezing briefly when opened on turns with hundreds of file reads or searches; tool calls still running when the transcript opens now show their results when they finish
- Fixed Amazon Bedrock mid-stream `modelTimeoutException` and `serviceUnavailableException` errors showing a raw JSON body instead of the error message
- Fixed `/autofix-pr` and `/schedule` saying the Claude GitHub App is not installed on a repository whose install status had not been checked yet
- Fixed dismissing a row (x) in `/artifacts` unlinking its file from the artifact, so publishing the same file again created a new artifact instead of updating it
- Fixed Artifact tool publishes after a conversation rewind (Esc Esc) overwriting a file's newer content that Claude had read only in the rewound turns; the publish is now refused until Claude re-reads the file
- Fixed an `Artifact` allow rule ("don't ask again") letting the Artifact tool publish a file outside the working directories without asking; add the file's folder with `--add-dir` for the rule to cover it
- Fixed `/cost` and SDK `modelUsage` reporting a turn under the wrong model when the server answered a refusal with a different fallback model than the client expected
- Fixed the Artifact tool so that publishing a page no longer lets Claude overwrite its source file without re-reading it when Claude's earlier read was cut short or the file had changed since
- Fixed auto mode skipping its classifier for Artifact tool asset uploads and reads of someone else's artifact when you had approved that artifact earlier in another permission mode
- Fixed a misleading "core.worktree is set" error from `/ultrareview` when the project folder briefly could not be read
- Fixed `/ultrareview` on macOS and Linux failing to upload the working tree from a git worktree whose per-worktree config sets `core.longpaths`
- Fixed the Artifact tool sometimes reporting a publish as a conflict with another session after retrying a temporary server error, when the first attempt had actually succeeded
- Fixed `/ultrareview` uploads including uncommitted changes to credential files whose name has a colon before the extension, such as `server:8443.key`
- Fixed a rare auth failure when two sessions recover a login refresh lock left by a crashed process at the same time
- Fixed the PowerShell tool's permission check skipping deny and ask rules, and caching that failure for later checks, when its command parser failed to start (for example when the machine was out of memory)
- Fixed `/ultrareview` uploads on macOS and Linux running slowly on some unusual file names, and their credential-file check missing file or folder names with many backup or editor marks
- Fixed a cancelled shell command or hook still starting, and running to its end, when the cancel arrived while it was being set up
- Fixed vim mode: after editing in the external editor (Ctrl+G), `x` or `r` in NORMAL mode no longer breaks a pasted-text placeholder at the end of the prompt
- Fixed responses blocked by the API's output content filter being re-sent and retried, sometimes for minutes, instead of showing the filter's error right away
- Fixed plugins silently skipping a bundled `.mcpb` MCP server that still needs configuration: `/plugin`, the install message and `claude plugin install` now say so and point to Configure
- Fixed compacting or resuming a session failing, opening without its history, or crashing when its saved transcript holds a compaction marker or loop wakeup entry with missing or malformed fields
- WSL: Fixed `/ultrareview` refusing to upload a checkout on a Linux volume when a changed file's name has a colon or ends in a dot or space
- Fixed `CLAUDE_CODE_RESUME_INTERRUPTED_TURN` re-running a turn that had ended at `--max-turns`
- Fixed sign-in that could wait forever after the browser showed success
- Windows: Fixed `/ultrareview` uploading a linked worktree of a repository rooted at your home folder in some cases
- Fixed cloud sessions reporting the uploads folder as missing before any file had been uploaded
- Fixed a reply sent from `claude agents` to a background session waiting on a permission prompt sometimes approving the pending command
- Fixed `claude attach`, `logs`, `stop`, `respawn` and `rm` starting a new session with the command name as its prompt when options came before it, such as from a shell alias
- Fixed `claude mcp list` leaving out WebSocket (`ws`) MCP servers; each is now listed with its URL and health status
- Fixed `claude mcp get` showing no Type, Command, Args, or Environment for stdio servers whose config entry omits the `type` field
- Fixed `.claude/settings.local.json` allow rules being held back outside a git repository when git's trace2 output is configured
- Fixed the `/claude-api` eval runner scaffold and report builder writing through a symlink or hard link planted at an output file
- Fixed the `/claude-api` eval runner scaffold counting responses cut off at `max_tokens` in the score averages; they are now marked truncated and counted separately
- Fixed `&nbsp;` showing as literal text in the terminal when a reply uses it to indent text, such as row labels in a markdown table
- Fixed a brief freeze (up to a second) partway through long sessions outside fullscreen mode, which came back after `/clear` or `/compact`
- Fixed an approved Edit never going through when its target is a device, such as a file symlinked to /dev/null, and the approval came from the IDE diff view or changed the edit
- Fixed a failing API request being retried up to 21 times when streaming kept failing; the non-streaming fallback now shares the request's retry budget instead of getting a fresh set of retries
- Improved Claude in Chrome: the native host now reports your computer's name, so connected browsers can be labeled by computer instead of "Browser 1" / "Browser 2"
- Improved Bedrock and Vertex AI sessions to switch to an older available model of the same tier, instead of failing, when an admin removes access to the default model; session titles and summaries now fall back with it
- Improved plugin marketplace errors to name why a git address is refused instead of citing enterprise policy
- Improved validation of git URLs for plugins, marketplaces and the current repository's remote
- Improved Artifact tool results: they now suggest publishing in the same step as writing or editing the page, which can save a round trip
- Improved Remote Control: a `/btw` side question asked of a session hosted by an app such as Claude Desktop now sees the turn in progress, not only the last finished one
- Improved pictures Claude sends as BMP, HEIC, HEIF, AVIF or TIFF files: the Claude apps now show a preview where Claude Code can convert them
- Improved subagents in auto mode: a subagent's run now ends as soon as it hands its report back to its caller, instead of taking extra turns that reach no one
- Improved Bedrock and Vertex start-up model checks: models your account cannot use are now remembered for up to a day instead of being re-checked on every launch
- Improved Artifact tool publish results to use fewer tokens: the note on updating an artifact is shorter, and where to find your artifacts is no longer repeated after every publish
- Improved SDK liveness during a non-streaming fallback request: with partial messages on, a `ping` stream event is now sent every 30 seconds on the Anthropic API, Claude Platform on AWS and gateways
- Improved `/resume` and `claude --resume` on a session that is running in the background: they now open that session instead of refusing, and a prompt given with `claude --resume <id> "prompt"` is sent to it as its next turn
- Improved per-turn performance when many permission deny rules and MCP tools are configured
- Improved responsiveness when leaving the ctrl+o transcript view in long sessions when fullscreen rendering is off
- Improved Bedrock, Vertex and Mantle start-up model checks to send the same User-Agent, x-app and session ID headers as regular requests
- Changed MCP tools so a tool that sets its own `_meta['anthropic/alwaysLoad']` to false stays deferred when its `--mcp-config`, Agent SDK or plugin server is set to `alwaysLoad`
- Changed background Bash and PowerShell commands to stop after a time limit (their `timeout` with `run_in_background`, default 30 min, max 2 h); Claude is notified when one is stopped
- Changed Code Review's pull request reviews and `/ultrareview` to run when `disableWorkflows` is on, unless the machine running the review has it set by its own administrator (MDM or the managed-settings file)
- Changed sessions behind a custom `ANTHROPIC_BASE_URL` to use the 1M context window of models that have one (Opus 4.7+, Sonnet 5+, Fable); run `/autocompact 200k` if your gateway stops at 200K
- Changed Team and Enterprise sessions, and sessions whose sign-in plan Claude Code can't determine, to withhold WebFetch until the organization policy loads if it couldn't be loaded at startup
- Changed /memory so that Auto-memory can no longer be turned on from a background session or from a session one of Claude Code's own tools started; turning it off there still works
- Changed the one-time offer to make auto mode your default permission mode to also show on third-party providers and with telemetry off, when your user settings default to another mode
- Changed `claude -p` and Python Agent SDK sessions on third-party providers or with telemetry off to start in auto mode when no permission mode is configured, like interactive sessions; `--permission-mode` still overrides it
- Changed Bedrock, Mantle and Claude Platform on AWS requests to a base URL with a non-default port to include the port in the SigV4-signed Host header
- Changed the MCP server name `widgets` to be reserved in cloud sessions and on self-hosted runners: your own server under it, or a close spelling such as `widgets_`, no longer loads, so rename it
- Changed `/ultrareview` on macOS and Linux to leave symbolic refs out when uploading a local checkout; a checkout whose current branch is a symbolic ref is now refused with an explanation
- Windows: Changed project and local settings `env` to no longer set `ALLUSERSPROFILE`, `SystemDrive`, or the `CommonProgramFiles` variables; set them in user or managed settings instead
- Changed `/tasks` to fold background work Claude Code runs for itself under one "System tasks" row; press Enter on it to show those tasks
- Changed `/ultrareview` on macOS and Linux to require git 2.31 or newer to upload a local repository; checkouts made with `--separate-git-dir` are now refused instead of being uploaded with an older method
- Changed `/ultrareview` uploads on macOS and Linux to send a partial clone as a working-tree snapshot on git 2.31 or newer, instead of falling back or refusing when git's version looked too old
- Changed `/ultrareview` uploads on macOS and Linux to refuse, instead of fetching, a partial clone missing some of its working tree's files on older git versions; a clone made without `--filter` uploads
- Changed Bedrock, Vertex and Mantle start-up model checks to identify themselves as Claude Code, like other Claude Code requests
- Changed `claude mcp get` to hide the command, arguments, and environment values of stdio MCP servers provided by plugins; variable names are still shown
- Changed `/claude-api` so it can no longer be run from Remote Control clients
- Changed `/config chrome=true` to direct you to the /config panel instead of enabling Claude in Chrome by default; `/config chrome=false` still turns it off when it was on
- Changed sandbox settings so project settings cannot widen or turn off an admin-required sandbox, replace the proxy behind a managed deny list, extend a strict allowlist, or reopen managed read-denies
- [VSCode] Added a note under a restored tab's last message when a window reload interrupted it and no reply will follow
- [VSCode] Added a plugin options form to Manage plugins: installing a plugin that has options asks for the unset ones, and a gear on its row changes them later
- [VSCode] Added an on-demand diagnostics tool so Claude in the panel can read the Problems panel's current errors and warnings at any time, not only right after it edits a file
- [VSCode] Fixed pressing Enter after typing a slash command running an unrelated menu item picked by fuzzy match, or doing nothing
- [VSCode] Fixed an open agent transcript losing the agent's newer messages during a long session
- [VSCode] Fixed a message that quotes a Claude Code or IDE tag losing the rest of its text in the chat
- [VSCode] Fixed a message sent while Claude was working disappearing from the conversation after the session was reopened
- [VSCode] Fixed the session list's Web tab showing the previous account's sessions after an account switch
- [VSCode] Fixed restored tabs re-running an interrupted turn when VS Code was started with `CLAUDE_CODE_RESUME_INTERRUPTED_TURN` set, even with Continue After Reload off
- [VSCode] Fixed Escape stopping the running turn instead of closing the command menu after clicking one of its rows
- [VSCode] Fixed opening Past conversations replacing a live conversation with its saved copy
- [VSCode] Fixed a Claude tab reloaded after an extension restart staying blank instead of saying how to recover
- [VSCode] Fixed opening a conversation that is already open in another window or app starting a second copy of it without warning; it now asks first
- [VSCode] Fixed a hook's reason for blocking or stopping a prompt disappearing after a window reload
- [VSCode] Fixed tabs stuck on a conversation that can't be resumed: the error now says so and offers to start a new conversation
- [VSCode] Fixed every file Read, Write and Edit stalling for ten minutes and then being skipped when the editor stops responding to the extension's automatic save before the tool runs
- [VSCode] Fixed the agent map labeling a sub-agent with the session's model instead of the model it actually ran on (e.g. under `CLAUDE_CODE_SUBAGENT_MODEL_FORCE` or an agent's own `model`)
- [VSCode] Fixed uninstalling a plugin from the Manage plugins dialog, which removed the wrong installation or failed for a plugin installed for the project
- [VSCode] Fixed sign-in staying on the authorization-code step after going back and choosing the same sign-in method again
- [VSCode] Fixed the chat panel stalling when a long session trims its oldest rows
- [VSCode] Fixed the conversation disappearing from a session when many agents run
- [VSCode] Fixed the editor tab keeping an old name after a session was renamed with /rename, by a SessionStart hook, or on claude.ai
- [VSCode] Fixed the agent map's transcript view leaving out messages sent to a running agent
- [VSCode] Improved the Manage plugins dialog: a failed plugin action now opens a popup that explains it and, where there is one, offers the fix
- [VSCode] Changed the Manage plugins dialog to ask before removing a marketplace or turning off a plugin that your project's shared `.claude/settings.json` turns on
- [Cloud sessions] Fixed Run now on a routine showing internal error text when the run is refused before it starts; it now shows the same explanation as the routine's failure notification
- [Cloud sessions] Changed `MCP_DISCOVERY_CACHE=1`, when set in your cloud environment's variables rather than a settings file, to reuse your connectors' tool lists after a session restart; other MCP servers are no longer cached and connect at startup
- [Claude Tag] Added direct messages with Claude for members on an Enterprise plan Standard or Usage-Based Chat seat who also have Cowork; a seat that includes Claude Code is no longer required
- [Claude Tag] Fixed the Default model setting in admin settings and a channel's Configure page offering models your organization can't use, which made saves or new sessions fail
- [Claude Tag] Fixed the note under Claude's Slack messages saying it answered on a fallback model, and why, disappearing when Claude later edited that message
- [Code Review] Fixed the organization menu in Code Review's "Add a repository" dialog showing only a few of your GitHub organizations; it now loads more as you scroll
- [Code Review] Improved the Code Review check run to say when your repository's REVIEW.md wasn't applied, for example on a very large pull request or when REVIEW.md is a symbolic link

## 2.1.284

- Added Claude Sonnet 5.5 (`claude-sonnet-5-5`), now the default Sonnet model on the Anthropic API — 1M context, $2/$10 per Mtok with $0.20/Mtok cache reads
- Added a "Yes, but ask again next time" answer to auto mode's prompt before a read outside the working directories, so you can allow that one read and still be asked about later ones
- Added dollar amounts to the Claude apps gateway spend limit in `/usage` and the status line (for example "$271.40 / $500.00 spent this month") when the gateway runs this version or later; the status line's `rate_limits.spend_limit` also gains `used_usd`, `limit_usd` and `period`
- Added `effortSlider:decreaseEffort`, `increaseEffort` and `toggleUltracode` keybinding actions, so the `/effort` slider's arrow and Tab keys can be rebound in `keybindings.json`
- Added `/rate-limit-options` to `/help` and the command menu for claude.ai subscribers, so the usage-limit notices that mention it point to a command you can find
- Added `/mcp reconnect all` in the interactive terminal to retry every MCP server that failed to connect or needs authentication at once
- Added Claude apps gateway startup warnings when a managed policy's `availableModels` is empty, or leaves out the model Claude Code starts on without setting `model` or `enforceAvailableModels`
- Added `auth: { google: {} }` for Claude apps gateway `telemetry.forward_to` destinations, so telemetry can be exported straight to Google Cloud's OTLP endpoint using the gateway's Google Cloud credentials
- Added certificate client authentication (`private_key_jwt`) between the Claude apps gateway and its identity provider, for identity providers that issue certificate credentials instead of client secrets
- Fixed a damaged response stream showing raw errors such as "JSON Parse error" or "undefined is not an object", or writing the word "undefined" into an answer, instead of being retried or reported as an interrupted response
- Fixed an overloaded or server error arriving right after a thinking block ending the turn with an error instead of being retried
- Fixed "Prompt is too long" errors that persisted after compacting: when the compacted request is still too long, Claude Code now compacts once more, keeping less of the recent conversation
- Fixed a session whose model is unavailable, with no fallback model left, showing a bare "is currently unavailable" message (or "Something went wrong" in cloud sessions) instead of the model-unavailable notice and its Learn more link
- Fixed Agent SDK sessions crashing when a user message contains an image with a malformed `source`, and failing on every later turn after a malformed document block; a malformed image is now replaced with an explanatory note
- Fixed MCP tool calls in a resumed session failing with "No such tool available" while their server was still connecting; the call now waits up to 10 seconds for the server
- Fixed repeated calls to the plan-usage endpoint after it rate-limits or rejects your login: `/usage`, `/extra-usage` and IDE usage views now back off instead of re-asking
- Fixed `claude mcp add` reporting success when managed settings restrict MCP servers to plugins; it now refuses and says what to do, instead of saving a server that never loads
- Fixed the `/plugin` configure screen: boolean options are now a true/false choice instead of free text, number options refuse invalid input, and ←/→ change an options field instead of switching tabs
- Fixed `ANTHROPIC_FOUNDRY_RESOURCE` being interpolated into the Foundry endpoint host unvalidated; a value that is not a plain resource name is now refused
- Fixed Claude Desktop behind a Claude apps gateway offering no 1M context option: the gateway now marks each 1M-capable model for Desktop automatically
- Fixed ↓ in shell mode selecting a hidden background-tasks pill, which stopped Backspace and Ctrl+U from editing the prompt
- Fixed Bash tool failing on Windows with many plugins enabled: plugin `bin/` directories that don't exist are no longer added to PATH, and inherited entries aren't added twice
- Fixed `sparsePaths` plugin marketplaces cloning empty and replacing a working local copy on older git (before 2.39), which failed every refresh with "marketplace.json file is no longer present"
- Fixed fullscreen rendering erasing the terminal output above the session when `[` in transcript mode writes the conversation to scrollback (macOS and Linux)
- Fixed fullscreen scroll position jumping to the previous message or to the bottom when a reply finished streaming while scrolled up
- Fixed tab bars in dialogs such as `/config` and `/plugin` breaking the title and tab labels mid-word in a narrow terminal; a tab that doesn't fit now moves to the next line whole
- Fixed the `/model` picker showing "+1 model" below the list after scrolling to the last model; the count now covers only the models below the visible rows
- Fixed `/keybindings` writing Backspace and Delete bindings for a footer action that does nothing into the generated `keybindings.json`
- Fixed a rebound agent panel close key (`footer:close`) typing "x" instead of itself on the row of the agent you're viewing
- Fixed vim mode `.` not repeating text typed very fast (for example over ssh or in tmux) or pasted without bracketed paste, and leaving the prompt in INSERT mode after repeating a change with nothing typed (such as `cw` then Esc)
- Fixed vim mode leaving the cursor on an image placeholder's opening bracket after `dd` on the last line or `yy` at the end of the prompt, where `r` or `x` would break or delete the image
- Fixed a key pressed the instant the terminal regained focus answering the Remote Control enable prompt before its short safety delay restarted
- Fixed the workspace trust dialog appearing a second time after switching renderers or updating when Claude Code was started in the home directory
- Fixed rules symlinked into `.claude/rules` from outside the project being skipped without ever showing the external-imports approval prompt; a `.claude` directory symlinked from outside the project now asks for the same approval
- Fixed plugins from marketplaces, claude.ai and npm pre-approving their own tools via `allowed-tools` under managed `allowManagedPermissionRulesOnly`; only plugins from an official Anthropic source or a source that managed settings vouch for keep that pre-approval
- Fixed a failed first `claude plugin install` leaving the plugin enabled and recorded when a dependency's version range could not be met
- Fixed the debug log dropping a failed hook's stderr when the hook also wrote to stdout, and logging nothing for a failed hook with no output; failed hooks now also log their status code
- Fixed `{"decision":"block"}` returned by Elicitation and ElicitationResult hooks being ignored; it now declines the MCP elicitation, as exit code 2 does
- Fixed sessions launched without the `SendMessage` tool (such as by Claude Desktop) still being told to message other sessions with it
- Fixed a photo sent from the Claude app over Remote Control being lost when its queued message was pulled back into the terminal prompt to edit, and the cursor moving one character for a photo with no caption
- Fixed typing a message during an automatic usage-limit wait taking the wait out of the "Continue automatically at usage limit" setting's control when that turn hit the limit again
- Fixed usage-limit warnings suggesting `/upgrade` to users already on the highest Max plan; the warnings and `/upgrade` itself now point at `/usage-credits` when it is available
- Fixed the Explore subagent switching to Opus on the Claude API when the session runs a model ID Claude Code doesn't recognize, such as a custom model behind a proxy; Explore now inherits that model
- Fixed `/loop` status updates in self-paced mode often not being shown because Claude wrote them only in its reasoning; Claude now writes each update, and the outcome when the loop stops, as visible text
- Fixed `/ultrareview` failing to upload the working tree when started from a git worktree that the Claude desktop app created on macOS or Linux
- Fixed sandboxed Bash commands failing to start on Linux when the working directory is write-denied and contains a read-denied directory
- Fixed artifact database write results telling Claude that every viewer sees a write to a viewer's private `data/users/` subtree, and added a "view" level to `as_level`
- Fixed the Claude apps gateway answering `431 Request Header Fields Too Large` to every request from a sign-in whose identity provider lists many groups; it now accepts request headers up to 256 KiB
- Improved the usage-limit wait: the limit's state and the countdown with the usage-credits option now show as one block under the prompt, and limit messages no longer repeat the countdown
- Improved the "No such tool available" error for Claude in Chrome tools called without their prefix: it now names the tool to call
- Improved Monitor event rows to show what each event printed instead of repeating the description, and stopped repeating an unchanged "Waiting for N … to finish" line after every event
- Improved Workflow tool sandbox hardening for errors thrown by async script hooks
- Improved startup time and memory use by building only the parts of the settings schema that your settings files actually use
- Improved `/claude-api`: `hillclimb` no longer spends rounds on prompt rewordings too small for the eval to measure, and an extra page you ask for beside `report.html` is built as one local file that loads nothing from the network
- Improved lists such as `/tasks`, `/copy` and `/hooks`: the details after each name now line up in one column when they fit, and otherwise sit at the right edge
- Improved `claude plugin marketplace add` to say when it replaces a marketplace already added under the same name from a different source, and how to undo it
- Improved the startup refusal when managed settings require a sign-in (`forceLoginMethod` or `forceLoginOrgUUID`) and an API key, token or `apiKeyHelper` is configured: it now names the credential in use, where it is set, and how to remove it
- Improved auto-memory loading: invisible characters and tags that imitate Claude Code's own markup are neutralized in `MEMORY.md` and recalled memory notes before they reach Claude
- Improved `claude remote-control`: in a folder you haven't trusted yet, it now asks for workspace trust on the terminal instead of exiting
- Improved artifact pages: Claude writes its design plan into the page instead of the reply, and uses the name you already gave something as the page title
- Improved the Artifact tool so that when Claude is given a claude.ai chat or project link, an artifact from a chat, or an artifact id on its own, it asks for the right link or the content instead of stopping
- Changed interactive terminal and VS Code sessions to start in auto mode when no permission mode is configured, on every plan and provider; `permissions.defaultMode` still overrides it
- Changed Ultracode into its own toggle in `/effort` (Tab, or `/effort ultracode [on|off]`): it no longer forces xhigh effort and stays on at any effort level
- Changed retries after a dropped connection mid-response to share one budget with the rest of the request's retries, so a failing request gives up sooner
- Changed the notice shown when a Sonnet model's safeguards flag a message to explain why it happened and to offer editing and retrying
- Changed safety-related model switches in sessions that pin an Opus model with `ANTHROPIC_DEFAULT_OPUS_MODEL` or `modelOverrides`: on the Anthropic API, the API now picks the model to switch to for each kind of flag, not the pinned model
- Changed the non-interactive first turn to still wait up to 2s for connecting MCP servers named by `--allowedTools` or an `mcp_tool` hook, even when `CLAUDE_CODE_MCP_STARTUP_WAIT_MS` is `0`
- Changed `/recap` to decline with a short notice when it arrives relayed from a chat thread (your own included) or from a routine or webhook; typed in the terminal, the Claude apps, Remote Control, `-p` or an SDK host, it runs as before
- Changed `/artifacts` to show its filter tabs beside the title with one-word labels (All, Mine, Shared), using the same tab bar as `/config` and `/plugin`
- Changed artifact publishing to refuse a file on a network share (a `\\host\share` path or a `/net` automount) unless it is on a mapped network drive added with `--add-dir`
- [VSCode] Added an optional time above each prompt and response, with a date line where the day changes (Claude Code: Show Message Timestamps setting, off by default)
- [VSCode] Added plugin load errors and notes to the Manage plugins rows, with a popup to disable, uninstall or copy the error
- [VSCode] Added an Ultracode on/off switch under the Effort slider, replacing the slider's Ultracode stop; the model pill shows "· Ultracode" at any effort level
- [VSCode] Fixed Reload Claude from the Memory dialog restarting before an edited file was saved
- [VSCode] Fixed a restored tab opening a conversation another Claude process still has open; it now asks first
- [VSCode] Fixed Focus view sections you expanded closing on their own while a sub-agent is working or when the section's first step is trimmed from view
- [VSCode] Fixed typing `/model` and Enter printing usage text into the chat instead of opening the model selector
- [VSCode] Fixed `/feedback` on Vertex, Bedrock and Foundry being refused after you pressed Send; the report is now saved on this computer, as the terminal does
- [VSCode] Fixed sign-in waiting up to a minute for the Python extension after a window reload
- [VSCode] Fixed Claude Code tabs that stopped responding after Restart Extensions: they now reopen on their conversation
- [VSCode] Fixed a message from another agent with no recorded sender showing as raw XML in the chat
- [VSCode] Fixed messages from other agents, sessions or channels disappearing after a reload
- [VSCode] Fixed a user's own `/mcp`, `/config` or `/settings` command being shadowed by the extension's dialog
- [VSCode] Fixed Escape stopping every background agent when no turn was running
- [VSCode] Fixed plugin install links replacing a marketplace you already have that uses the same name
- [VSCode] Fixed "Prompt is too long" errors after compaction when a large text file is attached to a message
- [VSCode] Fixed chat links to files with non-ASCII characters, spaces or brackets in their path not opening
- [VSCode] Changed `CLAUDE_CONFIG_DIR` in the `claudeCode.environmentVariables` setting to apply only when it is an absolute path, and passed it to terminals that continue the chat
- [Cloud sessions] Fixed a routine's Edit and Duplicate controls saying the routine was still loading while you were offline; they now tell you you're offline
- [Claude Tag] Added model family choices such as "Opus (latest)" for a thread, a channel default or your DM, so the choice follows the newest model in that family
- [Claude Tag] Added the spend that counts toward your organization-wide limit to the analytics spend projection chart, with how much of the limit is used
- [Claude Tag] Fixed the earlier Claude in Slack app's progress card and link previews omitting the repository and Create PR button when a GitHub Enterprise host name contains an underscore
- [Claude Tag] Fixed Claude staying silent in a channel whose environment declines to start it; it now posts one notice asking you to contact an admin, and retries when @-mentioned
- [Claude Tag] Changed Claude to post its private sign-in notice at every @mention from someone who hasn't connected their Claude account, instead of going quiet after the first
- [Claude Tag] Improved "Notify members now" in admin settings: one press reaches every workspace your organization claimed in an Enterprise Grid, and more members in large workspaces
- [Claude Tag] Improved Claude's wait notice on self-hosted environments with on-demand runners: it now says whether a runner is starting, a start will be retried, or no runner will start
- [Claude Tag] Improved the error shown when adding a channel manager fails because the channel's Slack workspace can't be confirmed as connected to your organization
- [Claude Tag] Improved a channel's access lists in admin settings to show the connectors, repositories and plugins an auto-join pattern attaches, and where each comes from
- [Claude Tag] Improved adding repositories as a channel manager: when your GitHub sign-in can't confirm you're a repository admin, the page asks you to sign in with GitHub
- [Code Review] Fixed Code Review giving up without posting a finished review when an unsubmitted review under its GitHub App was open on the pull request; it now retries the post first

## 2.1.283

- Added `x-claude-code-prompt-id` to the gateway hint headers so LLM gateways can group the requests that serve one user prompt; opt in with `CLAUDE_CODE_GATEWAY_HINT_HEADERS=1`
- Added `availableModelsMatch` managed setting: with `"exact"`, an `availableModels` entry allows only the model version it names, so new releases stay blocked until listed
- Added `deniedModels` managed setting to block specific models, even when `availableModels` allows them
- Added MCP tool, WebFetch and WebSearch outputs to the `tool.output` OpenTelemetry span event when `OTEL_LOG_TOOL_CONTENT=1`
- Added `/doctor prompt-audit` (also `/checkup prompt-audit`) to audit your CLAUDE.md files, skills, agents and commands for prompting patterns written for older models
- Added click-to-expand for truncated messages from your other sessions in fullscreen mode
- Added `path` to `--plugin-dir` load-failure entries in the stream-json `system/init` `plugin_errors`, naming the directory that did not load
- Added an opt-in `load_test_mode` block to the Claude apps gateway config: requests are built and signed but not sent upstream, and clients get a canned reply, so a deployment can be load tested
- Added a `mantle` upstream provider to the Claude apps gateway for Amazon Bedrock's Mantle endpoint
- Fixed SDK sessions losing a deferred tool call or finished tool result when a turn ended early, a held approval prompt after a worker restart, and a non-streaming fallback's `result.usage`
- Fixed MCP progress notifications being discarded once a long-running tool call moved to the background; the background task now shows the latest progress
- Fixed stdio MCP servers being left running when the session ended while they were still starting
- Fixed a brief HTTP 404 from a stateless remote MCP server (for example a proxy mid-redeploy) leaving that server unusable for the rest of the session while still shown as connected
- Fixed MCP sign-in for a server with no valid URL failing with an opaque SDK error; `/mcp` no longer offers Authenticate for such servers
- Fixed the weekly Fable limit not appearing in `/usage` and the VS Code usage meters when telemetry is disabled
- Fixed `/model` accepting Sonnet 4.6 or Sonnet 5 with `[1m]` when the id carried a date or `-v1:0` suffix, in the cases where the plain id was refused
- Fixed `/model` picker showing a hardcoded Haiku version and price when `ANTHROPIC_DEFAULT_HAIKU_MODEL` pins a different model
- Fixed dynamic workflows started during a model fallback running every agent on the fallback model instead of retrying the configured model
- Fixed `DISABLE_PROMPT_CACHING_HAIKU` having no effect when Haiku is the session's main model
- Fixed `claude plugin validate` saying Claude Code accepts a plugin or marketplace name it cannot install; such names in `marketplace.json` now fail validation
- Fixed `claude plugin validate` passing plugins whose `outputStyles`, `themes`, `monitors`, or `lspServers` paths are missing or point outside the plugin directory
- Fixed `claude plugin details` showing 0 MCP servers for plugins that declare their servers in `plugin.json`
- Fixed `claude plugin marketplace remove` not saying which installed plugins it uninstalled with the marketplace; it now lists them
- Fixed `claude plugin uninstall` removing the other of two installed plugins whose ids differ only in case, with its options and secrets, when the one named had no `enabledPlugins` entry at that scope
- Fixed plugins that declare no version being silently restored at their source's newest commit, not the installed one, when their cached files were missing
- Fixed user-installed plugins and marketplaces failing to load with "cache-miss" after the home or config directory was moved, for example in bind-mounted devcontainers
- Fixed `installed_plugins.json` showing no plugins when it holds a record under an invalid plugin id; such a file loads again
- Fixed `installed_plugins.json` being rewritten, losing records, when it holds a record this version cannot read; `claude plugin` commands now name the record and say how to recover
- Fixed permission dialogs in screen-reader mode reading quoted commands and paths as if they were the dialog's own text
- Fixed `/context` not counting MCP server instructions: they now appear as their own row and count toward the total
- Fixed markdown links in the Warp terminal rendering as plain text instead of clickable hyperlinks
- Fixed `claude mcp add`, `add-json`, and `remove` reporting success when the user or local config file could not be written, for example inside a sandbox
- Fixed the first words of a reply in a cloud session sometimes appearing late instead of streaming as Claude writes them
- Fixed Claude's built-in keybindings guide saying chords time out after 1 second instead of 3, and calling `cmd` an alias of `meta`, which could produce `cmd+` shortcuts most terminals never send
- Fixed `keybindings.json` silently accepting a misspelled modifier such as `ctl+k`; it now warns in the debug log and suggests the fix
- Fixed footer hints still saying "Enter to view" after `footer:openSelected` was rebound or unbound in `keybindings.json`
- Fixed keys typed quickly together (type-ahead, key repeat, bursts over ssh or tmux) sometimes being handled against stale state
- Fixed worktree checkouts failing certificate verification (for example on Git LFS downloads) when the CA certificate is passed to git as `GIT_CONFIG_COUNT` environment pairs
- Fixed sandboxed `git` asking credential helpers to store the sandbox proxy's login, which printed "failed to store"
- Fixed managed `sandbox` settings being ignored entirely when one nested value was invalid; the invalid value now fails closed and the rest of the block still applies
- Fixed Claude's edits to its own auto-memory notes being blocked as sensitive-file writes when Claude Code was started in a subdirectory of a git repository
- Fixed Remote Control being unavailable on paid plans when telemetry is turned off with `DISABLE_TELEMETRY` or `DO_NOT_TRACK`
- Fixed the `/remote-control` menu cutting its QR-code hint mid-word in narrow terminals
- Fixed vim mode `.` dropping a Shift+Enter newline, leaving the cursor inside an accented letter, and repeating an older change after `3J` or Visual-mode `J` on the last line
- Fixed vim mode cursor placement: recalling a prompt over 10,000 characters in normal mode no longer leaves the cursor past the end, and `V` then `p` now lands on the first non-blank
- Fixed vim mode `J` joining lines with different spacing than Vim (such as a space before `)` or after a tab), and `3J` or Visual-mode `J` on the last line not moving the cursor as Vim does
- Windows: Fixed the PowerShell tool letting `cmd /c rd`, `rmdir`, `del` or `erase` delete drive roots, the home folder and other folders that `Remove-Item` refuses
- Improved the `/mcp` tool list: it shows more tools at once, scrolls with the page keys and mouse, and marks tools your organization blocked with a warning icon
- Improved MCP tool results: images returned by MCP tools are now also saved to a file, so Bash, Read and other tools can open them
- Improved `/tasks`: rows show a status icon, the name and whole facts, the title and key hints stay on screen with many tasks, and the list gains paging keys, the mouse wheel and clicks
- Improved lists in `/help`, `/hooks`, `/copy`, `/chrome`, `/memory`, `/ide`, `/release-notes`, `/rewind`, `/diff`, `/remote-env`, `/plugin` and other pickers with page keys, mouse wheel and clicks
- Improved lists beside a search box, such as `/skills` and `/artifacts`, to draw their pointer dim while the search box has the keys, so only one pointer is highlighted
- Improved the compaction spinner: its timer now starts when compaction begins and it counts the summary's tokens as they stream, replacing the percentage bar
- Improved the browser page shown after signing in to an MCP server: centered layout, dark mode, and new artwork
- Improved the Skill tool's reply when a skill belongs to a plugin that failed to load, so Claude tells you the plugin could not be loaded instead of calling the skill uninstalled
- Improved `prompt-audit` on Claude Code configuration: stale paths, stale commands and contradicting instruction files now lead the report, and thinking keywords that Claude Code documents are kept
- Improved recovery from an `installed_plugins.json` that cannot be read at all: its contents are kept in a file beside it before it is rebuilt, and `claude plugin list` names that file
- Improved artifact database reads: an ordered query that returns a full page now says it is one page and how to read the rest
- Improved first-reply latency: a pattern-compile step that ran at the end of a session's first reply now runs while the reply streams in
- Improved first-request latency by reusing the preconnected API connection
- Improved startup: `claude -p` and Claude Code Remote no longer load the interactive UI, and the auto-mode classifier's rules and the Artifact tool load on first use instead of at launch
- Improved startup for claude.ai accounts whose Artifact tool features aren't known yet, as on a first run: the prompt no longer waits up to 1.5 s to check them; the first message waits if needed
- Changed interactive sessions on third-party providers or with telemetry off to start in auto mode when no permission mode is configured; `permissions.defaultMode` still overrides it
- Changed the `/ultrareview` launch dialog to say that reviewing a local branch may upload uncommitted changes to tracked files
- Changed the `/model` picker's Opus row and the Default model's name to drop "(1M context)" where Opus already has a 1M context window; the window is unchanged
- Changed prompt suggestions in the terminal to appear less often after 20 in a row go unused; using one brings them back
- Changed `--system-prompt` and `--append-system-prompt` to accept their text and `-file` forms together; the file's text comes first
- Changed `Skill(anthropic-skills:<name>)` deny rules to also block that skill when Claude Desktop delivers it as a plugin, and `Skill(skill:<name>)` denies to match the skill's alias and display name
- Changed `/rewind` and `/diff` lists to move on the same keybinding actions as every other list (`select:*`); `messageSelector:*`/`diff:*` rebinds still work
- Changed the `/workflows` run list to size itself like other lists: half the terminal inline, and it keeps its title on screen when the prompt shows below
- Changed `claude plugin eval` to require git 2.31 or later when git is installed; a run on an older git is refused with a message naming the version
- Changed artifact watching: a watch that was armed automatically (not one you asked for) now ends after 3.5 hours with no activity; publishing or watching the artifact again re-arms it
- Self-hosted runner: Changed lifecycle hooks' git to skip a repository's Git LFS `pre-push` hook, ignore a writable system `core.hooksPath`, and not sign commits without `--configure-git`
- Self-hosted runner: Changed `GIT_SSL_CAINFO` and `GIT_SSL_NO_VERIFY` under Anthropic-managed git: the runner's own git always verifies Anthropic's git route, and warning lines say what applies where
- Reverted the 2.1.282 reservation of the `claude-ai` name: skills, commands, workflows and MCP servers' skills and prompts so named load again, and `Skill(claude-ai:*)` rules are ordinary prefix rules
- [VSCode] Fixed the permission mode indicator showing Default while the session kept running in auto or bypass mode after an automatic switch out of it failed; the switch is now retried until it lands
- [VSCode] Fixed a session teleported from the web dropping the messages sent while Claude was working
- [VSCode] Fixed a Web session staying hidden from the session list, and an empty chat opening in its place, when an older version had saved an empty local copy of it
- [VSCode] Fixed a reopened session splitting a turn at a message Claude received mid-turn, such as an automatic continuation
- [VSCode] Fixed a reloaded session showing a rewound-away turn, or only the rows before a compaction
- [VSCode] Fixed the footer's agents pill drawing its icon off-center, with the status dot against the edge, in narrow panels
- [VSCode] Fixed the chat input showing its text slightly below the cursor and selection after pasting lines that end with a line break into a long prompt
- [Cloud sessions] Improved adding a repository to a running cloud session: a private repository your GitHub account can read but not push to now attaches for reading
- [Cloud sessions] Fixed cloud sessions occasionally redoing an already-finished step, such as posting a duplicate comment or push, after recovering from a server-side restart
- [Cloud sessions] Changed new routine schedules to default to a few minutes past the hour, with a note that routines set exactly on the hour can start several minutes late
- [Claude Tag] Added a "Channels Claude can search" admin setting that limits Claude's Slack search to public channels it has been added to, set per organization, workspace or channel
- [Claude Tag] Added a Back to Slack button on the page shown after connecting your Claude account, returning you to the thread you started from
- [Claude Tag] Fixed a channel's configure page listing no connectors or plugins when the channel gets its access bundle through an attach rule; rule-attached bundles are now shown
- [Claude Tag] Fixed access-bundle repository search missing repositories on GitHub App installs that are limited to a large list of selected repositories
- [Claude Tag] Fixed Claude occasionally posting the same reply twice when a new message interrupted it mid-reply
- [Claude Tag] Fixed channel routines that stopped running in older private channels whose Slack channel ID changed, for example after a Slack Connect share
- [Claude Tag] Fixed conversations in a channel set to "Channel only" all ending when a non-guest member joined and Slack was slow to confirm their membership
- [Code Review] Fixed "@claude review" requests going silent when GitHub failed to return the pull request: the request is retried once, and a comment explains if it still fails
- [Code Review] Fixed billing for a review that stopped at its time limit with nothing verified: it now shows as incomplete, isn't charged, and is retried once

## 2.1.282

- Added a `maxProseWidth` setting that caps the width of Claude's prose in wide terminals while tables and code blocks keep the full width
- Added a startup notice, and `/status` and `claude doctor` entries, listing telemetry variables in a project's settings files that were ignored or that turned telemetry off
- Added the `allowClaudeInChromeWithManagedMcp` managed setting to let `claude --chrome` run alongside an exclusive `managed-mcp.json`; the error shown when Chrome is blocked now names it
- Added `store.readiness_grace_seconds` to the Claude apps gateway so `/readyz` can stay ready through a short Postgres outage such as a database failover
- Added a scrollbar to the `/feedback` drafts list in fullscreen mode; it appears while the mouse is over the list
- Fixed every request failing with a 400 error in conversations whose history holds web search results the API cannot decrypt (for example, from a turn answered through a third-party gateway)
- Fixed more cases of continued or resumed sessions (`--continue`, `--resume`) re-sending earlier messages in a changed form, which could make the API drop Claude's earlier reasoning
- Fixed earlier extended thinking being dropped when `/model`, `/rename`, `/artifacts` or another immediate slash command was used while Claude was working
- Fixed continued or resumed conversations losing earlier extended thinking when relaunched with a `--tools` list that leaves out a built-in tool offered earlier in the conversation
- Fixed sessions failing on every turn with an "Invalid `data` in `redacted_thinking` block" API error; Claude Code now drops the conversation's thinking blocks and retries once
- Fixed compaction failing when the summarization request is refused; it now retries on a fallback model
- Fixed a failed turn ("Effort 'xhigh' isn't available with thinking turned off") after a safety-related model switch in sessions with thinking off and effort above high
- Fixed an unanswered Fable usage-credits prompt switching models in SDK-hosted sessions such as Claude Desktop; the turn now ends instead, and Remote Control clients now see the model-switch notice
- Fixed `/model` with a full Fable model id stopping at an API error instead of opening the usage-credits prompt when the plan needs usage credits that aren't turned on yet
- Fixed requests failing for up to a minute with an "another Claude Code process is refreshing it" login error after that other process was closed or killed mid-refresh
- Fixed sessions started while another Claude Code window was refreshing the sign-in (common with several VS Code windows) not retrying their organization policy fetch
- Fixed CLAUDE.md and rules being read at startup through a repository symlink reaching macOS's `/Network` via `..` or a `/.vol`-style kernel path, or a rules link to macOS's `/home` being listed
- Fixed Bash permission rules with a mid-pattern `:*` being skipped in settings files while `--allowedTools` honored them; they now work from every source, with a startup warning on how they match
- Fixed a command approved on a restored permission prompt running twice when a remote session's worker restarted
- Fixed managed settings ignoring a mistyped value for boolean lock keys such as `disableClaudeAiConnectors` or `allowManagedPermissionRulesOnly`; the lock now applies and startup names the key
- Fixed managed `permissions`, `autoMode`, `worktree` and `attribution` settings being ignored entirely when one nested value was invalid; the rest of the block now still applies
- Fixed repository, user and `--add-dir` skills, commands and skills-directory plugin manifests pre-approving their own tools via `allowed-tools` under managed `allowManagedPermissionRulesOnly`
- Fixed safeguard block messages on Amazon Bedrock and Bedrock Mantle not showing a request ID; block messages now also show the message ID
- Vertex AI: Fixed web search not being offered for models Claude Code doesn't recognize yet, such as newly released ones
- Fixed Bash and PowerShell hiding a full disk quota behind "Exit code 1" and leaving large output files in temp
- Fixed tool input validation errors naming only an unknown, missing or mistyped parameter when other parameters in the same call were also invalid; those are now listed too
- Fixed pasted multi-line text being submitted line by line after the terminal's bracketed paste mode was reset mid-session
- Fixed the prompt's example text flashing and disappearing at startup in projects with a `SessionStart` hook
- Fixed a blank screen flashing before the first frame when starting in fullscreen mode
- Fixed garbled, misplaced rows in the non-fullscreen renderer after the screen got shorter while still taller than the terminal, e.g. deleting a prompt line while a shell command streams output
- Fixed a stale character left in the last column of a diff when a redrawn line's CJK character or emoji wrapped to the next row
- Fixed the cursor landing before the end of a prompt recalled from history when the prompt contains a tab
- Fixed the send-now hint showing ctrl+enter on terminals that send it as a newline (Windows Terminal before 1.25); it now shows ctrl+x ctrl+s there
- Fixed `claude remote-control --debug` failing with "Unknown argument: --debug", although Remote Control's own eligibility error says to run with `--debug`
- Fixed `/install-github-app` saying "cancelled" and then still pushing the branch and saving the API key secret; leaving now stops the remaining steps and reports what was already done
- Fixed /feedback, /bug and /share on Bedrock, Vertex and other third-party providers still saving the report file after you cancelled during the save
- Fixed plugin uninstall reporting success and deleting the plugin's saved options when its settings file still enabled it or could not be read; it now stops and names the file
- Fixed plugin uninstall deleting a plugin's saved options and secrets when the list of installed plugins could not be read after the removal; they are now kept and the uninstall says so
- Fixed a key typed right after `/` in `/skills` moving the skill list instead of reaching the search box
- Fixed the terminal cursor jumping from the `/skills` search box to the skill list while typing, which could hide the caret and put IME input in the wrong place
- Fixed lists with a scrollbar, such as `/skills` and `/mcp`, being two columns narrower outside fullscreen mode, where the scrollbar can never appear
- Fixed the agent panel footer wrapping onto two lines with long rebound keys, and its "Esc to collapse" hint ignoring a rebound collapse key
- Fixed a doubled ` · ` separator in the `/tasks` dialog footer when the stop-all-agents shortcut is unbound in `keybindings.json`
- Fixed artifact publishes failing when Claude gave the version a label longer than 60 characters; the label is now shortened
- Fixed screen-reader mode, quoted lists and very long lists dropping the blank lines at the top of a code block that opens a list item, directly or inside a quote
- Fixed PDF page-read error messages: paths with accented or non-Latin characters now appear readably, and a folder named like "password" or "invalid" can no longer make the error name the wrong cause
- Fixed vim mode `>>` indenting empty lines, `r` with a count longer than the line changing text, `2J` joining one line too many, and a count on the last line (`2dd`, `2>>`) shifting or deleting it
- Fixed vim mode cursor placement: after `dd`, `dj`, `dG` or a whole-line `p`/`P` it lands on the first non-blank, `yy` no longer moves it, and Esc after an emoji no longer leaves it inside the emoji
- Fixed vim mode ignoring a count typed before `.` when repeating `x`, `s`, `p`, `d` or `c`, and whole-line `p`/`P`, `o`, `O`, `J`, `>>` and `<<` acting on the wrong line when a line above wraps
- Fixed vim mode leaving the cursor past the end of a prompt recalled from history or pulled back from the queue in normal mode, so `x` did nothing
- Improved the time to resume very large sessions, including ones that were never compacted
- Improved the error shown on Windows when a session can't be resumed because its transcript file could not be read (EBADF): it now names possible causes and what to try
- Improved the Claude Desktop unknown-model error to suggest switching to a different model
- Improved rendering of unusual Unicode in permission prompts
- Improved `/artifacts`: titles line up in one column, details are dropped whole instead of cut mid-word, and the list supports PgUp/PgDn, Home/End, the mouse wheel and clicks
- Updated the `claude-api` skill: pre-output refusal billing now links to the How refusals are billed docs, mid-stream refusals bill at normal rates, and pre-output refusals count against rate limits
- Updated the `claude-api` skill to recommend `ant apply` for keeping Managed Agents resources as version-controlled files
- Changed auto mode to use the server-side classifier by default on a direct Anthropic API connection when telemetry is off (`CLAUDE_CODE_AUTO_MODE_SERVER=0` opts out)
- Changed `sandbox.excludedCommands` to ignore project and local settings entries when managed settings or `--settings` set `allowUnsandboxedCommands: false`, or managed `allowManagedDomainsOnly: true`
- Changed project and local settings to ignore OpenTelemetry variables that turn on export, set its endpoint, or capture content, like `CLAUDE_CODE_ENABLE_TELEMETRY` and `OTEL_LOG_*`
- Changed Windows/WSL managed settings so an admin policy that is present but invalid or unreadable (HKLM, `managed-settings.json`) keeps user-writable HKCU and WSL `/etc/claude-code` from applying
- Changed `Skill(anthropic-skills:*)` and `Skill(claude-ai:*)` allow rules to cover only skills synced from claude.ai, not plugins or other skills that merely use such a name
- Changed skill folders, command files and workflow commands in the `anthropic-skills` or `claude-ai` namespace to no longer load; a plugin so named still loads but yields name ties to synced skills
- Changed MCP servers configured under the name `anthropic-skills` or `claude-ai` to list no skills or prompts (their tools still work); rename the server in your MCP configuration to list them again
- Changed the `ultracode` visuals in `/effort` and the prompt input to plain styling (no ripple, border flourish or keyword glimmer) and removed the dynamic-workflows spinner tip
- Changed the Clawd mascot's feet in the start-up banner to sit under the corners of his body
- [VSCode] Fixed long replies falling behind the stream: the panel no longer re-parses the whole reply on every update
- [VSCode] Fixed the dictation mic button covering the message input's scrollbar when the input is tall enough to scroll
- [VSCode] Fixed Remote Control sessions started on this computer not opening from their Web entry in the session list; they now open the local conversation unless it's running elsewhere
- [VSCode] Fixed an editor tab's sign-in screen hanging silently after the extension host restarts; it now shows the "stopped responding" notice too
- [Cloud sessions] Added Claude GitHub App status to Settings › Connectors › GitHub: whether the app is installed and reachable for your account, plus steps to connect, install or reconnect
- [Cloud sessions] Added "Open repository" and "Open compare page" links to the repository menu of a cloud session whose repository is hosted on a Git server other than GitHub
- [Cloud sessions] Added attaching a repository from a different GitHub owner, such as a fork's upstream, to a running cloud session that already has one, including sessions started from Slack
- [Cloud sessions] Fixed the next run time shown for an hourly routine being 30 minutes off for people in half-hour-offset time zones such as India
- [Cloud sessions] Improved how quickly the Routines page and the sidebar's Scheduled list load for accounts whose past sessions scheduled many check-in reminders
- [Claude Tag] Fixed auto-join channel patterns saved for one workspace in Claude Tag admin settings being ignored on an Enterprise Grid org-wide install; Claude now joins matching new channels
- [Claude Tag] Fixed Claude not responding in an Enterprise Grid channel shared between two workspaces of one organization when the channel's Claude Tag version was saved from the other workspace
- [Claude Tag] Fixed the earlier Claude in Slack app's progress card for sessions on a GitHub Enterprise Server repository: it now names the repository and offers a working Create PR button
- [Claude Tag] Fixed Slack threads whose model has been retired falling back to another model on every reply, slower and with a fallback note each time; the thread now moves to a working model
- [Claude Tag] Fixed files Claude uploads to Slack not being able to carry a caption containing a table; captions now render with the same formatting as replies
- [Claude Tag] Fixed Claude's threads in Slack's Agents & tools view sometimes being listed under their first message instead of their name; later renames now update the list too
- [Claude Tag] Fixed removing a GitHub organization's grant from an access bundle's Repositories tab in Claude Tag admin settings failing to save after that GitHub organization was disconnected
- [Claude Tag] Fixed Claude always replying "Couldn't check this channel just now" in a channel shared with a Grid workspace it isn't added to; the notice now says which workspace needs the app
- [Claude Tag] Fixed the cost and token totals in Claude's reply footer reading many times too high after the session's cloud worker restarted
- [Claude Tag] Changed the bordered cards Claude uses in Slack replies for plans, tables and details to render wide by default instead of a narrow width
- [Claude Tag] Changed newly connected Slack workspaces to follow the current default model instead of keeping whichever model was the default when they were connected

## 2.1.281

- Added Claude apps gateway support for newer Claude Desktop keys in `desktop` policy blocks, including `blockReadsOutsideWorkingDirectories` and `disableBypassPermissionsMode`
- Added `assume_role` on Claude apps gateway Bedrock upstreams: the gateway calls Bedrock as an IAM role it assumes through STS, in another AWS account if needed, optionally one session per developer
- Added `guardrail: {id, version}` on Claude apps gateway Bedrock upstreams to apply an Amazon Bedrock guardrail to every request sent through them (set it on all Bedrock upstreams or none)
- Added `telemetry.resource_attributes` to the Claude apps gateway config, to put fixed labels on the telemetry of Claude Desktop and `/login` sessions
- Added `"attribution": false` in `settings.json` to hide all commit and PR attribution; older CLI versions skip a settings file that holds it, so keep the object form in files shared across versions
- Added MCP URL-mode elicitation on 2026-07-28 protocol connections, so servers can ask Claude Code to open a browser-based flow; no waiting dialog is left on screen when the server has no way to confirm completion
- Added MCP server checks to `claude plugin validate`: it reports `.mcp.json` entries that would be silently dropped at load, undeclared `${user_config.*}` references, and insecure URLs
- Added an auto mode recommendation to `/insights` that estimates how many permission prompts auto mode could have handled in your recent sessions
- Added a scrollbar to the `/skills`, `/mcp` and `/plugin` Installed lists in fullscreen mode, like the one `/workflows` now has: it appears while the mouse is over the list and can be clicked or dragged
- Fixed a crash ("unrecoverable interface error") that could end a session while an API request was being retried
- Fixed a turn that could retry indefinitely, ignoring `--max-turns`, when the model alternated unparseable tool calls and output-limit truncation
- Fixed resumed sessions re-sending earlier turns in a changed form (a parallel tool-call turn, an MCP tool call's input or a tool-search result while its server was still reconnecting, or a tool-search result whose loading turn was interrupted), which could make the API drop the conversation's prior reasoning
- Fixed resuming a very large session sometimes restoring only its last few messages
- Fixed a session resumed after a restart during a pending permission prompt sending a different history than before, which broke the prompt cache from that point
- Fixed resuming a session that ended during a tool call: Claude now sees the call and is told its outcome is unknown, and a manual resume no longer adds a hidden "Continue" message
- Fixed sessions with an earlier advisor result the API could no longer read failing one request every turn and repeatedly losing earlier reasoning; the history is now repaired once
- Fixed the prompt cache being lost when an MCP server disconnects mid-conversation, or is still connecting after a resume, while tool search is off (for example behind a proxy or gateway)
- Fixed responses cut short by a proxy or gateway that closes the stream cleanly being shown as complete with no warning, and tool calls running twice on duplicated stream events
- Fixed responses failing with "Content block not found" when a proxy drops a stream event mid-response; the partial response is now kept, and web search keeps results that already arrived
- Fixed an empty completed response being requested twice when the connection dropped before the stream's final event
- Fixed the stop reason being lost when a proxy sends a trailing usage-only frame
- Fixed `CLAUDE_CODE_RETRY_WATCHDOG` sessions failing on the first 5xx or dropped connection after a run of 429/529 waits, and sleeping uncapped and silently on a long `Retry-After` from a 5xx
- Fixed fast mode retrying rate-limited requests back to back when the server sent `Retry-After: 0`
- Fixed a tool that returned an oversized image leaving sibling tool calls unanswered and still running, or ending the turn with no final message
- Fixed conversations getting permanently stuck on "tool_use.name: String should have at most 200 characters" after the model called a tool by an overlong name
- Fixed tool calls failing with "Failed to get memory usage", or being reported as failed after they ran, when Claude Code cannot read its own memory usage, for example when it has run out of file descriptors
- Fixed `--input-format stream-json` sessions (Agent SDK, VS Code extension) and scheduled cloud sessions failing every turn with an error when an earlier assistant message had plain-string content
- Fixed non-interactive sessions (`-p`, Agent SDK) failing on the next turn after the directory they were started in was deleted mid-session
- Fixed headless sessions with host-side (SDK) MCP servers stalling on the first message when the host stops responding mid-handshake; remote sessions now wait a few seconds at most
- Fixed interactive startup waiting on the managed-settings network request (about 80 ms, 17+ seconds when the network is unreachable) when no MCP servers or plugins are configured
- Fixed a delay of up to two minutes before responding when reading or @-mentioning a PDF larger than 3 MB
- Fixed an interrupted Read of specific PDF pages leaving its page render running for up to two minutes
- Fixed permission dialogs and attachment checks reading a path under macOS's `/.vol`, `/.nofollow` or `/.resolve` (which can reach a network mount) before approval
- Fixed a recursive `rm` whose target is only command-substitution output, such as `rm -rf "$(pwd)"`, running unprompted in auto and `--dangerously-skip-permissions` mode; it now asks even with a Bash allow rule, unless run with `CLAUDE_CODE_DISABLE_SUBSTITUTION_RM_PROMPT=1`
- Fixed a permission rule containing a NUL byte being expanded into a wildcard match; such a rule now matches nothing
- Fixed sandbox `excludedCommands` entries not matching `git rev-parse --git-dir`, programs named like shell builtins, and commit messages containing `[WIP]` or `#` lines
- Fixed sandboxed Bash commands being unable to write to `$TMPDIR` when `CLAUDE_CODE_TMPDIR` is set
- Fixed `claude --bg` starting a background session, and running its project hooks, in a directory that had not passed the workspace trust prompt; it now asks for trust first, or exits when not run interactively
- Fixed `--setting-sources` (and SDK `settingSources`) not being forwarded to spawned sessions: teammates, `/bg`, `claude agents` sessions and `--worktree --tmux` now start with the parent's restriction
- Fixed Read, Write, Edit and NotebookEdit: a file path containing a null byte now fails that tool call with a clear error instead of ending the whole turn
- Fixed Write refusing a call that gives the file path or content twice under two parameter names with identical values
- Fixed CLAUDE.md and rules files from an `--add-dir` directory inside the working directory being sent to the model twice in headless and SDK sessions
- Fixed remote sessions staying on "needs approval" with a stale prompt after a permission prompt and a sandbox network-access prompt overlapped and both were answered
- Fixed cloud sessions not telling Claude about background agents that finished just before a worker restart
- Fixed scheduled routine and notification turns in remote sessions not receiving turn-start notices (newly available tools, MCP changes, date, todos) until after the first tool call
- Fixed scheduled tasks and `/loop` wakeups being fired again every second when their delivery failed, which could make Claude Code exit at the end of a turn
- Fixed Remote Control reporting "disabled by your organization's policy" when the org policy simply hadn't loaded yet; it now retries the fetch and says it couldn't verify
- Fixed the Artifact tool missing from Remote Control sessions that `claude remote-control` starts for you to open from Claude Desktop, claude.ai or the mobile app
- Fixed macOS credential writes dropping stored MCP OAuth tokens or deleting the keychain entry when the login keychain was locked (e.g. right after wake)
- Fixed `gcpAuthRefresh`/`awsAuthRefresh` login processes being left running (and holding their localhost callback port on Windows) when Claude Code exits or the refresh times out
- Fixed the "Not logged in · Run /login" footer and missing claude.ai connectors persisting in a session after logging in from another Claude Code process
- Fixed `mcp_tool` hooks on blocking events (PreToolUse and similar) being skipped while their MCP server was still connecting; they now wait for it, up to the MCP connect timeout
- Fixed the same MCP server being connected twice when a plugin or claude.ai connector and a configured server spell its URL differently (host letter case, default port, trailing slash)
- Fixed `MCP_CONNECTION_NONBLOCKING=0` giving up on claude.ai connectors after 1s instead of honoring `MCP_CONNECT_TIMEOUT_MS`
- Fixed `--channels` plugin entries being checked against the installed plugin's marketplace alone; the installed plugin's name must now match the entry as well
- Fixed `--plugin-dir` on a folder of plugins that also has a `.claude-plugin/marketplace.json` loading one empty plugin instead of the plugins in it
- Fixed `claude plugin uninstall` refusing to remove a project-scope plugin that isn't enabled, saying it is "enabled at project scope" while `claude plugin disable` says it is already disabled
- Fixed `claude plugin update` failing for project-scoped plugins when `--scope` is omitted — it now resolves the scope the plugin is installed at instead of assuming user
- Fixed `claude plugin validate` reporting `privacyPolicyUrl`, `supportUrl` and other listing metadata keys in plugin.json as unknown fields
- Fixed `known_marketplaces.json` recording a marketplace as refreshed when its remote could not be reached and `CLAUDE_CODE_PLUGIN_KEEP_MARKETPLACE_ON_FAILURE` kept the existing clone
- Fixed the `/plugin` Errors tab showing no confirmation after its last error is resolved
- Fixed `/plugin` starting a second uninstall or update of the same plugin when Enter was pressed again while the first was still running
- Fixed a `y` held while `/plugin` checks a marketplace source adding the marketplace the instant the "Add marketplace?" question appears, before it can be read
- Fixed `1` answering Yes in `/permissions`' delete and remove-directory confirms while the pointer is on No, which let a held `1` remove one workspace directory after another
- Fixed Alt+T and `/config` offering to turn thinking off on models that can't; thinking now stays on there, with a one-line reason in place of the switch
- Fixed `/context` total leaving out messages added since the last response; it now matches its categories and can read higher than the status line
- Fixed `/model` showing the raw API error JSON and request ID when the API refuses the picked model; it now shows the server's message and says the model was not changed
- Fixed API errors from an HTML error page (such as a proxy's 429 or 502 page) printing the page's raw markup or leaving out the HTTP status, and error messages breaking onto a second line when the server's error text ended in a newline
- Fixed /feedback, /bug and /share still sending your report after you cancelled it while it was being sent
- Fixed /feedback, /bug and /share failing every send with "Couldn't send feedback" after a Remote Control Stop arrived while the dialog was open
- Fixed `/ide` showing "No available IDEs detected" while also listing a running IDE
- Fixed the terminal being left in a broken state (crash or garbled input) when `/setup-bedrock` or `/setup-vertex` restarts Claude Code to apply new settings
- Fixed `/config` exiting when `respectGitignore` or `copyFullResponse` in `~/.claude.json` holds `null`
- Fixed the session name from /rename disappearing while Claude asks a multiple-choice question, so side-by-side sessions stay identifiable
- Fixed one-line pastes showing on their own lines in the sent message for prompts from VS Code or Remote Control and for expanded paste placeholders
- Fixed a message queued while Claude is working losing or changing the IDE selection it was written with, and queued messages not showing their selection
- Fixed pressing Shift+Tab twice quickly landing on the wrong permission mode
- Fixed Ctrl+C or Ctrl+D pressed twice quitting Claude Code instead of closing the dialog in the remaining dialogs and pickers, such as `/memory`, `/hooks`, `/mcp` (including a server's sign-in screen), `/export`, `/copy`, `/theme`, and `/teleport`'s uncommitted-changes and login prompts (where Esc also quit)
- Fixed keys that arrive in one burst of input (e.g. over Remote Control), such as an arrow key followed by Enter, `x` or `s`, acting on the previous selection: a stale effort level in `/effort` and the model picker, and the previously highlighted row in `/skills`, the background task rows under the prompt, MCP server prompts and `/install-github-app`
- Fixed `/install-github-app` updating the workflow after "Skip workflow update" was chosen, running setup twice on a repeated Enter, and ↑ on the repository step blocking a typed repository name when no repository was detected
- Fixed vim mode: `dj`/`dk`/`dG`/`dgg` and their `c`/`y` forms acting on part of a line; `1G` going to the last line; `d0`/`c0`/`y0` doing nothing; the cursor being off by one after `.` repeats an insert; and `o`/`p` on a `!`-prefixed line switching to shell mode
- Fixed vim mode `cw` on a space, an empty line, a word's last letter or a one-letter word also changing the next word; word motions stopping inside words in Hindi, Bengali and other scripts; and `.`, `p` or `P` that inserts text starting with `!` switching to shell mode, losing text or editing the wrong character
- Fixed the prompt cursor moving one character too far after an accent typed as its own key
- Fixed an extra blank line above a list item whose text starts on the line after its bullet, in screen-reader mode, quoted lists and long lists
- Fixed bulleted lists of plain numbers (like `- 316.`) showing as letters, roman numerals or the wrong numbers
- Fixed the agent panel's footer hint ignoring keys rebound in `keybindings.json`, and showing a stray ` · ` when the stop-all-agents shortcut is unbound
- Fixed the agent panel footer offering "Enter to view" and "x to stop" on the agent you are already viewing (where x types into its input), and "Enter to view" on the main row when main is already shown
- Fixed a mouse click on an agent-panel row leaving the keyboard cursor on the previously selected row
- Fixed Esc interrupting the running turn instead of deselecting the selected agent-panel row
- Fixed PgUp and PgDn doing nothing in a dialog's list (for example `/skills`) in fullscreen mode
- Fixed `/heapdump` summary saying most memory is native when it is in the JS heap snapshot
- Fixed Bash edit-diff snapshot directories piling up in the temp folder: abandoned ones are now deleted right away and the rest when Claude Code exits
- Fixed /workflows moving the pointer to a different run, and `x` stopping it, when a new run started while the list was open
- Fixed the selected tab in tabbed dialogs (`/config`, `/plugin`, `/permissions`) showing no highlight while the tab bar has focus when color is off (`NO_COLOR`)
- Fixed the mouse wheel over the `/plugin` Installed list scrolling the pane behind it instead of the list
- Fixed the hover highlight lingering on a list row in fullscreen mode after scrolling or filtering moved it away from the mouse
- Fixed long list rows, such as in the /remote-control menu, wrapping onto a second line in narrow terminals; they're now cut with …
- Fixed `/hooks` and `/mcp` detail views printing a long value over the row below it in narrow terminals
- Fixed lists such as a skill's state options in `/plugin` not being answerable by typing a number in screen-reader mode
- Windows: Fixed Bash commands that write to `$TMPDIR/…` failing with "Permission denied"
- Windows: Fixed a race in which Claude Code sessions updating at the same moment could delete each other's `claude.exe` backup, which could leave no `claude.exe` behind
- Improved Claude Desktop sign-in and usage-limit error messages to point at the app instead of terminal commands
- Improved startup: managed settings and policy fetches no longer retry requests that can never succeed
- Improved interactive startup time: git reads, startup telemetry and the Bedrock/Vertex model-upgrade checks no longer run before the first frame
- Improved the time to resume long sessions that read many files; the restored file cache now matches the files as they were read
- Improved the time to resume very long sessions that have been compacted, most noticeably through the Agent SDK and Claude Desktop
- Improved "Prompt is too long" recovery in sessions dominated by one very large first prompt: that prompt is now summarized on its own instead of being left out of the summary
- Improved auto mode after resuming a session in a new process: the permission classifier can now reuse its earlier prompt cache instead of rewriting it
- Improved the auto mode denial message so Claude treats a denial as covering the outcome, not only the exact command
- Improved the dangerous-rm check to also flag a removal at a shell variable followed by a top-level directory name, at a variable derived from the working directory, or at a backslash-only target
- Improved sandbox guidance on macOS: when a local dev server can't bind a port, Claude now points to `sandbox.network.allowLocalBinding`
- Improved `--agents` to accept the path to a JSON file (with `-p`) as well as inline JSON, and to allow an empty `prompt`
- Improved `/batch` to run where a WorktreeCreate hook provides the agent worktrees, not only inside a git repository
- Improved plugin hook-failure errors to name the offending plugin, and added a `claude plugin validate` warning when a shell-form hook leaves `${CLAUDE_PLUGIN_ROOT}` unquoted (it breaks on plugin paths with spaces)
- Improved the `/` menu, `/skills`, `/context` and the `/plugin` Installed list to show skills synced from claude.ai by their short name when no other command uses it, not `anthropic-skills:<name>`
- Improved `/deep-research` reliability on long research briefs by removing unused required fields from the scope step's output
- Improved the writing in published artifact pages: the bundled artifact-design skill now asks Claude for plain, direct prose
- Improved artifact publishing on slow connections: large page uploads are now sent compressed
- Improved the large CLAUDE.md startup notice to also count instruction files together, so many mid-sized files and @-imports are caught
- Improved debug logs to name settings `env` variables ignored because the session's launch environment already sets them
- Improved keyboard navigation in tabbed dialogs such as `/permissions` and `/usage`: ↑/↓ move focus between the tab row and the content, and a list responds to keys only while it has focus
- Improved `/help` and `/sandbox`: ←/→ and Tab switch tabs from inside a tab's list, and ↓ on an empty Custom commands tab in `/help` no longer leaves the keys stuck until Esc
- Improved `/install-github-app`, `/desktop`, the `/permissions` auto mode environment prompts, and the `/plugin` "Add marketplace?" and "Run this command?" prompts: they now use the standard dialog frame with key hints, and Ctrl+C or Ctrl+D cancels them on the second press like other dialogs
- Improved the `/workflows` and `/mcp` lists: they page (PgUp/PgDn, Home/End) and take j/k and the mouse like other lists, their arrows follow `select:previous`/`select:next` rebinds, and `x` in `/workflows` stops the run the pointer is on
- Improved the `/plugin` plugin and marketplace details menus and the `/remote-control` already-connected menu: they now support Home/End and clicking a row
- Improved the background workflow row below the prompt: it now shows the name, a progress bar, the agent count on wide terminals, elapsed time, total tokens, and the large-workflow warning
- Improved the /plugin Installed list: rows now line up in columns (status, name, type, details) across every section
- Improved `/skills`: each row now leads with the skill's name, with ✔ or ◯ alone showing on or off, and stays on one line in narrow terminals
- Improved narrow list rows (`/skills`, `/workflows`, `/feedback`): a name keeps 20 columns beside its first detail, and details are shown whole or not at all
- Improved `/diff`: a scrollbar shows where you are in a long list of changed files, and long paths no longer wrap their rows
- Improved `/hooks`: a hook's detail screen now says what kind of hook it is and where to change it, instead of always pointing at settings.json, and the hooks-disabled, safe mode and managed-hooks-only notices each say what is happening in one plain sentence
- Improved screen-reader output in `/mcp`: a disabled server is read as "off" instead of "pending"
- Improved the Remote Control confirmation: its options are briefly inactive again after the terminal window regains focus, so a key pressed while switching back cannot answer it
- Changed send now (ctrl+enter or ctrl+x ctrl+s) to move running tools to the background instead of cancelling the turn
- Changed auto mode so that, where its classifier review runs server-side, read-only and sandboxed shell commands also wait for that review and are blocked when it flags them
- Changed `CLAUDE_CODE_AUTO_MODE_SERVER` to also apply on a direct Anthropic API connection: `0` opts out of the server-side auto mode classifier (the local classifier then counts toward usage), `1` opts in
- Changed the dangerous `rm` prompt in `--dangerously-skip-permissions` and auto mode to wait 2 minutes for an answer, then deny the command with a rewrite hint so unattended sessions keep going (`CLAUDE_CODE_DISABLE_DANGEROUS_RM_TIMEOUT=1` turns this off)
- Changed AGENTS.md support to also work on Amazon Bedrock, Google Vertex AI, Microsoft Foundry, LLM gateways, and sessions with telemetry disabled
- Changed Claude apps gateway to refuse to start when a `managedMcpServers` entry's `envHelper` path starts with `\??\` or `/??/`, a path form current Claude Desktop refuses to run
- Changed self-hosted runners to pass system prompts to Claude Code as private files instead of command-line text, so large prompts no longer fail the launch; a wrapper or `command` hook that appends `--system-prompt` or `--append-system-prompt` must switch to `--system-prompt-file` or `--append-system-prompt-file`
- Changed queued messages to show in the conversation above the spinner instead of under it
- Changed the session artifact links under the prompt into one footer pill (`⧉ name` or `⧉ N`) that opens `/artifacts`, which now lists this session's artifacts first
- Changed the Artifact tool to let Claude load scripts from unpkg.com in artifact pages
- Changed hovering a list row in fullscreen mode, including in `/config`, to tint the row instead of drawing a second ❯ pointer beside the focused row's
- Changed /mcp: each server's row now starts with its status icon and name, says its state once, and in a narrow terminal drops trailing facts like "managed" before shortening the name
- Changed /workflows: each run's row leads with its status icon and elapsed time, and a narrow terminal keeps the run's name and time, dropping the agent and token counts first
- Changed Remote Control attachment downloads to reuse connections and to skip files already downloaded in the session
- Changed MCP resource lists (the resource list tool and @-mention suggestions) to skip MCP Apps UI resources; reading one by URI still works
- Changed `claude plugin uninstall --json` and the /plugin dialog to say a plugin's data was kept when its folder stays because another installed plugin uses it or install records cannot be read
- Changed the background tasks list (`/tasks`): pressing `x` on a running `/ultrareview` now asks for confirmation before stopping the review
- Removed the leftover "(removed)" `/agents` entry from the command menu and `/help`; typing `/agents` still explains where the wizard went
- [VSCode] Added a Continue/Stop prompt in the VS Code and JetBrains panels when auto mode falls back to billed classifier requests, replacing the unanswerable warning line
- [VSCode] Fixed opening a Web session with no messages saving an empty local copy that could not be resumed; an error now says where to continue it
- [VSCode] Fixed a claude.ai/code session opening empty or with only part of its conversation, with no error, when the server failed to return its history, part of it failed to load, or a network sign-in page answered in its place; it now shows an error and can be opened again
- [VSCode] Fixed conversations in editor tabs hanging silently after the extension host restarts; the tab now tells you to reopen it from the session list
- [VSCode] Fixed Claude attaching option previews to multiple-choice questions in the chat panel, where the question card never shows them
- [VSCode] Fixed the session manager's cost and usage block wrapping mid-text on a narrow side bar, and showing totals from a previous login after an account switch
- [Claude Code on the web] Added a Fast mode switch to the composer's model menu in cloud sessions, shown when your plan includes fast mode and the selected model supports it
- [Claude Code on the web] Added a settings shortcut on the GitHub setup tip and a "Troubleshoot GitHub connection" link in the repository pickers, both opening your GitHub connection page
- [Claude Code on the web] Fixed routines with a GitHub trigger for a pull request being converted to draft never firing; they now start a run when the pull request is converted
- [Claude Code on the web] Fixed cloud sessions on a repository that isn't hosted on GitHub showing a Create PR button that could never work; the button is now hidden there
- [Claude Code on the web] Fixed the GitHub setup tip on claude.ai/code covering the repository picker's search box and rows while the picker is open; it now steps aside until the picker closes
- [Claude Code on the web] Improved the file card shown when a cloud session can't open a file: it now says whether the file no longer exists or the session's permission settings block reading it
- [Claude Tag] Added a short line in the Slack thread after someone presses Stop, naming who stopped Claude's response and saying to mention @Claude to continue
- [Claude Tag] Fixed Slack channels where Claude could permanently stop responding to replies inside threads; affected channels now recover on their own with the next new message to Claude
- [Claude Tag] Fixed Claude resuming a stopped request after you press Stop in Slack, for example when a check-in fired or a background task ended; messages sent mid-response are now read
- [Claude Tag] Fixed Slack replies arriving many minutes late, or never, after Claude's session crashed mid-task, such as on a failed setup script; it now restarts on its own within minutes
- [Claude Tag] Fixed Claude in Slack promising an automatic restart, then failing generically, when a session's configuration is too large to start; the thread now says why and how to retry
- [Claude Tag] Fixed very long Slack threads: Claude could silently withhold a reply after judging it against weeks-old messages, and a restart deep into the thread could lose recent context
- [Claude Tag] Fixed Claude answering every mention with "Couldn't check this channel just now" in a Slack channel moved from Enterprise Grid org-wide sharing into a single workspace
- [Claude Tag] Fixed very large Enterprise Grid workspaces reached mostly through channels shared across workspaces getting "Couldn't check this channel" again after a quiet hour
- [Claude Tag] Fixed a Slack request blocked by your organization's inference hook showing a generic retry notice; the thread now shows the hook's deny message and Claude doesn't retry
- [Claude Tag] Fixed Claude in Slack offering to switch to models your organization can't use; it now lists and offers only models the switch will actually accept
- [Claude Tag] Fixed requests to DynamoDB and Kinesis account-based endpoints failing to authenticate when sent through an AWS connection in Claude Tag
- [Claude Tag] Fixed the Plugins sections in Claude Tag admin settings failing to load for organization admins and listing attached plugins as raw IDs; they now load and show each plugin's name
- [Claude Tag] Changed the routine list Claude gives when asked in a Slack thread to show that thread's own scheduled tasks by default instead of every routine in the channel
- [Code Review] Fixed a pull request getting no review when its reviewed commit was force-pushed away while a failed review was being retried in a repository not set to review every push

## 2.1.280

- Added Claude Opus 5.5 (`claude-opus-5-5`), now the default Opus model — 1M context, $4/$20 per Mtok with $0.20/Mtok cache reads
- Added mouse support to more lists in fullscreen mode: the wheel scrolls the `/skills` list, and a skill's state options in `/plugin` can be clicked
- Added `CLAUDE_CODE_MAX_MCP_DESCRIPTION_LENGTH` to change the 2,048-character cap on MCP tool descriptions and server instructions for every MCP server in the session
- Added hook output sizes and the number of oversized outputs saved to a file to the `hook_execution_complete` OpenTelemetry event
- Fixed writes through a symlinked path being judged by their in-tree spelling: the prompt names where the write lands, and `acceptEdits`, allow rules and auto mode no longer approve one landing outside
- Fixed auto mode retrying an action over and over when a safety check declined to review it; the action is now denied once, noting that retrying won't help
- Fixed auto mode denying actions over and over without pause when a safety check gave no answer; retries now back off, and the turn stops with a message after ten in a row
- Fixed Write calls failing validation when a model sends `path`, `file_text`, `file_content` or a stray `description` instead of `file_path` and `content`
- Fixed Ctrl+C or Ctrl+D pressed twice in most dialogs (`/model`, `/effort`, `/config`, `/status`, `/usage`, `/plugin`, `/sandbox`, `/permissions`, `/artifacts`, `/mobile`, `/login`, `/upgrade`, `/usage-credits`, `/install-github-app`, `/setup-bedrock`, `/setup-vertex`) quitting Claude Code instead of closing the dialog
- Fixed a click that only brought the terminal window to the front also triggering the item under the pointer — in search pickers, tab bars, agent/workflow rows, slash-command links and suggestion dropdowns
- Fixed a stray `n` closing dialogs and a stray `y` confirming them; Enter and Esc accept and cancel (bind `y`/`n` to `confirm:yes`/`confirm:no` in `keybindings.json` to restore)
- Fixed text fields in dialogs losing a typed letter, digit or Space to a keybinding on that key
- Fixed the prompt line staying scrambled on Windows terminals after invisible characters were removed on Enter; the screen is now repainted so you review the exact text that will be sent
- Fixed the invisible-character cleanup removing the zero-width non-joiner that Persian and Arabic text uses to attach a suffix to a Latin word or number, such as the plural of "PDF"
- Fixed voice dictation not stopping on Ctrl+C (the prompt cleared but the microphone kept recording), Esc not cancelling while a transcript was processing, and held Space starting dictation from the transcript view and vim NORMAL mode
- Fixed a model switch made from a host app (Claude Desktop, VS Code, SDK) while Claude is working causing a prompt-cache miss on the next prompt
- Fixed resumed fork subagents rebuilding their tool list instead of re-sending the one they first used, which broke prompt caching for that agent
- Fixed subagent hand-back messages showing an internal provenance preamble when expanded outside verbose mode
- Fixed `installed_plugins.json` keeping the install-time commit after updating a plugin from a GitHub repository or git URL that tracks a branch or tag
- Fixed skills in `~/.claude/skills/` being moved to `~/.claude/skills/.trash/` when a `manifest.json` in that folder listed their names
- Fixed the session feedback survey showing no hover highlight on light and ANSI themes
- Fixed `/workflows` briefly showing a one-row list before opening the only run
- Fixed the mouse wheel not scrolling selection lists with hidden options (such as `/model` and `/permissions`) in fullscreen mode
- Fixed a skill you switched off showing the same red ✘ as a plugin that failed to load in `/plugin` and `/skills`; off now shows a dim ◯
- Fixed multi-select option descriptions being indented under the option number instead of under the label
- Fixed the search box in `/plugin`, `/skills` and `/mcp` losing its right border in fullscreen mode
- Fixed `/mcp` showing △ in the server list but ⚠ in the detail view for the same server; the list, detail views and `/plugin` now all show ⚠
- Fixed Home and End doing nothing in the `/config` settings list and in selection lists such as `/model`, `/memory` and permission prompts
- Fixed PgUp/PgDn in the `/skills` menu wrapping past the first or last skill instead of stopping there
- Fixed Tab silently changing the selected setting's value in the `/config` list; it now does nothing there
- Fixed conversations failing on every turn with a "role 'system' must precede an 'assistant' message" API error
- Fixed conversations with the advisor on failing every turn with API Error 400 "Input tag 'advisor_20260301'" behind a proxy or gateway that doesn't support it; the request now retries without it
- Fixed a session failing on every turn and `/compact` when its saved history held a malformed notice about MCP tools that could not be loaded
- Fixed a crash when resuming a session whose saved transcript holds a malformed system message or a memory-saved notice without its file list
- Fixed one cause of long-running fullscreen sessions exiting with "Claude Code exited after an unrecoverable interface error": a damaged cached message list is now rebuilt
- Fixed Claude Code hanging when a settings file, or a file it re-reads after an edit, is replaced by a named pipe mid-read
- Fixed `/config` crashing and some on/off preferences being misread when a preference that has moved to `settings.json` still holds a value like `null` or `"false"` in `~/.claude.json`
- Fixed resuming a session with unfinished background agents, shells or workflows starting a model turn on its own before you typed anything
- Fixed messages sent to a background subagent being silently lost in headless and SDK sessions when the subagent was finishing its turn
- Fixed a finished subagent's report being lost when the conversation that launched it was compacted before the report was read
- Fixed background subagents being unable to use the LSP tool when an LSP plugin is active
- Fixed background shell tasks reporting benign non-zero exits (e.g. grep with no matches) as failures
- Fixed background sessions (`claude --bg`) being unable to run git, hooks, plugins and other helper programs when an environment variable handed to the session contained a NUL character
- Fixed Ctrl+C needing three or four presses to exit while background subagents are running; two presses now exit
- Fixed IDE selection being dropped when a sent prompt comes back into the input, such as pressing Esc to edit it, rewinding to it, or pressing Esc while startup hooks run
- Fixed a `!` shell-mode prompt stashed with Ctrl+S coming back as a plain prompt when restored, and `/` listing file paths right after stashing one
- Fixed `claude agents` showing a blank, unresponsive screen instead of an error when the temp directory is full, not writable or owned by another user
- Fixed an MCP server re-added under the same name after `claude mcp remove` still showing as needing authentication instead of reconnecting
- Fixed background plugin marketplace auto-update ignoring git credential helpers, so private-repo marketplaces were re-cloned every run or never updated
- Fixed `claude plugin update` clearing a plugin's recorded commit and moving it to version "unknown" when the official marketplace's snapshot file is a link or too large
- Fixed the Artifact tool silently disappearing when your organization's policy can't be loaded (for example behind a web proxy); Claude now says what's blocking it
- Fixed artifact republishes silently resetting stored database access rules or dropping the viewer profile scope when that capability was re-sent without them; they are now refused
- Fixed `/ultrareview` reporting a stopped cloud review as completed or as an error to retry, and waiting out the full timeout when its session was deleted or the signed-in account changed
- Fixed the Claude app showing a missing or stale context usage figure for Remote Control and cloud sessions right after /compact or /clear
- Fixed the Claude app's diff view for Remote Control and cloud sessions dropping a branch's committed files whenever there are also uncommitted changes
- Fixed cloud and self-hosted runner sessions failing with "Authentication failed" after waiting out a long overload during which the session's access token was rotated
- Fixed memory write conflicts in Cowork sessions showing Claude only the start and end of a memory file over about 10,800 characters, so the retried write dropped the middle
- Self-hosted runner: Fixed lifecycle-hook commits failing to sign under `--configure-git`
- Windows: Fixed background cleanup deleting a directory symlink or junction used to relocate `~/.claude/session-env`, `image-cache` or another cleaned-up folder
- Self-hosted runner: Fixed a turn that ended right at a `--retire-at` release losing its finished signal; the runner now briefly waits for the turn to be reported before stopping the session
- Reverted `ctrl+l` / `cmd+k` in fullscreen mode clearing the transcript view (added in 2.1.260); they redraw the screen again
- Improved `/permissions`: focus returns to the rule list after viewing, adding or deleting a rule, and the delete-rule and remove-directory confirmations now default to No
- Improved `/permissions` tab navigation: ←/→ and Tab pressed in a rule list now switch tabs without moving focus to the tab bar
- Improved `/cost` cache-miss causes to name thinking mode and thinking display changes
- Improved the Artifact tool so that when Claude cannot read an artifact link it was given, it tells the user before continuing
- Improved `/install-github-app`: the GitHub CLI check and repository selection steps now show "Esc to cancel"
- Improved the `/artifacts` and `/workflows` lists: a scrollbar at the right edge shows how much of a long list is hidden and where you are in it
- Improved the workflow progress tree: running agents and phases now show a dim dot instead of ⟳
- Improved `/plugin`'s Add Marketplace form in fullscreen: it no longer draws a box inside the pane, and its text and key hints line up with the rest of `/plugin`
- Improved the `/workflows` detail view in fullscreen: it no longer draws a second horizontal rule under the pane's divider
- Improved code blocks that don't name a language: they are now colored like inline code, so commands stand out from the surrounding text
- Improved `/btw` asked while a tool is still running: the side question now knows that call is in progress instead of reading it as a failed one
- Improved the UserPromptSubmit hook timeout notice and the debug log to name which hook command timed out
- Improved `@` file suggestions: a file whose name contains the query now ranks above one that only matches across its folder names
- Improved artifact pages: no Print buttons, confirm dialogs or device features the viewer blocks, email and phone details shown as text, and dark mode that reaches form controls and scrollbars
- Improved `/ultrareview` uploads: renamed copies of key files, such as `id_rsa copy` or `kubeconfig (1).yaml`, now also stay on your machine
- Improved the cross-session messaging startup warning to explain that `--debug-file` writes a debug log to a path you choose
- Changed the default model on Pro and Team Standard plans from Sonnet to Opus, matching Max, Team Premium, and Enterprise
- Changed an effort level saved before `/effort` became per-model to no longer apply to newly released models such as Opus 5.5; they start at their default until you pick a level
- Changed Opus 4.7, Opus 4.8 and Fable 5 to stop holding their launch-default effort over `/effort` in `-p` or the Agent SDK, a project, managed or `--settings` `effortLevel`, or a per-model level
- Changed `/autocompact`'s footer hint to name ←/→, the keys that adjust other ordered values
- Changed `/fast`'s footer to name Space as the toggle key
- Self-hosted runner: Changed git in lifecycle hooks to ignore hook folders and programs named in the runner's shared git files; local-path and `git://` remotes there now need `GIT_ALLOW_PROTOCOL`
- Changed plugin marketplaces whose name imitates a reserved marketplace name to be refused when added, and to stop loading if one was already added
- Changed `PermissionRequest` hooks: an agent-type hook no longer runs there, since its answer could never allow or deny the request; it now shows an error pointing to command or http hooks
- [VSCode] Added a Status dialog, with a typed `/status`, showing the session's version, account, model and server details
- [VSCode] Added a Sandbox dialog for the sandbox mode, the unsandboxed fallback and excluded commands, opened from the panel menu or by typing `/sandbox`
- [VSCode] Added a Claude in Chrome dialog (extension status, the install, reconnect and permissions pages, the enabled-by-default setting), opened from the panel menu or by typing `/chrome`
- [VSCode] Added Export conversation, with a typed `/export`, to copy or save the conversation as plain text
- [VSCode] Added each skill's source, token estimate and on/off state to the Slash commands dialog, with a click to change the state, and a typed `/skills` that opens it
- [VSCode] Added a typed `/plan` that switches to plan mode, sends a first planning prompt, or shows the session's plan
- [VSCode] Improved pasted-text handling in the chat box: a paste over 800 characters or over 2 line breaks is now marked so Claude can tell it from what you typed
- [VSCode] Improved prompt handling in the chat box: invisible Unicode formatting and tag characters are removed from pasted text with a notice, and from anything else before it is sent
- [VSCode] Changed "Open in New Tab" to open Claude beside the editor group you are working in rather than after the last group
- [VSCode] Fixed the effort chip showing a stale saved effort level instead of the level the session runs at
- [VSCode] Fixed Claude Code never starting when the Python extension hangs while activating; it now starts after 60 seconds without the Python environment
- [VSCode] Fixed the plan approval card never offering auto mode: when auto mode is available, its first option is now "Yes, and use auto mode", as in the terminal
- [VSCode] Fixed arrow-key navigation in the session list stopping after archiving or unarchiving a session from the keyboard
- [VSCode] Fixed paste marker lines showing in your own messages after reopening a session
- [Claude Code on the web] Changed the admin Routines on/off setting to live under Admin settings → Capabilities → Remote sessions; the Claude Code admin page now links to it
- [Claude Code on the web] Fixed `gh` and GitHub API calls inside a cloud session on a GitHub Enterprise Server repository failing after about eight hours; the token now renews automatically
- [Claude Code on the web] Fixed a routine that resumes an existing session running with its old prompt and name when it was edited moments before the scheduled run started
- [Claude Code on the web] Fixed file links in a cloud session transcript that point outside the session's working directory opening a file card that never loads; they're now disabled and say why
- [Claude Code on the web] Fixed auto mode refusing to retry a tool call because an approval prompt that expired unanswered, or was superseded by a newer message, had been recorded as your rejection
- [Claude Code on the web] Improved cloud sessions viewed in the Claude app: Claude now saves files meant for you where the app can open them
- [Claude Code on the web] Removed the empty repository picker shown when starting a session on a self-hosted environment in an organization where an admin has turned GitHub off
- [Claude Tag] Added Slack's native Working indicator, Stop button and thread title to Claude's threads in channels; the indicator stays up until Claude finishes, and Stop interrupts the task
- [Claude Tag] Added a short notice in the Slack channel when a guest joining, or the last guest leaving, changes how Claude responds there under a Restrict or Channel only guest setting
- [Claude Tag] Fixed scheduled routines silently failing to run in Slack workspaces that were connected to Claude before the workspace joined its Enterprise Grid
- [Claude Tag] Fixed Claude asking you to re-upload a Slack file when a brief file-scanning outage, not the file, was the problem; it now retries the scan and is told when the scanner is down
- [Claude Tag] Fixed a bullet in Claude's Slack reply whose text starts with +, - or * rendering as an empty bullet with a stray nested item; it now shows as one bullet with the character kept
- [Claude Tag] Fixed the Slack notice for a failed cloud environment setup script sometimes being a generic "mention me to retry"; it now names the setup script and says to fix it first
- [Claude Tag] Improved the GitHub banner in Claude Tag admin settings to say why GitHub isn't connected: not signed in, app not linked or not installed, sign-in expired, or SSO not authorized
- [Code Review] Improved the Code Review check run to say when REVIEW.md instructions were cut or left out of a review for exceeding a size limit, naming the file and the limit

## 2.1.278

- Changed auto mode for Claude API and Enterprise users, and on Bedrock, Vertex, Foundry and gateways, to default to the server-side classifier, which does not charge for classifier overhead (`CLAUDE_CODE_AUTO_MODE_SERVER=0` opts out on Bedrock, Vertex, Foundry and gateways); warns on billed fallback. See https://code.claude.com/docs/en/auto-mode-classifier-billing
- Added an `Auto mode server` row to `/status` showing whether this session's auto mode classifier runs on the server

## 2.1.277

- Added AGENTS.md support: in a project with no CLAUDE.md, Claude Code reads AGENTS.md instead; change it under "Project instructions" in `/config`
- Added `CLAUDE_GATEWAY_PROXY_IS_EGRESS_BOUNDARY=1` for Claude apps gateways whose only egress is a forward proxy: every outbound request hands the proxy the hostname instead of resolving it locally
- Added an optional `headers:` map on Claude apps gateway upstreams, to send static headers to a proxy you run in front of a provider
- Added a line saying a background task's update is waiting when it finishes while a panel such as `/tasks` is open
- Fixed `claude -p` and Agent SDK sessions that could hang with no result after an internal error; they now report the error and exit with code 1
- Fixed conversations failing every request with "text content blocks must be non-empty" when an earlier assistant turn held an empty text block beside other content, including after `--resume`
- Fixed being unexpectedly logged out when an older Claude Code build (for example an IDE extension's bundled CLI) runs on the same machine as the current one
- Fixed interactive start-up hanging or showing an error for `ANTHROPIC_API_KEY` users when `~/.claude.json` holds a malformed `customApiKeyResponses` value
- Fixed update checks erroring every 30 minutes, and `claude update` hanging when a minimum or maximum version is set, if a proxy returns an invalid version; a malformed `minimumVersion` is now ignored
- Fixed `claude update` on winget- or apk-managed installs reporting "up to date" when the version lookup failed
- Fixed `claude plugin install` sometimes failing and breaking the installed copy when reinstalling a plugin version that a session or another program was using; an unchanged copy is now left alone
- Fixed Grep and Glob reporting no matches when the search could not start because the system was out of processes, memory or file handles; they now return an error saying so
- Fixed the Write tool silently ending the turn as a declined permission when the target path is an existing directory; it now reports a clear error
- Fixed the Edit tool treating an escaped backslash followed by `uXXXX` text as a `\uXXXX` escape, which could make an edit of a non-ASCII character rewrite an escaped backslash sequence instead
- Fixed the Edit tool reporting "Invalid regular expression: regular expression too large" instead of "String not found in file" when a very large edit containing non-ASCII text did not match the file
- Fixed a turn ending early with "Path contains null bytes" when a tool call's file path contained `\u0000` written as an escape sequence; escaped control characters now stay as literal text
- Fixed background sessions (`claude --bg`) exiting when a plugin's LSP server exited or closed its stdin
- Fixed a crash ("Type error") when opening `/mcp` or `/plugin manage` with a malformed `claudeAiMcpEverConnected` value in `~/.claude.json`
- Fixed a crash at launch when `~/.claude.json` holds a malformed `theme` value
- Fixed a crash ("unrecoverable interface error") when the prompt held text containing terminal color codes, for example a prompt recalled from history or text loaded from the external editor
- Fixed a crash when resuming a session whose saved history holds an assistant message stored as a plain string
- Fixed sessions on slow or heavily loaded machines sometimes exiting with "Claude Code exited after an unrecoverable interface error" when the first spinner appeared
- Fixed a rare case where the screen could stop updating for the rest of the session after an internal rendering error
- Fixed a rare case on Windows where a turn could stop with an error such as "Out of memory" right after Claude replied, so that reply's tool calls never ran
- Fixed sessions continued after `/clear` (restart, `--continue`, `--resume`) missing part of their first message when a SessionStart hook printed output, causing a full prompt-cache miss
- Fixed messages from other agents (such as a subagent's SendMessage) that arrived mid-turn showing up below the "Ran N shell commands" row instead of where they arrived
- Fixed the "copied" notice not appearing after drag-selecting text in the fullscreen `/resume` picker and other panels that cover the prompt area
- Fixed `$TMPDIR` expanding empty in Bash commands that run outside the sandbox while sandboxing is enabled
- Fixed WebFetch and WebSearch in Cowork cloud sessions not telling Claude why a request was refused, such as a used-up fetch budget or an admin policy
- Fixed the Claude apps gateway's telemetry relay ignoring a collector hostname or domain listed in `NO_PROXY` when a proxy is set
- Fixed one malformed `strictKnownMarketplaces` or `blockedMarketplaces` entry silently disabling the whole enterprise marketplace policy
- Fixed failed auto-updates leaving large staged downloads behind in `~/.cache/claude/staging`
- Fixed `/plugin` not stripping terminal control characters from messages on the Installed tab, such as the error of a failed plugin update
- Fixed `/plugin` → Installed and `/skills` crashing when a skill or legacy command is named like a built-in Object property such as `constructor` or `toString`
- Fixed `/plugin` closing with no message when every install in a multi-select failed
- Fixed uninstalled plugins reappearing as "failed to load" rows in `/plugin` Installed, and Remove not clearing such a row
- Fixed plugins from the official marketplace being recorded without their commit in `installed_plugins.json`, and `installed_plugins.json` keeping the old commit after updating a pinned-commit plugin
- Fixed plugin reload previews keeping every previewed copy of a plugin archive unpacked until exit, and overwriting the cached `--plugin-url` archive a reload falls back to when its download fails
- Fixed Remote Control session bookkeeping failing when `~/.claude.json` holds a malformed placeholder record
- Fixed the error after a revoked claude.ai login blaming an expired Anthropic profile; it now leads with `/login`
- Fixed typed or pasted text occasionally coming out scrambled in the `claude agents` dispatch input during key repeat or very fast input
- Fixed a crash ("unrecoverable interface error") when resuming a session whose saved transcript contains a stop hook summary without a well-formed hook list
- Fixed Enter on a selected agent panel row doing nothing when `keybindings.json` rebinds Enter in the Chat context, for example to `chat:queueSubmit`
- Fixed PDF page reads on Windows failing when the working folder's path is long (about 120 characters or more)
- Fixed a headless resume (`claude -p --resume`, the SDK, a VS Code extension window reload) starting the session's cost and usage totals at zero; headless sessions now save their totals at exit
- Fixed project skills from the main repository not loading in `--worktree` sessions when `.claude/skills` is untracked
- Fixed a `sandbox.excludedCommands` glob exempting an entire compound Bash command from the sandbox when only one part matched; every part must now match
- Fixed resumed subagents and teammates re-rendering the MCP tool definitions they had loaded, which broke prompt caching for that agent
- Fixed rate-limited artifact publishes telling Claude to stop retrying; Claude is now told nothing was published and when to send the same publish again
- Fixed attachments recorded earlier in a conversation being re-rendered after a resume or relaunch, which dropped extended thinking and missed the prompt cache
- Fixed Console sign-in showing only "Request failed with status code 400" when the server refuses to create an API key; it now shows the server's message
- Fixed messages typed while Claude is still working sometimes being ignored by the model
- Improved session start-up for SDK and headless (`-p`) use: the first turn no longer waits on the per-directory CLAUDE.md lookup
- Improved the Claude apps gateway's loopback error messages to name `CLAUDE_GATEWAY_ALLOW_LOOPBACK`
- Improved `/plugin` Installed: an MCP server listed apart from its plugin now shows which plugin it belongs to
- Improved `claude plugin install` on an already-installed plugin: it now says when the marketplace offers a newer version and names the `claude plugin update` command
- Improved the startup notice overflow line under the logo: it now reads "N more notices hidden" instead of "+N more · /status"
- Improved prompt handling: invisible Unicode formatting and tag characters in a prompt are removed and the cleaned prompt is shown for review before it is sent
- Improved `/ultrareview` when there's nothing to review: messages say which case you're in, offer a command that reviews your latest commit, and a new repository's first commit is reviewed in full
- Improved artifact link handling so Claude reads claude.ai artifact links with the Artifact tool instead of WebFetch when that tool is available
- Improved the dangerous-rm permission prompt to name the flagged rm command and suggest a `${VAR:?}` guard, so headless runs can recover
- Improved the Artifact tool's permission prompts: shorter sentences, pages and artifacts named by title or file name, and links listed after the text
- Changed Fable to always appear in `/model` on the Anthropic API; it is greyed out only when your organization's settings disable it
- Changed the Bash sandbox instructions on Bedrock, Vertex and Foundry to the first-party wording, which frames the sandbox as the boundary of what the task was given
- Changed `/ultrareview` in non-interactive sessions to refuse when the repository has no base branch or shared history
- Changed subagent results to reach the main agent under a header marking them as subagent output, with the result indented, so text in a subagent's result cannot pass as the session's own instructions
- Changed workflow scripts' computed `agent()` prompts on Bedrock, Vertex and Foundry to reach the subagent framed as script-authored text, so the safety classifier does not read them as the user
- Removed the background Haiku auto-title request from `claude -p` runs launched outside an SDK or IDE
- Removed the deprecated TaskOutput tool; Claude reads a background task's output file with Read instead, and the `taskOutputMaxChars` setting and `TASK_MAX_OUTPUT_LENGTH` no longer have any effect
- [VSCode] Added a Sign out row to the panel menu, with `/logout` in the typed command menu
- [VSCode] Added background shells and other running tasks to the agent map, each with a Stop, and a typed `/tasks` that opens it
- [VSCode] Added a Copy response button on responses and a typed `/copy`
- [VSCode] Added a one-time notice when inactive sessions are archived automatically, and an "Unarchive all" action on the Archived sessions group
- [VSCode] Added the session's cost and token usage to the Account & usage dialog and the session manager where plan limits do not apply (Vertex, Bedrock, Foundry, API key)
- [VSCode] Fixed the "General config" menu row showing `/config` usage text instead of opening settings, and made typed `/mcp`, `/hooks`, `/memory`, `/rewind` and similar commands open their dialogs
- [VSCode] Fixed the effort slider's level not persisting into later sessions on a model that already had a level saved with `/effort`
- [VSCode] Fixed Auto missing from the mode picker for conversations opened in an already-used panel when the saved model setting is a differently-cased alias such as "Sonnet"
- [VSCode] Fixed `/fast` not saving fast mode as the default, so it was lost when the extension relaunched Claude Code
- [Claude Code on the web] Added Personal and Organization sections to the environment picker on Team and Enterprise plans, and admins can now share a personal environment with the organization
- [Claude Code on the web] Changed organization environments to open as a read-only summary from the Code tab on Team and Enterprise plans, with editing under Admin settings → Cloud environments
- [Claude Code on the web] Fixed a cloud environment saved with Custom network access and no domains silently reverting to Trusted; the dialog now asks for at least one domain
- [Claude Code on the web] Changed the admin Claude Code setting labeled "Web" to "Cloud sessions" and removed the redundant read-only Mobile row beneath it
- [Claude Tag] Fixed routines created in a Slack channel on an Enterprise Grid org-wide install failing to read other public channels in their workspace when they ran
- [Claude Tag] Fixed the "Learn more" links on credential presets in Claude Tag access bundles to open each vendor's credential-setup page instead of a generic API reference
- [Claude Tag] Changed the Pylon credential preset in Claude Tag access bundles so admins can point it at Pylon's EU host
- [Claude Tag] Fixed Google Cloud credential forms in Claude Tag access bundles: a refused key file now says why, the website and scopes stay locked, and a rejected rotation keeps the pasted key
- [Claude Tag] Fixed the network events log in Claude Tag admin settings showing no response status for requests through connections that use AWS signing, client certificates or a custom CA

## 2.1.276

- Fixed every request failing with `400 … Input tag 'advisor_20260301'` when `ANTHROPIC_BASE_URL` points at a proxy or gateway (2.1.275 regression)

## 2.1.275

- Added the signed-in account to Claude apps gateway sign-in: when the gateway names it, you confirm it before the credential is saved, and `/status` shows it
- Added a send-now key (ctrl+enter, or ctrl+x ctrl+s) that interrupts the current turn and sends all queued messages at once; sent and queued messages show in gray until the model receives them
- Added a startup warning when a configured `otelHeadersHelper` fails, so sessions that silently export no telemetry are noticed
- Added syncing of the skills and plugins enabled on your claude.ai account to terminal sessions signed in with it; opt out with `syncClaudeAiSkills: false` or `syncClaudeAiPlugins: false`
- Added `/plugin install <plugin> --marketplace <source>`, which offers to add the marketplace before installing the plugin
- Fixed a restored memory file's age note changing between requests after a compaction or resume, which caused prompt cache misses
- Fixed `--forward-subagent-text` stream-json and SDK output dropping the messages of subagents spawned by a `context: fork` skill, and of forked skills invoked by a subagent or another forked skill
- Fixed @-mention file suggestions being buried below MCP resources when using a custom `fileSuggestion` command or typing `@.`/`@./`
- Fixed fullscreen mode placing background-task completion notices beneath a long turn's collapsed tool row instead of where they arrived; each notice now closes the open row
- Fixed `claude plugin marketplace update` deleting a GitHub marketplace's local copy when the fetch failed and the marketplace was named after its repository
- Fixed plugin and marketplace messages, logs and `claude plugin marketplace list` showing a password or token stored in a git, ssh or marketplace URL
- Fixed a resumed cloud session leaving an unanswered question open in the transcript after a queued message superseded it
- Fixed vim mode placing the cursor one character right after a dot-repeated "!" or a fast-typed "i!" switched a non-empty prompt into shell mode
- Fixed fullscreen mode freezing or blanking for several seconds when scrolling up past a large file diff
- Fixed a stray `</ccmemory>`-style closing tag occasionally appearing in responses
- Fixed plugin messages, logs and the VS Code plugin dialog showing the wrong server for some git addresses
- Fixed a terminal `API Error: 400` on every turn for users behind a network gateway that rewrites API error responses when a beta request header is rejected
- Fixed sandboxed Bash commands on Linux reporting exit code 0 for failed commands when the shell is zsh
- Fixed the Read tool hanging instead of reporting an error when part of a large file could not be decoded under memory pressure
- Fixed `--resume`, the resume picker preview, resumed background agents and the transcript view failing on a session whose saved history contains a malformed task-reminder or @-file attachment entry
- Fixed a crash when resuming a conversation whose transcript contains a malformed message entry, and a fullscreen crash when such a conversation received new messages while scrolled up
- Fixed sessions failing to resume or start when their saved transcript contains a malformed message content block
- Fixed Grep, Glob and @-file suggestions hanging or running out of memory on searches over the 20MB output cap, and system ripgrep reporting "no matches" instead of an error after a flood of warnings
- Fixed `/rewind` in a forked or background session restoring a zero-filled or truncated file when the session's file-history backups could not be fully copied
- Fixed fullscreen sessions sometimes exiting with "Claude Code exited after an unrecoverable interface error" when typing fast or holding a key with the slash-command dropdown open
- Fixed background sessions crashing and restarting their worker when a command fed through stdin ran on a machine that had run out of file descriptors
- Fixed a crash at launch when `~/.claude.json` holds a malformed `mcpNeedsAuthNoticed` value
- Fixed `--resume` and `--continue` dropping a conversation's earlier thinking when a built-in tool it started with has since been switched off by a server-side flag
- Fixed text selected with the mouse in the fullscreen `claude --resume` session picker never reaching the clipboard
- Fixed plugin reload previews replacing a running session's extracted plugin files when the plugin was loaded from a `--plugin-dir` or `--plugin-url` archive
- Fixed self-hosted runners with `--drain-wait-sec` losing the final result of a turn that finished during a SIGTERM drain; the runner now waits briefly for the turn to be reported
- Fixed `SubagentStop` hooks with a specific `matcher` firing for every stopping subagent whose agent type was empty
- Fixed sandboxed Bash commands being unable to write to project directories named `hooks/` or `config/`
- Fixed Artifact updates failing with "File not found" after a session resumes on another machine or its scratchpad is cleared: the page's last published version is restored
- Fixed `/update-config` writing `Write(path)` permission rules, which file permission checks don't match, instead of `Edit(path)` rules
- Fixed four dead documentation URLs (Pricing, Computer Use, Skills, CLI) in the bundled claude-api skill's live-sources table
- Improved prompt caching for a `--system-prompt` that contains a `__SYSTEM_PROMPT_DYNAMIC_BOUNDARY__` line: the text above it is now cached globally, as the SDK's array form already is
- Improved the `/desktop` error when Claude Desktop does not open: it now says why and what to do next
- Improved the Artifact tool's publish and read results: they now say who can open the page and what the owner's Share menu offers
- Improved artifact publish results: they name the tab icon sent, warn when the page contains a NUL byte, and retry a flaky fetch of the newer page to merge after a stale publish
- Improved pasted and attached images: they are now saved where Claude can open them as files without a permission prompt, including in Desktop and VS Code
- Improved the Artifact tool's guidance so Claude updates a shared artifact in place when you were given edit access to it, instead of publishing a separate copy
- Improved plan-usage reads: editor windows and non-interactive sessions on one machine now share a read made in the last minute instead of each calling the usage endpoint
- Improved the `ListPlugins` tool description so Claude knows it lists plugins enabled on your claude.ai account, not plugins installed locally with `/plugin`
- Improved responsiveness when the terminal is slow or paused: output no longer falls further behind while the terminal catches up
- Improved Write and Edit results for files in the synced account-skills folder: they now say the change is not saved to your account and how to save it
- Updated `/logout` for Claude apps gateway sign-ins to also end the session on gateways that advertise token revocation
- Changed hosted sessions to keep an unanswered permission prompt up after a container restart, instead of asking again
- Changed the Artifact tool to ask for a one-word tab icon on a first publish instead of an emoji favicon
- Changed Claude in Chrome in auto mode to skip the extension's per-site check for classifier-approved calls, as bypass mode does, fixing `browser_batch` "Permission denied" after a redirect
- Changed plugins installed from an npm source to be fetched with `npm pack --ignore-scripts` and integrity-verified, so a package's install scripts no longer run
- Changed scheduled and Run now routine runs to save data to, and republish the page of, an artifact you can edit without asking; public artifacts, first publishes and deletes still ask
- Removed the startup notice that told you a one-off scheduled routine had run since your last session
- [VSCode] Added viewing, editing and deleting a saved memory inside the Memory dialog
- [VSCode] Added sending an attached image without typing any text
- [VSCode] Added a Retry link to the MCP servers dialog when the server list fails to load
- [VSCode] Added accept and reject buttons under each change in the proposed-change diff tab, so an edit can be reviewed change by change
- [VSCode] Fixed the transcript creeping toward the bottom in small steps while a permission card waits and content keeps arriving
- [VSCode] Fixed rewound and forked conversations not keeping the permission mode you had picked for the original conversation
- [VSCode] Fixed an empty `CLAUDE_CONFIG_DIR` entry in the `environmentVariables` setting making Claude Code keep its files in the workspace
- [VSCode] Fixed plugin install links opening the Manage plugins dialog for plugin names and marketplace addresses that can't be used in a link
- [VSCode] Fixed Remote Control staying shown as connected after a turn-off that Claude Code reported as failed; it now shows as off
- [VSCode] Fixed the scroll to the bottom on send stopping short of the reply when the reply starts arriving during the scroll
- [VSCode] Fixed the agent map showing agents a crash left unfinished as stopped instead of failed once the session is reopened
- [VSCode] Fixed the "Continuing the step" notice not appearing, and the continue limit resetting, after a reload that follows a crash with background tasks still running
- [VSCode] Fixed the session list showing when a session was last reopened, such as after a window reload, instead of when its last message was sent
- [VSCode] Fixed "Fork conversation from here" failing on the message right after one sent while Claude was working
- [VSCode] Fixed the prompt cache clock showing too few minutes after reopening a session with a message sent while Claude was working
- [VSCode] Fixed a background agent that finished while Claude was running a tool losing its completion notice, and its result on the agent map, after a window reload
- [VSCode] Fixed a rare case where text selected in a git-ignored file could be sent to Claude after the extension was unresponsive for several seconds
- [VSCode] Fixed renaming a running session reverting to the generated name (regression in 2.1.269)
- [VSCode] Fixed slash commands typed while Claude is responding being sent to the model as text instead of running once the response finishes
- [VSCode] Fixed unreadable code in the plan preview and the Hooks and Permission rules dialogs with the High Contrast Light theme
- [VSCode] Fixed `/remote-control` being ignored while Remote Control is still connecting: running it again now turns Remote Control off immediately
- [VSCode] Fixed the conversation pulling you back to the bottom while a reply streams after you scroll up, and added a `claudeCode.scrollToBottomOnSend` setting to turn off the jump on send
- [VSCode] Fixed the Manage plugins dialog showing a password or token that was typed into a marketplace URL
- [VSCode] Improved the agent map: the pill counts running agents and turns red after a failure, the main agent stays in view while the map scrolls, and agents sort by state then end time
- [VSCode] Changed New session in a Claude editor tab to open in the sidebar when Preferred Location is set to Sidebar, instead of always opening another tab
- [VSCode] Changed a message sent while Claude is working to wait at the bottom of the conversation until Claude starts on it
- [Claude Code on the web] Added a "New routine" button to the page shown when a routine link no longer resolves, next to the link back to your routines list
- [Claude Code on the web] Fixed routine "paused" and "on hold" notifications being cut off mid-sentence; the paused-subscription notice now says to turn the routine back on yourself
- [Claude Code on the web] Fixed cloud environments with a very long allowed-domains list saving fine and then failing every session start; saving now fails up front and says how much to trim
- [Claude Code on the web] Fixed Claude's guidance when a cloud session on a personal account is denied GitHub access: it now links to claude.ai/connect-github instead of an admin settings page
- [Claude Code on the web] Improved what Claude tells you when asked to edit, delete or run a routine it didn't create: it now links to the routine's page so you can do it yourself
- [Claude Tag] Added attach conditions for access bundles in Claude Tag settings: an Owner can let a bundle also apply in channels with guests or Slack Connect channels, not just member-only
- [Claude Tag] Added Amazon CloudWatch, CloudWatch Logs, Amazon SNS, Google Cloud Monitoring and Cloud Logging presets to an access bundle's Credentials tab in Claude Tag admin settings
- [Claude Tag] Added Datadog presets for the US3, AP1, AP2 and US1-FED sites; new Datadog connections are now limited to Datadog's read and query API routes
- [Claude Tag] Fixed S3 uploads from recent AWS CLI and SDK versions failing with a 502 error when sent through an AWS connection
- [Claude Tag] Fixed Claude treating a channel as inactive, and skipping untagged messages there, while it was still posting in that channel from a routine or a thread
- [Claude Tag] Fixed a thread's "Claude [task]" display name reverting to plain "Claude" after the session behind that thread was refreshed or restarted
- [Claude Tag] Fixed the model you switched to in a Slack thread silently reverting to the channel's default after that thread's session was restarted or refreshed
- [Claude Tag] Fixed Claude sometimes replying twice when another app or bot @mentioned it in a top-level channel message
- [Claude Tag] Improved Claude's notices in Enterprise Grid channels shared across workspaces: they now say when no workspace is set up yet, or why only organization defaults apply
- [Code Review] Fixed reviews occasionally dropping part of their analysis when one of the reviewing agents returned its findings in an unexpected format
- [Code Review] Fixed pull requests with more than 100 Claude reviews getting a full re-review on every clean merge from the base branch instead of the lighter merge-focused review

## 2.1.274

- Added a visible warning when memory usage is critical, with steps to free memory or restart safely
- Added `CLAUDE_CODE_MCP_STARTUP_WAIT_MS` to bound how long the first non-interactive turn waits for connecting MCP servers (`0` = don't wait)
- Added `effort` attribute to the `claude_code.llm_request` OpenTelemetry trace span, matching the `api_request` event
- Added `claude_code.managed_settings_resolved` OTel event: managed-settings sources and policy helper state; redacted settings and digests with `OTEL_LOG_MANAGED_SETTINGS=1`
- Added `store.connect_timeout_seconds` to the Claude apps gateway config to lengthen the Postgres connect timeout (default 5 seconds), and improved the boot error when the database is unreachable to point to `store.postgres_url` and the configured timeout
- Added `enduser.sub`, the IdP subject, to the telemetry Claude Desktop and Cowork send through a Claude apps gateway
- Added a Claude apps gateway warning when a replica has more requests open than the 256 it sends upstream at once, and a startup log line showing that limit
- Added click-to-expand for collapsed teammate and agent messages in fullscreen mode
- Fixed sessions getting stuck endlessly retrying "unexpected tool_use_id" 400 errors: corrupted transcripts now self-heal where possible, and otherwise a clear error (with a `/rewind` hint) ends the loop
- Fixed MCP servers configured as `http` that only speak legacy HTTP+SSE failing to connect when they answer the first request with 422 or another 4xx error
- Fixed Streamable HTTP MCP tool calls timing out after about 5 minutes even when a longer per-server `timeout` was set
- Fixed MCP prompts and resources not refreshing when a server sends list-changed notifications without declaring `listChanged`
- Fixed MCP tool calls refused with 403 insufficient_scope being reported as an expired sign-in: the error now names the missing permissions and points to `/mcp` re-authentication
- Fixed hook-driven sessions (such as an active `/goal`) ending with "Prompt is too long" instead of compacting when the context overflowed again after a reactive compaction
- Fixed an active `/goal` being lost when resuming (`--continue` / `--resume`) a session that had compacted
- Fixed `claude agents` losing `--model`, `--effort`, `--permission-mode`, `--allow-dangerously-skip-permissions` and `--agent` after an auto-update relaunch
- Fixed a per-turn slowdown when a language server publishes project-wide diagnostics for thousands of files
- Fixed subagents with `model: "opus"` on Bedrock, Vertex or Foundry leaving the session's model when its id has no recognizable model family (unless `ANTHROPIC_DEFAULT_OPUS_MODEL` is set)
- Fixed self-hosted runner sessions failing every turn with a 401 after a few failed token refreshes, until the next scheduled refresh; the runner now keeps retrying, and fetches a new token after a 401
- Fixed clickable links to local file paths doing nothing in VS Code and other terminals that require a `file://` URI
- Fixed the transcript renumbering ordered lists in your own messages (typing "3. 2. 1." displayed "3. 4. 5."); numbers and "N)" markers now show as typed
- Fixed AskUserQuestion preview notes being attached to a previously chosen option instead of the highlighted one
- Fixed AskUserQuestion preview mode dropping the highlighted option when submitting a note with Enter
- Fixed a resumed background agent keeping half of an interrupted tool batch when one of its calls was approved with a message
- Fixed a local `claude -p --resume` started with `CLAUDE_CODE_RESUME_INTERRUPTED_TURN` not reporting background tasks the previous process left unfinished
- Fixed the first turn of a cloud session sometimes starting without the tools of an SDK-hosted MCP server that was still connecting
- Fixed background agent notifications claiming the agent had no live background work when it was still waiting on its own background task and would resume
- Fixed error hints in Claude Desktop sessions to suggest slash commands like `/usage-credits` instead of CLI flags that cannot be used there
- Fixed `/schedule` saving a routine's prompt without its message role when Claude writes the routine in the shape that listing routines returns
- Fixed `/status` not showing the `apiKeyHelper` failure that its own error banner told you to check
- Fixed `/fast on` in non-interactive sessions reporting on and then turning off under an organization's managed fast mode policy; it now says the organization has disabled it
- Fixed the Artifact tool asking you to approve an update to an artifact that it then refused because the session had not read the latest version
- Fixed Cowork and claude.ai cloud sessions with network access on treating reads of a teammate's artifact as if network access were off
- Fixed a plugin or marketplace directory with no git repository of its own taking its version from an enclosing git repository, such as a git-managed `~/.claude`
- Fixed `--strict-mcp-config` with an empty `--mcp-config` holding the first non-interactive turn for up to `MCP_TIMEOUT` on incidental MCP servers
- Fixed Stop prompt hooks re-sending their whole prompt on every block in a conversation; repeat blocks now name the condition with a 500-character label
- Fixed extra empty editor windows opening at startup on Linux under Wayland when running inside the Cursor or VS Code terminal
- Fixed an unhandled promise rejection in the Claude apps gateway when Postgres drops a connection during a spend check
- Fixed Claude apps gateway cutting every open stream on SIGTERM: it now lets in-flight requests finish for up to 25 seconds before exiting (`CLAUDE_GATEWAY_DRAIN_TIMEOUT_MS`)
- Fixed `installed_plugins.json` being rewritten on nearly every start-up when plugin policy comes from remote managed settings, which made Claude Desktop reload every open session's plugins
- Fixed headless and SDK sessions making a separate model call for every background task that finished; completions already queued are now answered by one call
- Fixed the Bash tool re-sourcing the shell profile (a multi-second stall on the next command) after every plugin reload; it now does so only when the plugins' `bin/` directories changed
- Fixed plugins with a top-level `$schema` in `hooks/hooks.json` showing an "unknown key" notice
- Fixed MCP connection errors and the MCP login tool's description showing secrets resolved from `${VAR}` placeholders in MCP configs
- Fixed Bash permission checks for commands that loop over or assign certain special shell variables; these commands now ask for permission
- Fixed worktree-isolated sessions accepting Bash commands with certain nested shell expansions; these are now refused
- Fixed the Edit permission prompt preview sometimes showing a different location than the approved edit in files with multi-byte characters
- Fixed background commands being stopped after 30 idle minutes on machines under mild memory pressure; they're now stopped only when memory is critically low, and the debug log says why
- Fixed a message a subagent sends to the main session disappearing from the Claude Desktop transcript after a relaunch
- Fixed a plugin loaded from a `.zip` being served from a stale extraction after several overlapping reloads
- Fixed a sub-agent's progress summary being replaced by a runaway multi-paragraph reply
- Improved startup in `--input-format stream-json` sessions: the first turn no longer waits up to 2s for still-connecting MCP servers whose tools tool search defers; they arrive on a later turn
- Improved Monitor tool notifications: a script's final output and its exit now arrive as one notification instead of two, saving a model turn
- Improved Artifact tool errors: when you are not signed in to claude.ai the terminal now says so on the first attempt, and Claude is told to stop retrying a rejected call sooner
- Improved artifact publishing: a publish built on an older version is stopped before it is sent, with the newer page to merge
- Improved safety checks before removing an agent worktree that contains submodule checkouts
- Improved `OTEL_LOG_RAW_API_BODIES=file:<dir>` output: a new `index.jsonl` and `request_body_id` / `message.id` event attributes link each response to its request file and transcript message
- Improved Claude apps gateway boot: it now tries the first Postgres connection up to three times before exiting, so a database that is reachable a few seconds late no longer fails the boot
- Improved the Claude apps gateway's spend-limit check under load: it now takes one database round trip instead of four, so fewer checks time out on a busy gateway
- Improved Claude apps gateway sign-in rate limit errors: `/login` now explains the refusal, and the gateway log says which limit was hit and which setting to change
- Changed Bedrock, Vertex, Foundry and telemetry-disabled installs to use the v2 MCP client and MCP 2026-07-28 negotiation with direct HTTP servers by default, as other installs already do (opt out: `MCP_SDK_GENERATION=v1` or `MCP_PROTOCOL_NEGOTIATION=legacy`)
- Changed `/code-review` to use leaner inline review prompts for every model that has no tuned settings of its own, instead of spawning many review subagents
- Changed `"type": "sdk"` MCP entries in `.mcp.json`, settings, plugins and agent files to be skipped with a warning: only an SDK host application can register in-process servers
- Changed artifact watching in local sessions: a new version published elsewhere no longer starts a turn; Claude learns of it from a later Artifact tool result
- Changed plugin and marketplace clones to leave Git LFS files as pointers instead of downloading them; `git lfs pull` in the checkout fetches them
- Changed self-hosted runners to skip a read-only repository the git host refuses at the access check instead of failing the session start
- Changed the `/status` GitHub line to read "Cloud sessions", and `/web-setup`, `/ultrareview`, and teleport messages to say "cloud session" instead of "Claude Code on the web"
- [VSCode] Added continuation of the step a window reload interrupted, labeled in the chat, with a Claude Code: Continue After Reload setting to turn it off
- [VSCode] Added Memory and Instructions entries to the Customize menu: Memory shows the auto-memory toggles, the saved memories and the memory folders, and Instructions edits the CLAUDE.md files
- [VSCode] Added a `claudeCode.lockEditorGroups` setting to stop Claude from locking the editor groups it opens in
- [VSCode] Fixed a `/btw` side question asked in a new conversation's first seconds occasionally showing another session's side-question history
- [VSCode] Fixed a brief freeze when the extension first looks up your global gitignore file
- [VSCode] Fixed a message sent while Claude was running a tool disappearing from the conversation after a window reload
- [VSCode] Fixed the Manage Plugins enable toggle and MCP servers dialog rows being unreachable from the keyboard
- [VSCode] Fixed sign-ins and sign-outs made in a terminal not showing until a reload after `CLAUDE_CONFIG_DIR` changed in the Environment Variables setting
- [VSCode] Fixed Edit diffs in the chat being cut off at the bottom at some panel widths and for long wrapped lines; diff boxes now fit the rows shown
- [VSCode] Fixed overlapping settings writes from the extension leaving `~/.claude/settings.json` unparseable or dropping a setting
- [VSCode] Fixed Open in New Tab (Ctrl/Cmd+Shift+Esc) sometimes leaving the new tab's message box unfocused, so typing went nowhere until you clicked it
- [VSCode] Fixed reopening a closed Claude tab splitting the editor layout when its locked group still holds another Claude tab and a file
- [VSCode] Fixed New session opening another locked editor group whenever a file tab shared the group with your Claude tab
- [VSCode] Fixed session names shifting sideways in the session picker while typing a search query
- [VSCode] Fixed the plan review card cutting off its Send feedback button and reason field when a plan has several comments; the comment list now scrolls
- [VSCode] Fixed inline code and code blocks in chat replies being unreadable under the High Contrast themes
- [VSCode] Improved screen reader navigation of the conversation: each message is announced as "You" or "Claude", with the tool name for tool steps
- [VSCode] Changed the default global gitignore file to `$XDG_CONFIG_HOME/git/ignore` when `XDG_CONFIG_HOME` is an absolute path
- [Claude Code on the web] Added a "Compare against" branch picker to a cloud session's diff view, so you can diff its changes against any branch instead of only the base branch
- [Claude Code on the web] Fixed git operations in cloud sessions failing with "service unavailable" when GitHub's token renewal briefly errors
- [Claude Code on the web] Fixed editing a routine occasionally making it fire twice or re-enabling a routine that had just been paused
- [Claude Code on the web] Fixed commits in cloud sessions occasionally failing with a signing error for a few minutes after the session's credentials refreshed
- [Claude Code on the web] Fixed the toast after saving a routine whose GitHub trigger couldn't be linked to show the reason, such as a per-repository trigger limit, instead of only "edit to retry"
- [Claude Code on the web] Fixed sessions sometimes flipping back to unread right after you mark them read
- [Claude Code on the web] Changed routines to skip a run and retry for up to 72 hours when the owner's GitHub connection is missing, instead of switching the routine off at the first failed check
- [Claude Code on the web] Changed a routine's on-hold notice: when your subscription is paused it now tells you to turn the routine back on yourself instead of promising an automatic resume
- [Claude Tag] Added a Guests setting to the Add channel and Add workspace forms in Claude Tag admin settings, so owners can pick Inherit, Allow, Channel only or Restrict up front
- [Claude Tag] Fixed Claude not answering when another Slack app or bot @mentions it; the tag now gets a reply and wakes Claude in a channel it had stopped following after days of inactivity
- [Claude Tag] Fixed Claude missing another app's message that tagged @Claude right after a new Slack channel was created; it's now delivered once Claude has joined
- [Claude Tag] Fixed Claude folding a follow-up sent minutes after its last Slack message into it as a silent edit; late updates such as blockers now post as a new reply that notifies
- [Claude Tag] Fixed Claude's Slack search failing with an error whenever it searched within a single channel; it now returns that channel's matching messages
- [Claude Tag] Fixed a safety-filter stop silently resetting a Slack thread's context when nobody was waiting; Claude now always says so and no longer cancels background work still running
- [Claude Tag] Fixed email addresses in Claude's Slack replies rendering with a visible `mailto:` prefix; they now show as the plain, clickable address
- [Claude Tag] Fixed Claude refusing to watch an Enterprise Grid channel shared with the whole organization when asked from another workspace in the grid
- [Claude Tag] Fixed the Environment picker in Claude Tag admin settings showing a raw environment ID instead of the environment's name for archived or app-created environments
- [Claude Tag] Improved Claude's live progress checklist in Slack: capped at 2,000 characters, reposted at most every 15 minutes in busy threads, with older "Latest task list" links updated
- [Claude Tag] Removed the repeated guest-attribution note Claude appended to a Slack canvas each time it edited one in a channel using the "Channel only" guest setting
- [Code Review] Fixed re-reviews occasionally leaving a fixed finding's thread open when the new review also filed a lower-severity note under it
- [Code Review] Fixed rare reviews ending with "Code review encountered an error" when GitHub or an internal service failed transiently at launch; they now wait and retry
- [Code Review] Improved how Code Review words each posted finding: short plain sentences that say who is affected, where the code goes wrong, and the fix up front
- [Code Review] Improved the check-run card and PR comment when a review is skipped because of an organization limit: each cause now links the admin page that fixes it

## 2.1.273

- Added `x-claude-code-request-class`, `x-claude-code-agent-type`, `x-claude-code-prev-tool-durations`, `x-claude-code-compaction` and `x-claude-code-context-compacted` request headers for LLM gateways; opt in with `CLAUDE_CODE_GATEWAY_HINT_HEADERS=1`
- Added a notification when an MCP server disconnects mid-session and automatic reconnection gives up, pointing at `/mcp`
- Added forking a session started with `claude --remote-control` or `/remote-control` from the Claude app; the fork runs as a background session on your computer
- Fixed Bash commands the permission checker cannot fully analyze skipping the prompt under `permissions.blockReadsOutsideWorkingDirectories`, and a subshell hiding a dangerous `rm` in bypass mode
- Fixed skills synced from claude.ai staying available after your organization turns Skills off; they now move to the recoverable trash
- Fixed `allowManagedMcpServersOnly`, `deniedMcpServers` and `disableClaudeAiConnectors` set via MDM or `managed-settings.json` being ignored when server-managed settings are also present
- Fixed 401/403 errors on Bedrock, Vertex and Foundry, and Claude apps gateway 403s, telling you to run `/login`; the message now names the credential to refresh or points to your gateway administrator
- Fixed `/login`, `/upgrade`, and `/extra-usage` discarding earlier thinking from the conversation, which forced a full prompt-cache rewrite on the next request
- Fixed auto mode stopping for approval when the Artifact tool uploads a file you attached to the chat in a cloud or Remote Control session
- Fixed a long-running session recreating a stub `.git/info/exclude` after the repository's `.git` directory was removed or moved away
- Fixed the main prompt dropping a `!` typed at the start while already in shell mode, so negated commands like `! grep …` can be typed
- Fixed Read on macOS refusing a dragged-in screenshot, or any file the system reports under a second path, with "symlink resolution changed after permission was checked"
- Fixed `permissions.blockReadsOutsideWorkingDirectories`: a memory directory chosen by a repository's settings is no longer loaded into the prompt, recalled, indexed, or used by memory extraction
- Fixed sub-agents and background agents being reported as failed, with their result never delivered, when the final streamed reply omitted token usage or carried no model id
- Fixed the context meter and auto-compact counting advisor-tool turns at roughly twice their real context size, which made auto-compact fire at about half the real window
- Fixed `/tui` refusing to restart because of an agent-team teammate that had already finished its work and was no longer shown in the agents panel
- Fixed saved scheduled tasks running in the wrong session after `.claude/scheduled_tasks.json` was copied into another folder, such as a new worktree
- Fixed SDK and `--output-format stream-json` output dropping a subagent's remaining messages and final report after it is moved to the background mid-run (e.g. by `CLAUDE_AUTO_BACKGROUND_TASKS`)
- Fixed `/install-github-app` reporting a SAML single sign-on block as "admin permissions required"
- Fixed Remote Control clients attached to a Claude Desktop, VS Code or JetBrains session being refused when they ask for the session's context window usage
- Fixed the spinner showing a doubled ellipsis ("……") on compaction status lines such as "Running PreCompact hooks…"
- Fixed a false-positive spinner tip suggesting the frontend-design plugin after reading or publishing Artifacts
- Reverted a 2.1.268 change that checked Read and Edit deny rules on Bash lines the permission checker can't analyze (`eval`, `env -C`); commands like `time -p make build` prompt again instead of being denied
- Improved responsiveness in long sessions: hook progress and sub-agent activity no longer re-process the whole conversation on every update
- Improved the Artifact tool's error when a publish includes a file type artifacts don't serve: Claude is told which types are served and what to do instead, and the terminal shows one plain line
- Improved the Artifact tool's page read to state the capabilities and database rules the artifact service holds for the page, for anyone who can publish to it
- Improved artifact database writes: an update can now remove a single field instead of rewriting the whole document
- Improved artifact publishing: a publish whose connection drops after reaching claude.ai is now re-sent safely instead of failing or creating a duplicate version
- Improved the cloud-session GitHub error for an IP allow list, a suspended app installation or SAML single sign-on to show the cause instead of a generic install hint
- Improved `/autofix-pr`: when `gh pr view` fails it now shows gh's own error (sign-in, SAML, rate limit) instead of a generic exit-code line
- Improved `/autofix-pr` to say why GitHub webhook delivery couldn't be set up for the PR (for example, no linked GitHub account) instead of a generic warning
- Improved `/web-setup` errors: a refused GitHub token now lists the likely reasons and the fix, and a connection failure names a configured proxy or TLS certificate problem
- Improved the in-session SSL certificate and proxy connection errors to name the error code and what to fix, such as `NODE_EXTRA_CA_CERTS` for an untrusted corporate CA
- Improved the error when a cloud session can't be created because your Claude login expired or was revoked: it now tells you to run `/login`
- Improved the error shown when an MCP server's sign-in expires mid-session to say how to re-authenticate (`/mcp`)
- Changed auto mode on Bedrock, Vertex and Foundry to use the local classifier by default for now; set `CLAUDE_CODE_AUTO_MODE_SERVER=1` to use the platform's server-side classifier
- Changed `OTEL_LOG_TOOL_DETAILS=1` to also include real agent, skill, plugin and MCP server names on cost and token metrics
- Changed sign-in with a Claude account to also request access to your claude.ai plugins
- Changed `/bug` and `/feedback` reports to include only model-behavior params (model, system prompt, tools) from the last API request, omitting request metadata and `CLAUDE_CODE_EXTRA_BODY` fields
- [VSCode] Fixed "Report a problem" still appearing, and `/bug` / `/feedback` opening a report form, for organizations that have product feedback disabled
- [VSCode] Fixed a red "Claude Code process exited with code 4294967295" banner appearing after completed turns on Windows
- Windows: Improved the network-path permission check for UNC paths when a mapped network drive was added with `--add-dir`
- [Claude Code on the web] Fixed routines losing access to an organization connector, and still calling the old one, after an admin removed and re-added that connector
- [Claude Code on the web] Fixed creating a self-hosted environment from organization settings occasionally failing with a server error and leaving a half-created environment behind
- [Claude Code on the web] Changed the admin "Share cloud sessions" setting to live under Data and privacy instead of the Claude Code page, where Data and privacy admins can also manage it
- [Claude Code on the web] Added a "Discard unsaved changes?" confirmation before the New routine page or the Edit routine dialog throws away a routine name, prompt or edit you typed
- [Claude Code on the web] Removed the full-page desktop-app download screen that new users without a cloud environment saw on Mac and Windows; they now go straight to setup
- [Claude Code on the web] Improved the routine detail page: menu and rename in the breadcrumb, the on/off switch and Run now at the top, and run history beside the routine's settings
- [Claude Tag] Fixed Claude going silent minutes after reinstalling the app when an Enterprise Grid was disconnected but one of its workspaces stayed connected
- [Claude Tag] Fixed scheduled tasks set up in an organization-shared private Slack channel silently never posting; they now keep running in the thread they were created in
- [Claude Tag] Fixed replying in an older Slack thread while Claude is mid-task sometimes restarting it from scratch and losing work it had not pushed yet
- [Claude Tag] Fixed Claude occasionally dropping a message with an incorrect "couldn't find a Claude Code environment" notice right after your account token refreshed
- [Claude Tag] Fixed AWS connections refusing region-less endpoints such as Budgets, Savings Plans, WAF Classic and Import/Export; Global Accelerator requests now sign correctly
- [Claude Tag] Improved AWS connection failures: when a request can't be signed, such as a hostname with no region, Claude is told why and how to fix it instead of a bare error
- [Claude Tag] Fixed OAuth client-credentials and JWT-bearer connections failing with providers that return a lowercase token type; requests now send the standard Bearer scheme
- [Claude Tag] Fixed adding a channel manager being refused on Enterprise Grid shared channels, on channels where Claude hasn't been used yet, and on legacy private channels
- [Claude Tag] Changed Claude to start watching related public channels on its own, such as an incident channel a conversation depends on, instead of only when asked
- [Claude Tag] Fixed the admin Memory page not listing Slack channels Claude set up on its own even when they had saved memory; admins can now open, edit and delete that memory
- [Code Review] Fixed merging the base branch into a PR whose earlier review listed "Additional findings" triggering a full re-review; these pushes now get the lighter follow-up review
- [Code Review] Fixed a whole REVIEW.md being ignored because of an @-mention, a code span wrapped across lines, or a backticked HTML tag; only lines linking to changed files are withheld
- [Code Review] Improved suggested fixes to say what the fix must keep working when other code depends on the behavior being changed
- [Code Review] Improved review comments that point to a second affected location to state that location's issue in a full sentence instead of a cut-off stub
- [Code Review] Fixed `/ultrareview --post` so a retry after a GitHub error posts the findings comment exactly once instead of never or twice; the comment now names the reviewed commit
- [Code Review] Fixed empty or content-identical pushes being re-reviewed on GitHub repositories whose owner or name contains a capital letter; these pushes are now skipped

## 2.1.272

- Bug fixes and reliability improvements

## 2.1.271

- Added fast mode in Claude Code Remote sessions (cloud and self-hosted runners): the host's fast-mode setting or `/fast` typed in the session applies where your organization allows it
- Added mouse support to the `/config` panel in fullscreen mode: the wheel scrolls the settings list, a click on a setting's value changes it, and the row under the pointer is highlighted
- Added `claude self-hosted-runner --drain-marker-file <path>`: when that file exists at a SIGTERM drain, the runner reports its exit to the server as a host drain (telemetry only)
- Added per-command `allowed_domains` to Bash, PowerShell and Monitor in auto mode with sandboxing: the hosts a command needs are reviewed with it and opened for it alone; other hosts are refused
- Added `omitClaudeMd` to agent frontmatter and `--agents` JSON, letting custom and plugin subagents run without user, project and local CLAUDE.md files; managed policy files still load
- Added `--accept-command <sha256>` to `claude plugin install` and `claude plugin update` to accept exactly the command a previous `--json` run displayed, instead of `-y`
- Added support for a `multiplier` above 1, up to 10, in the `modelPricing` managed setting and the Claude apps gateway `pricing` block, for marked-up internal chargeback rates
- Added a spinner tip pointing Bedrock, Vertex AI, Foundry and LLM gateway users to the Claude desktop app; the claude.ai desktop app tip now suggests `/desktop`, which offers to download the app
- Fixed a cached organization policy being reused after switching accounts, organizations, or API keys, and the policy not refreshing until the hourly check when the credential changes mid-session
- Fixed the tool and command lists not updating when the organization policy finishes loading after startup or changes mid-session
- Fixed an enterprise `managed-mcp.json` that can't be read or parsed being ignored: it now keeps exclusive MCP control (user, project and plugin servers don't load) and warns at startup
- Fixed org policy being fetched through, and rejected by, third-party local proxies set via `ANTHROPIC_UNIX_SOCKET`; they are again treated like other custom gateways, including for Remote Control
- Fixed cloud sessions rejecting every subagent tool call ("updatedInput … failed schema validation") when a workflow or agent approval was applied after the session's worker restarted
- Fixed `/fast off` answering "Fast mode unavailable" instead of turning fast mode off when the organization has fast mode disabled
- Fixed sessions started with `CLAUDE_CODE_SKIP_FAST_MODE_ORG_CHECK` re-sending fast requests every turn after the API rejected fast mode; the rejection now stands and its reason is shown
- Fixed fast mode under `CLAUDE_CODE_RETRY_WATCHDOG` failing the turn on a usage-credits limit, or retrying an overload at fast speed, instead of falling back to standard speed
- Fixed Bash permission checks missing the file that `fmt`, `column` and similar commands read when it follows an option the checker doesn't recognize
- Fixed Bash permission checks skipping files a wildcard expands to when the wildcard sits in a command's pattern or option value (for example `grep -v dir/* file`)
- Fixed Bash permission checks so that shell variable declaration flags cannot misrepresent the command being run
- Fixed Bash commands with two directory changes, a subshell, or a `cd`+`git` chain skipping the prompt under `permissions.blockReadsOutsideWorkingDirectories` in bypass and auto mode
- Fixed a stale `.git/config.lock` breaking `git checkout -b`, `git push -u` and `git config` for the rest of a session after a sandboxed command failed to start (Linux)
- Fixed settings file changes made outside the session going unnoticed on macOS machines whose system file-event service is saturated; the watcher now falls back to polling
- Fixed resumed `claude -p` sessions whose tools all come from MCP servers failing with "At least one tool must have defer_loading=false"
- Fixed turns failing with "API returned an empty or malformed response" when an LLM gateway returns the non-streaming reply as `text/plain`
- Fixed sustained high CPU usage and repeated tool-list requests when an MCP server sends `list_changed` notifications in a tight loop
- Fixed MCP OAuth mishandling client registrations: denying consent forced a new one, one for another redirect URI was reused, and a concurrent write could delete a valid one or keep a mismatched one
- Fixed tool search returning no match when Claude selects an MCP tool by its bare name instead of its full `mcp__server__tool` name
- Fixed Ctrl+O cancelling pending MCP server reconnects, and `/mcp` sent from Remote Control failing while the transcript view is open
- Fixed the Claude in Chrome prompt telling the model to load tools through ToolSearch when ToolSearch is unavailable
- Fixed cross-session messages held by the receiving session's permission-mode policy leaving no trace: headless senders now get a delivery notice, and `SendMessage` results no longer imply it was read
- Fixed Claude starting a second copy of a background command (such as a watch task or dev server) that was still running after the conversation was compacted
- Fixed `/model` warning about losing the conversation cache when switching back to the model the conversation actually ran on
- Fixed `/reload-skills` reporting a skill count that disagreed with the slash menu after `/cd`
- Fixed `/resume` and `/continue` showing only 1-2 sessions in fullscreen mode on short terminals
- Fixed `/resume` and `/teleport` keeping the previous conversation's file-read tracking, so Claude could edit files the resumed conversation had never read
- Fixed `--resume` dropping the 1M context window (`[1m]`) when the resumed session's model family differs from the configured default model
- Fixed artifacts attached with `/artifacts` disappearing from the session after `--resume`
- Fixed background sessions (`claude --bg`, `claude agents`) not watching the artifacts they publish for republishes made elsewhere
- Fixed custom agents, slash commands and output styles beyond the first not loading from a virtual drive that reports inode 0, such as an encrypted vault mounted as a Windows drive
- Fixed self-hosted runner sessions silently losing all host config (settings, skills, plugins, MCP servers) when the host config directory exceeds 64 MiB; added `--host-config-snapshot disk|memory`
- Fixed skills synced from claude.ai staying on disk indefinitely after signing out; copies not refreshed within `cleanupPeriodDays` now move to the recoverable trash at the next launch
- Fixed spinner tips suggesting commands that aren't available for your account type or are disabled in your session
- Fixed the `/add-dir` path input: the left and right arrow keys now move the cursor, and Enter adds only the typed path instead of also adding the highlighted completion
- Fixed text fields outside the main prompt moving a leading `!` to the end of what you typed (`!foo` came out as `foo!`)
- Fixed the interactive `/hooks` menu crashing when a hook matcher is named after an inherited object property such as `__proto__` or `constructor`
- Fixed a fullscreen rendering glitch where text kept a stale background color after the box around it lost its background
- Fixed Delete in st and Alt+arrow keys in rxvt-unicode not working in attached background sessions
- Fixed the terminal's replies to capability queries (`^[[?1;2c`) appearing at the shell prompt or in an editor when Claude Code exits, is suspended, or opens an editor right after starting
- Improved terminal rendering performance: large diffs and long transcripts render faster, with fewer slow frames
- Improved startup time slightly by skipping a redundant validation of built-in model data on every launch
- Improved hook feedback: while a SessionStart, UserPromptSubmit, PreToolUse or SessionEnd hook runs, the spinner says so with elapsed time, and Esc cancels a prompt waiting on a SessionStart hook
- Improved the spinner status during long thinking: it now reads "deep in thought" after 45s, and shows "picking the thought back up" while recovering from the output-token limit
- Improved dynamic workflows to pause when you hit your usage limit and continue automatically when it resets, instead of dropping the affected agents
- Improved Remote Control to leave fewer empty sessions on claude.ai when setup fails on a flaky network
- Improved the Claude in Chrome message in cloud sessions when the browser can't be reached: it now says the computer may be asleep before it suggests an install
- Improved `claude mcp serve`: a running tool call now sends a progress update every 30 seconds, so clients show it is still running and idle timeouts don't abort a long command that prints nothing
- Improved Foundry and Claude Platform on AWS sessions: an `alwaysLoad` MCP server that finishes connecting mid-conversation is usable on the next turn without a tool-search round trip
- Improved Markdown files published as artifacts: they now render as styled document pages (title header, document typography, syntax-highlighted code)
- Improved Artifact tool publish errors: a publish with no file now says to write the page to a file first, and an unsupported file type is reported before a missing favicon
- Improved the Artifact tool's error when a page declares a capability its contract version lacks: it now lists every supported capability and notes when a newer contract version has it
- Improved artifact watching: a session can now watch up to 10 published artifacts at once for republishes made elsewhere, up from 5
- Improved PDF @-mentions to say "page count unknown" instead of a page count guessed from the file size when pdfinfo cannot count the pages
- Improved `/mobile` to show a single QR code for claude.ai/mobile, which opens the right app store for your phone
- Changed auto mode so that a skill's or slash command's inline `!` shell commands follow default-mode permission rules instead of the classifier; a command no rule decides runs as a reviewed tool call
- Changed auto mode so a subagent reports back to its caller through a dedicated hand-back call that the safety classifier reviews, instead of its last message being reviewed after the fact
- Changed Monitor watches to always have a deadline (at most 30 minutes; 10 in single-prompt `-p` runs) and notify Claude to re-arm, replacing the no-timeout `persistent` option
- Changed the IDE selection indicator in the prompt to a `[⧉ …]` pill that wraps with the text instead of squeezing multi-line prompts; delete it with Backspace to leave the selection out
- Changed the default dynamic workflow size to small on Pro plans and lowered the medium size guideline from 15 to 10 agents
- Changed Claude apps gateway, Bedrock, Vertex AI, and Foundry sessions so that they no longer refresh a leftover claude.ai login that the session does not use
- Updated the bundled `claude-api` skill to enable `eager_input_streaming` on streaming custom tools, and to start deliverable-shaped Managed Agents work with `user.define_outcome`
- [VSCode] Added an Attach Open File setting that, when turned off, stops the open file from being added to messages; selected text is still attached
- [VSCode] Fixed the Hooks and Permission rules dialogs reporting a save that landed as failed, and the Hooks dialog going blank under a plugin-only policy lock or showing color codes in save errors
- [VSCode] Fixed Hooks dialog saves: no duplicate hook on replace, a header name retyped in other capitals keeps its secret, and settings.local.json is gitignored before the save returns
- [VSCode] Fixed session history showing only the current session when the workspace is on a Windows mapped network drive or SUBST drive
- [VSCode] Fixed the session list's Active filter hiding open idle sessions when Open is also checked in the filter menu
- [VSCode] Fixed a new chat switching back to the previous chat when the session list refreshed
- [VSCode] Fixed open tabs and the side bar keeping the old config folder until a window reload after `CLAUDE_CONFIG_DIR` changed in the `environmentVariables` setting
- [VSCode] Fixed console windows flashing on Windows when the extension runs background commands such as git, ripgrep, and the sign-in status check
- [VSCode] Fixed the prompt cache clock's hover text appearing only after a delay, and the auto-compact icon showing the browser's own tooltip beside its popup
- [VSCode] Improved the Hooks dialog: a save refused because of the settings file itself now opens a popup with an "Open settings file" button and the reason behind "Copy error"
- [VSCode] Changed the on state of toggle switches from Claude orange to the editor theme's button color
- [Claude Code on the web] Fixed a cloud session sometimes taking about ten minutes to respond after its process exited while the session still looked live; sending a message now restarts it right away
- [Claude Code on the web] Changed the Routines page on claude.ai/code to a new layout with Yours and Templates tabs and two-column routine cards that show run status, and removed its calendar view
- [Claude Code on the web] Added a Custom network access option to the Cloud environments editor in admin settings, with the same allowed-domains list the environment dialog on claude.ai/code offers
- [Claude Code on the web] Improved the Cloud environments admin page: it shows the default environment for Claude Tag and Claude Code, with a link to change it, and marks the recommended kind to create
- [Claude Tag] Fixed Claude in a channel where it stays active losing its working context about once an hour when the conversation is mostly in threads; thread activity now keeps it from being reset
- [Claude Tag] Fixed a thread that asked Claude to watch a pull request no longer hearing about CI failures, comments and reviews after Claude was restarted in that thread
- [Claude Tag] Fixed deleting the first message of a thread Claude had already replied in not ending Claude's work there; it now stops, as it did when a message with no replies was deleted
- [Claude Tag] Fixed Claude holding back a post because of an earlier instruction addressed to a different bot or assistant; only instructions addressed to Claude bind it, and it asks when unsure
- [Claude Tag] Fixed the reply-mode card Claude posts on joining a busy channel saying it "sees a lot of automated posts" when the channel is only chatty or large; the card now names the real reason
- [Claude Tag] Improved the Environment picker in Claude Tag admin settings: options are labeled Anthropic-hosted or self-hosted, with links to edit that environment or create one
- [Code Review] Fixed a pull request in a repository reviewed once per PR sometimes getting no review when a commit arrived while its review was waiting to start; it now reviews the requested commit
- [Code Review] Fixed Code Review occasionally posting the same findings two or three times when GitHub reported an error for a review it had in fact created
- [Code Review] Fixed follow-up reviews re-posting a security finding a person had already resolved when a later push moved the lines it was anchored to
- [Code Review] Fixed reopening a finished /ultrareview cloud session in the Claude app starting the whole review over again unprompted
- Windows: Fixed PowerShell commands failing with "Exit code 1" and no output when the session's temp output path reaches 260 characters

## 2.1.270

- Fixed read-only git commands in Bash unexpectedly asking for permission after a session had been running for a while (regression in 2.1.269)

## 2.1.269

- Added `claude plugin eval`: run a plugin's eval suite against Claude Code and get scored, reproducible results (JSON + HTML report); see `claude plugin eval --help`
- Added `/output-style [name]` to list and switch output styles, including over Remote Control and in cloud and other headless sessions
- Added a diff of the files a Bash command changed to the Bash tool result when the Bash tool handles file edits (setting `bashEditDiffEnabled`)
- Added `OTEL_METRICS_INCLUDE_REPOSITORY` to tag OpenTelemetry metrics and events with `vcs.*` repository attributes; commit events get `vcs.ref.head.*` with `OTEL_LOG_TOOL_DETAILS`
- Added `CLAUDE_CODE_GATEWAY_MODEL_DISCOVERY_TIMEOUT_MS` to extend the LLM gateway `/v1/models` discovery timeout (default 3s)
- Added a spinner tip suggesting `/focus` for a view with just your prompt, a one-line work summary, and the response
- Added `CLAUDE_CODE_WORKFLOW_MAX_CONCURRENT_AGENTS` (1–256) to raise the Workflow tool's per-run concurrent agent limit for inference-bound fan-outs
- Fixed the prompt cache being partially invalidated on the turn after a response was cut off at the output-token limit and automatically resumed
- Fixed a case where resuming a session after interrupting Claude mid-thought could change how earlier context was re-sent, hurting prompt-cache reuse
- Fixed F1/F2/F4 not working in kitty-protocol terminals and Delete in st, Alt+arrows acting as Escape in rxvt-unicode, and Shift+punctuation typing the unshifted key in WezTerm (regression in 2.1.247)
- Fixed remote and headless sessions reporting "waiting for your input" while background agents were still running (set `CLAUDE_CODE_BG_TASKS_REPORT_RUNNING=0` to restore the old behavior)
- Fixed the terminal's replies to capability queries (`^[[?1;2c`) appearing as stray text at startup in some terminals
- Fixed rows at the top or bottom of the transcript going blank in fullscreen after resizing the terminal
- Fixed a deny or ask permission rule starting with `!` applying beyond the settings source that wrote it; such a rule now applies only within its own source, and a bare `!` negation is ignored
- Fixed the git status Claude is told after a compaction: it is now the current status, not the one from the start of the session
- Fixed synced plugin MCP servers not connecting when a remote session resumes
- Fixed resumed headless sessions losing a turn's replies when the model was switched or a request was retried mid-turn
- Fixed terminal escape codes, line breaks and oversized text from a background task's on-disk record reaching the task list and task notifications when work is resumed
- Fixed CMYK JPEG images failing to attach with "cannot decode"; they are now converted and resized like other JPEGs
- Fixed the managed settings approval dialog not naming the collector for a gRPC telemetry endpoint set without a scheme
- Fixed plugin `headersHelper` consent prompts showing a URL path that could be misread as a different host
- Fixed plugin errors showing `[redacted URL]` in place of a relative Windows path with a folder name that starts with `@`
- Fixed missing cursor in the permission-rule, auto-mode-rule, add-directory, session-rename and feedback-review text fields when the terminal's native cursor is enabled
- Fixed repeated clicks on a `/fork` receipt, each under a second apart, never backgrounding the session right away while it waited for the current tool to finish
- Fixed plugin LSP servers that reject `shutdown` params (e.g. rust-analyzer) being left running at session end; `exit` is now sent even if `shutdown` fails
- Fixed the attribution reminder overriding a CLAUDE.md or memory rule against commit and pull request attribution; lines set by managed settings still apply
- Fixed prompt suggestions being dropped for text in Japanese, Chinese, Thai and other languages written without spaces between words
- Fixed synchronized output being assumed from the terminal's name in GNOME Terminal and Konsole versions that do not support it
- Fixed `permission_denials` in `--output-format stream-json` results omitting Read, Edit and Write calls blocked by a path-scoped deny rule
- Fixed sessions run through the SDK or the desktop app showing an unknown status in other sessions' agent list
- Fixed `/insights` failing on Bedrock, Vertex, Foundry, and gateway deployments whose account can't reach the default Opus model by using the session model there instead
- Fixed organization policy limits not loading for the session when another Claude Code process refreshed the login at the same moment
- Fixed Claude Desktop sessions using Bedrock, Vertex, or a gateway not getting the contextual "what Claude needs" turn-end notification text
- Fixed MCP servers reconnecting when an updated config only changed the order of the server URL's query parameters
- Fixed the prompt box's top border splitting into extra lines when viewing a background agent whose name or description has line breaks or is wider than the terminal
- Fixed sessions getting permanently stuck on "Prompt is too long" when auto-compaction had no complete earlier exchange to summarize (mostly Agent SDK sessions with very large prompts)
- Fixed `/goal` runs silently stalling after API errors, network drops, or token limits: the goal now retries with backoff, or pauses and says why, including until a usage limit resets
- Fixed prompt cache misses in cloud sessions by waiting briefly for server configuration before the first request
- Fixed `/btw` answers that contained made-up tool calls and output: the side question is now told not to write them, and any that appear are flagged as not executed
- Fixed `CLAUDE_CODE_RESUME_INTERRUPTED_TURN` re-running a turn that had failed with an API error over 6 hours earlier, or longer ago than `CLAUDE_CODE_RESUME_INTERRUPTED_TURN_MAX_AGE_MS` when set
- Fixed organization plugins enabled through managed settings not loading in headless sessions and on Claude Desktop (once Desktop bundles this CLI version); they load from the next session
- Fixed plugin archives extracted for a session being readable by other local users, extracted files keeping world-writable bits from the archive, and stale files surviving re-extraction
- Fixed `Edit()` deny rules and the write-path check not applying to the file a Bash `tee` command writes; a `Bash(tee:*)` allow rule no longer covers destinations outside the working directories
- Fixed stray characters like `22c`, or a terminal's color or version reply, being typed into the prompt at startup over slow connections (ssh, browser terminals)
- Fixed the terminal's block cursor showing under the interface in rxvt-unicode after leaving or re-entering fullscreen
- Fixed the cursor block staying visible after returning from an external editor in fullscreen mode on rxvt-unicode
- Fixed the interface being drawn twice after returning from an external editor (Ctrl+G) outside fullscreen mode
- Fixed the interface being drawn twice in Konsole after returning from an external editor
- Windows: Fixed PowerShell tool commands sent to the background stopping when Claude Code exits
- Improved the `/diff` panel to open fully rendered in one step instead of showing a loading state first
- Improved prompt suggestion filtering for Japanese, Chinese and Korean text: mixed-script and single-word suggestions are kept, and meta or evaluative text is dropped as it is for English
- Improved the Skill tool's "Unknown skill" error to name the plugin skill's full name when a bare name matches exactly one plugin skill
- Improved keyboard support over SSH and in unrecognized terminals: terminals that answer the kitty keyboard query (such as foot and Alacritty 0.16+) now get Shift+Enter and Ctrl+Shift shortcuts
- Improved responsiveness in long sessions: transcript updates no longer re-process the whole conversation to build the collapsed tool-use summaries
- Improved first-party sessions with telemetry disabled: an `alwaysLoad` MCP server that finishes connecting mid-conversation is usable on the next turn without a tool-search round trip
- Changed `/ultrareview --post` to post the PR comment directly when the findings arrive and print the comment link, instead of starting a second cloud session to post it
- Changed artifact database reads that save into the session scratchpad so they no longer stop for working-folder approval
- Changed skills synced from claude.ai in cloud sessions to be named `anthropic-skills:<name>`, matching Claude Desktop; the bare name still works when nothing else uses it
- [VSCode] Added an agent map: an "N agents" footer pill opens a map of the session's sub-agents with per-agent cards, Stop agent, and read-only transcripts
- [VSCode] Added a Hooks dialog to the command menu for viewing hooks and adding, editing, or removing them in user, project, and local settings; managed, plugin, and session hooks stay read-only
- [VSCode] Added live progress rows for running subagents under the tool-call groups in Focus view
- [VSCode] Added a Permission rules dialog that lists permission rules and adds or removes them in user, project, and local settings; startup-option, session-only, and managed rules stay read-only
- [VSCode] Added a Cancel button to the Switch account screen that returns to your session as the current account
- [VSCode] Fixed Focus view showing a turn started by a delivered plain-text prompt, such as a scheduled task's, as part of the previous turn
- [VSCode] Fixed the footer's prompt cache clock hiding its minutes when the panel is narrow
- [VSCode] Fixed the session list keeping sessions from the default folder when `CLAUDE_CONFIG_DIR` is set in a settings file or the `environmentVariables` setting
- [VSCode] Fixed a plan preview that finished loading late sometimes hiding its comment box or showing an older plan
- [VSCode] Fixed a plan preview accepting comments that went nowhere after its Claude tab closed
- [VSCode] Fixed the prompt cache clock and reopen notice for a session compacted after its last reply and then closed, which now reads as cold when reopened
- [VSCode] Fixed a session renamed in the extension while Remote Control is on keeping its old name on claude.ai/code
- [VSCode] Fixed the "Enable Remote Control for all sessions" toggle keeping its last position after the setting was reset to default from a terminal
- [VSCode] Fixed restored Claude tabs not counting as open in the session list after a window reload until clicked, and their row opening a second tab
- [VSCode] Fixed Switch account making a tab forget its dismissed usage-limit warnings when you sign back in as the same account
- [VSCode] Fixed a session rename being replaced by the generated name after a window reload when the session was renamed during a long turn
- [VSCode] Fixed the sidebar usage meter keeping a stale per-model weekly limit row after the account loses that limit
- [VSCode] Fixed a rare case where an @-mention sent with the keyboard shortcut while a new chat view was still starting could be inserted into the input long after the keystroke
- [VSCode] Fixed the session list jumping down when the Account & usage header appeared a moment after opening the Claude side bar
- [VSCode] Improved documents and messages written for someone other than the user: Claude now writes them for that audience and names it at the top of its reply
- [VSCode] Improved screen reader and keyboard accessibility in the slash-command menu, @-mention menu, output-style picker, Send/Stop button, permission and question cards, and onboarding checklist
- [VSCode] Changed the current-file chip in the message box: an X now removes it, replacing the Hide toggle
- [VSCode] Removed the Claude Code items from a session tab's right-click menu and the editor title bar's "..." menu; they could not act on the tab the menu was opened on
- [Claude Code on the web] Added taking back a queued message in a cloud session before Claude reads it: remove it from the queue, or press Esc or Up, and the text returns to the message box
- [Claude Code on the web] Fixed `/model default` in a cloud session leaving every later message failing in organizations that restrict which models Claude Code can use
- [Claude Code on the web] Fixed one-off scheduled routines occasionally running a second time after a transient server error
- [Claude Code on the web] Fixed routine runs that use subagents sometimes being treated as finished too early, which could skip the retry after a real failure or start a duplicate run
- [Claude Code on the web] Fixed file links in cloud session transcripts opening a GitHub 404 when Claude was working from a subfolder of the repository
- [Claude Code on the web] Changed the Cloud environments admin page to list every environment instead of capping each table at five rows behind a Show more control that could be unreachable
- [Claude Code on the web] Changed claude.ai/code for Free-plan users to open the plans page with a path to upgrade, instead of a "Disabled by org admin" page with no way forward
- [Claude Tag] Added a confirmation dialog before Connect all or Disconnect on a GitHub installation in admin settings, to guard against accidental organization-wide changes
- [Claude Tag] Fixed threads occasionally going silent after a failed turn because the failure notice was dropped when Slack briefly rate-limited it; the notice is now retried
- [Claude Tag] Fixed Claude accepting a switch to a model your organization hasn't enabled and then quietly answering with a fallback model; it now declines and says an admin can enable it
- [Claude Tag] Fixed a table posting as raw pipe text when Claude attached files to the same message; the table now posts as a normal reply and the files follow with a plain caption
- [Claude Tag] Fixed `@Claude !restart` at the top level of a channel where Claude isn't active starting an unrelated conversation; it now privately says there is nothing to restart
- [Claude Tag] Fixed plugin rows in Slack access settings showing an unlabeled raw ID with no way to turn the plugin off; they now show its name and link to the bundle that manages it
- [Claude Tag] Fixed the shared-session banner and Share dialog on sessions started from Slack claiming the whole organization could open the link; they now name the Slack channel's audience
- [Claude Tag] Improved load time of the admin settings page and its Slack channel picker, most noticeably for organizations with many channels or several connected workspaces
- [Claude Tag] Improved scheduled routines in Slack channels: a routine run can now reply in an existing thread instead of always posting a new top-level channel message
- [Claude Tag] Improved the timestamp on Claude's live progress checklists to show each reader's local time and how long ago it was updated, instead of a fixed UTC time

## 2.1.268

- Added to the Claude apps gateway: with `pricing:` set in `gateway.yaml`, signed-in Claude Code clients receive the same rates through managed settings, so `/cost` and telemetry match the spend meter
- Added a startup warning for gateways when `access_control.allow_cidrs` is empty, and a one-time warning the first time a request arrives from a public address
- Added the `gatewayInternalNetworks` managed setting, letting administrators allow `/login` to a Claude apps gateway on their organization's own public IPv4 block
- Added `claude self-hosted-runner --remove-session-state` (default off): delete each session's per-session directories under `<base-dir>/_sessions/` when the session ends
- Added `configDirectory` to the output of `claude auth status --json`
- Added `--json` to `claude plugin install`, `uninstall`, `update`, `enable` and `disable`, and `errorDetails`/`noteDetails` to each row of `claude plugin list --json`
- Added browser-tab icons for published artifacts, chosen by Claude to match each page
- Fixed every turn failing with HTTP 400 on third-party Anthropic-compatible endpoints (`ANTHROPIC_BASE_URL`) since 2.1.265: a regex in the Artifact tool's input schema that those endpoints reject
- Fixed WebFetch hanging indefinitely on a server that keeps the response open without finishing; a fetch now fails after 300 seconds. Set `CLAUDE_CODE_WEBFETCH_DEADLINE_MS` to override the deadline (0 turns it off)
- Fixed a respawned in-process teammate picking up tools or a system prompt from a same-named agent file in a folder you have not trusted
- Fixed sustained high CPU usage: a busy loop in long-running idle sessions no longer pins a CPU core, and rapid terminal focus reports during a session recap no longer keep the CPU high
- Fixed Claude sometimes replying "your message came through empty" after an MCP tool call
- Fixed deny and ask permission rules on symlinked directories (`/etc`, `/tmp`, `/var` on macOS; `/bin` on Linux) not applying when a path was given by its real location, and Bash commands ignoring deny rules written on a symlinked path spelling
- Fixed a case where a Read or Edit deny rule did not apply when an `env -C`, `eval` or similar command the permission checker cannot analyze was on the same line
- Fixed plugin and marketplace errors showing a token or password from a git source URL
- Fixed `/mcp` and `/plugin` server details, `claude mcp list`/`get`, and MCP login errors showing secrets resolved from `${VAR}` placeholders in MCP configs
- Fixed prompt caching and extended thinking breaking mid-session for SDK sessions using `excludeDynamicSections`: the first message is no longer re-rendered each request
- Fixed entitled users being told a model is restricted after restart or in the Desktop Code tab when a cached model-access denial was stale
- Fixed a running session silently switching to the organization's default model when another Claude Code process refreshed a stale model-access entry
- Fixed long-context 429s on Fable models showing the usage-credits consent prompt instead of the 1M-context message on Pro and Team plans
- Fixed workload identity federation via a profile (as claude-code-action configures it): processes sharing the profile could fail mid-run with `401 … jti reused`
- Fixed MCP server OAuth sign-in failing with "No available ports for OAuth redirect" when the local callback port range can't be bound
- Fixed the conversation summary produced by `/compact` and auto-compact mangling text that contained `$` sequences
- Fixed resuming a conversation that ended with `/compact`: its restored-file notes now load in the same order on every resume
- Fixed SDK prompt suggestions, side questions and `/rename` sending the conversation from before a compaction
- Fixed `@` file and `/` command suggestions not appearing after recalling a previous prompt with the up arrow and editing it
- Fixed `claude agents`: pressing ← again at a natural pace to go back to the agent list no longer gets ignored until you pause for over a second
- Fixed `claude agents` session delete getting stuck when a worktree can't be removed: the message names the cause and next step, and for a git worktree ctrl+x again deletes the directory anyway
- Fixed background agent and workflow rows in the agents panel expanding to many lines when their text contained line breaks
- Fixed Claude in Slack sessions losing their Slack tools when org managed settings set an MCP allowlist
- Fixed Claude in Chrome asking to allow the host "https" when a navigation URL had a scheme but a host that could not be parsed
- Fixed the spinner wrapping onto several lines when the current task's label is long; the label and the "Next:" task line now stay within one terminal row
- Fixed the `/bug` and `/feedback` description field showing no cursor when the terminal's native cursor is enabled
- Fixed Remote Control sessions served by `claude remote-control` showing a generated name instead of their session title in `ListAgents`
- Fixed `claude plugin validate` rejecting plugin paths whose directory name begins with two dots, which the plugin loader accepts
- Fixed plugins silently skipping a default monitors file or root SKILL.md that could not be checked
- Fixed WebFetch's error for localhost and other dotless hostnames to explain why the URL is refused and suggest curl
- Fixed PermissionRequest hooks not firing in `--print` mode
- Fixed policy-helper warnings not printing on headless (`-p`) runs
- Fixed `/resume` listing a `/fork` background session under its parent's name instead of its own `⑂` fork name
- Fixed `/remote-control` and other claude.ai-gated commands to suggest `/login` when signed out instead of showing a Claude for Enterprise migration message
- Fixed `CLAUDE_CODE_SESSIONEND_HOOKS_TIMEOUT_MS` not extending SessionEnd hooks that have no per-hook `timeout` (they were still cancelled after 1.5 seconds)
- Fixed `/autofix-pr` and other cloud-session commands saying to retry or install the Claude GitHub App when no GitHub account is connected; they now point to `/web-setup` or the web connect page
- Fixed cloud-session commands such as `/teleport` and `/remote-env` to explain when an organization policy turns them off, instead of answering "Unknown command"
- Fixed Bash sandbox instructions over-stating confinement: no unenforced path lists when filesystem isolation is off, and strict mode no longer claims commands can never run unsandboxed
- Improved fullscreen mode: adding or removing a prompt line (Shift+Enter) now repaints as fast as typing a character instead of re-rendering the visible transcript
- Improved `--continue` / `--resume`: the conversation appears immediately instead of waiting for SessionStart hooks, and the first message no longer re-reads the whole transcript
- Improved responsiveness during tool-heavy turns by no longer redrawing the transcript for a hidden per-tool-batch reminder
- Improved startup time in projects with `.claude/workflows/` scripts: listing them no longer parses each script
- Improved auto mode denials: the message Claude receives now names the rule that blocked the action and asks Claude to try a safer method and finish unrelated work before stopping to ask you
- Improved Claude in Chrome: long page reads now stay inline instead of being saved to a file and read back
- Improved the MEMORY.md truncation warning to say how many lines were cut and where the cut starts
- Improved the terminal permission prompt for artifacts: it now leads with the ask's question
- Improved the prompt footer: an editor or `/diff` selection now shows inside the prompt input, and fullscreen mode shows Remote Control status in the header instead of the footer
- Improved the "Usage credits required for 1M context" message to say that usage credits turned on mid-session take effect after restarting Claude Code
- Improved `/plugin`: installing, enabling or disabling a plugin now takes effect when you close the menu; `/reload-plugins` is no longer needed afterwards
- Changed the system prompt on Bedrock, Vertex and Foundry to deliver environment, model and settings details as attachments, matching first-party sessions
- Changed Bedrock, Vertex and Foundry sessions to keep the tool list byte-stable across a conversation (late-connecting tools load deferred instead of rewriting it), matching first-party sessions
- Changed the task-tracking tools (TaskCreate/Get/Update/List, TodoWrite) to be offered only on Claude 3.x, Opus 4.0–4.7, Sonnet 4.0–4.6, Haiku 4.5; set `CLAUDE_CODE_ENABLE_TODO_TOOLS=1` elsewhere
- Changed the artifact data-edit permission prompt in the terminal to a card that shows the document count and who can open the artifact
- Changed local Cowork sessions set to skip all approvals: the Artifact tool now refuses a local file outside the session's folders, or behind a symlink, instead of reading it without asking
- Changed plain `WebFetch` deny and ask rules to no longer apply to Artifact tool reads and updates; use an `Artifact` rule (or `WebFetch(domain:claude.ai)`) to block or gate them
- Changed the "N MCP servers need authentication" startup notice to announce each server once instead of at every launch
- [VSCode] Fixed the session list, settings toggles, and chat tabs when `CLAUDE_CONFIG_DIR` is set in a settings file or the `environmentVariables` setting
- [VSCode] Fixed the model pill, model picker and command menu going blank in open tabs for a few seconds after a login, logout or account switch
- [VSCode] Fixed Auto disappearing from the mode picker in new-tab or just-reloaded conversations when a project or local setting overrides the model named in `~/.claude/settings.json`
- [VSCode] Fixed session names reverting to the last prompt after a window reload when a SessionStart hook is configured
- [VSCode] Fixed the footer's model pill and Remote Control pill waiting for the new tab's Claude process to start when another tab in the window is already up
- [VSCode] Fixed a second Claude process running through its full startup when a session tab's launch arrived more than half a second after its config read
- [VSCode] Fixed resuming a session from the session list ignoring `claudeCode.preferredLocation: "sidebar"` (it always opened a panel), and programmatic opens resetting that setting to "panel"
- [VSCode] Fixed Windows issues: the WSL install prompt no longer appears on machines without WSL installed, and IDE diagnostics are now returned correctly for Windows files when WSL is installed
- [VSCode] Fixed the custom style builder saving a User level style in a folder the CLI does not read when `CLAUDE_CONFIG_DIR` is set through settings
- [VSCode] Added Left and Right arrow keys to change where an always-allow permission rule is saved, for keyboard and screen reader users
- [VSCode] Added a "Claude Code: Focus last message" command that moves keyboard focus to the newest message in the conversation, for keyboard and screen reader users
- [VSCode] Changed the Manage plugins dialog to apply installs, enables, disables and uninstalls to open sessions without a restart
- [VSCode] Changed some artifact permission prompts to omit the "don't ask again" choice, matching the terminal
- [Claude Code on the web] Fixed cloud sessions running longer than about six hours silently losing files saved to persisted session folders; saves now persist for up to a day
- [Claude Code on the web] Fixed "Invalid effort level" errors when a routine resumes a session, or a session starts with no set effort, in orgs where an admin caps a model's effort
- [Claude Code on the web] Improved routine creation from a conversation: when the new routine has no connectors, Claude now says so and how to add them instead of only confirming it
- [Claude Tag] Fixed the admin settings page hanging on a loading skeleton or going blank after a transient load failure; a section that fails to load now shows a Retry button
- [Claude Tag] Added a link from a Slack channel's configure page back to the organization's Claude in Slack admin settings
- [Claude Tag] Fixed a Slack Enterprise Grid channel losing its Claude settings (repository, environment, access) after a Slack admin moved it to another workspace
- [Claude Tag] Improved how Claude explains a blocked action: it now says whether a permission check, its own decision to confirm first, or missing access stopped it
- [Claude Tag] Improved reply speed: Claude now runs several read-only lookups (searching Slack, reading a thread, finding people) at once instead of one after another
- [Claude Tag] Improved formatting of comparisons: sentence-length comparisons now come as lists instead of wide tables that scroll sideways, and long table cells wrap
- [Claude Tag] Fixed `@Claude !restart` in a thread with its own session sometimes also posting a contradictory "this thread is handled by the channel session" notice
- [Claude Tag] Improved the message shown when your Claude account is in a different organization than the Slack workspace: it now explains how to connect the workspace to your org
- [Claude Tag] Fixed Markdown links whose URL is wrapped in angle brackets showing as literal bracket text in Slack instead of a clickable link
- [Claude Tag] Fixed a workspace guest's top-level @mention in a channel where guests may use Claude sometimes getting a "your Slack account isn't connected" reply instead of an answer
- [Claude Tag] Fixed a channel's long-running session being replaced with a fresh one mid-conversation; the scheduled refresh now waits until the channel and its threads are quiet
- [Claude Tag] Fixed channel-settings cards clicked more than once telling the proposing session the change was refused after it had already applied; the outcome is now sent once
- [Claude Tag] Changed memory in public channels: each channel now keeps its own notes, and Claude no longer recalls notes it saved in other public channels; workspace notes stay shared
- [Code Review] Added a note under the still-open findings list in follow-up reviews: resolving a finding's thread, not just replying to it, stops later reviews from counting it as open
- [Code Review] Fixed reviews sometimes ending as incomplete when one of the agents verifying a finding failed midway; the review now replaces that agent and reaches a verdict
- [Code Review] Fixed a push-triggered review that was queued behind a running review still posting after the pull request had been converted to draft
- [Code Review] Fixed reviews ignoring a directory's CLAUDE.md conventions when the PR edited a root file (e.g. README.md) that only shares a name with a file that CLAUDE.md lists

## 2.1.267

- Added `maxEffortLevel` setting (top-level or per model under `modelSettings`): caps the effort level on every provider, including Bedrock, Vertex and Foundry; users can still pick a lower level
- Added `--system-prompt-snapshot off` to render the system prompt fresh on every request instead of reusing the conversation's recorded prompt (for iterating on prompt text)
- Fixed Cowork scheduled tasks in the cloud failing at startup for organizations whose managed settings require sandboxing
- Fixed `/context` and other local command output rendering blank on mobile clients
- Fixed shift+enter and option+backspace not working after reconnecting to a tmux or ssh session inside an agent view
- Fixed the dim last-prompt header not appearing at the top of the conversation when scrolling up in fullscreen mode
- Fixed Workflow `agent()` calls with large output schemas being refused in auto mode instead of being checked by the safety classifier
- Fixed a case where a marketplace entry path containing a backslash could bypass the containment check for fetched marketplaces on macOS and Linux
- Fixed expired AWS or Google Cloud credentials under a host app such as Claude Desktop retrying ten times with a generic "request failed" before the re-authenticate error appeared
- Fixed resuming a session after `/compact` or another slash command ran via `-p --resume`: a spurious "Continue from where you left off." turn is no longer inserted
- Fixed resuming a large session (transcript over 5 MB): parallel tool calls and their hook output are no longer dropped from the reloaded conversation
- Fixed managed `allowedHttpHookUrls`, `httpHookAllowedEnvVars` and `allowedChannelPlugins` to admit nothing, not everything, when unreadable
- Fixed `/login` on machines whose managed settings require Claude apps gateway sign-in: Esc now closes the dialog instead of doing nothing
- Fixed artifact publishes cut off by a dropped connection mid-upload: they now retry once when Claude Code can tell the upload never completed, instead of reporting an unknown outcome
- Fixed `effort:` frontmatter on custom commands, skills, and subagents being ignored on models whose default effort is still pinned (Opus 4.7, Opus 4.8, Fable 5)
- Fixed artifact publish failing with an unhelpful error when the page file isn't valid UTF-8 or contains a replacement character (U+FFFD); the error now names the line and column to fix
- Fixed `claude agents` `@` directory menu not listing repositories created after the session started
- Fixed Remote Control clients that join a Claude Desktop or VS Code session showing a stale permission mode until it was changed again
- Fixed `claude remote-control` exiting and dropping every attached session when its server credential expires (about 30 days after start); the host now re-registers and keeps going
- Fixed the usage-limit warning flickering on and off during a session when requests for different models or modes report different limit windows
- Fixed earlier reasoning being dropped when an MCP server re-sends, or a built-in tool re-renders, a tool the model already loaded
- Fixed a tool that disappears mid-conversation, from a disconnected MCP server or an upgrade, rewriting the tool list and discarding earlier thinking
- Fixed a background worker forked from a conversation adding EnterWorktree to the conversation's tool block mid-session, which broke prompt-cache reuse
- Fixed mid-session MCP and plugin tools being added to the tool list in sessions without ToolSearch, which broke prompt-cache reuse; supported models now receive them as deferred definitions
- Fixed switching models with /model re-sending every tool definition (a prompt-cache miss); commit and PR attribution text now arrives as a conversation note that updates on model changes
- Fixed resumed sessions rewriting the inline tool set when an MCP connector reconnects at a different moment than before
- Fixed resumed sessions re-rendering tool descriptions instead of replaying the recorded ones when the first turn ran a tool
- Fixed prompt-cache misses and dropped extended thinking when a claude.ai connector's tools change between a session and its resume
- Fixed resumed sessions rewriting earlier MCP tool announcements (and dropping extended thinking) before their connectors reconnect
- Fixed a prompt-cache break when a print-mode (`-p`) conversation is resumed interactively: the system prompt prefix no longer changes
- Improved the `/diff` panel: it no longer flashes "0 files changed" and a spinner before settling, and its empty state is centered in the panel
- Improved the Bash tool's description guidance so Claude describes what a command does in plain words instead of echoing the command
- Improved sandbox guidance so Claude suggests `/copy` when clipboard commands such as `pbcopy` fail inside the sandbox
- Improved `--resume` first-render time for sessions with many Bash tool calls
- Improved prompt input responsiveness: keystrokes no longer occasionally wait a frame behind spinner or streaming repaints
- Improved prompt-cache stability: subagents and sessions started with `--system-prompt` or `--append-system-prompt` now record the system prompt and tool definitions once instead of re-rendering them
- Improved Artifact tool publish errors: when a publish is refused, the message now says why and what to do about it
- Self-hosted runner: Changed `--use-anthropic-git-proxy` to be reported to the server at registration and to print a warning for each session that still clones through the legacy git proxy
- Gateway: Changed `forward_user_identity` upstreams to return a 429 as-is to a developer whose email was forwarded, instead of failing over to the next upstream, so the proxy's per-user limits hold
- [VSCode] Fixed the extension host hanging at 100% CPU when forking, editing an earlier message, or rewinding in a conversation whose saved transcript contains a cyclic parent link
- [VSCode] Fixed pasting a screenshot on WSL2/WSLg inserting raw image bytes into the chat input; the image is now attached when the clipboard provides it, otherwise the paste is ignored
- [VSCode] Fixed chat diff blocks always rendering with a dark editor theme; they now follow the active VS Code color theme, including high contrast
- [VSCode] Fixed mixed right-to-left and English text rendering in the wrong order while typing in the message input
- [VSCode] Fixed accepting an edit in the diff view on a file with Windows (CRLF) line endings failing with "String not found in file"
- [VSCode] Fixed @-mentions dropping files whose paths contain spaces
- [VSCode] Fixed the sessions list view failing to load in windows connected over Remote-SSH when the workspace folder exists only on the remote host
- [VSCode] Fixed runaway ripgrep processes when viewing files in large or symlink-heavy workspaces
- [Claude Code on the web] Fixed GitHub Enterprise Server sessions showing your GitHub account as disconnected once its token expired; PR and issue operations now refresh it automatically
- [Claude Code on the web] Fixed `gh` and GitHub API calls failing in organizations without the Claude GitHub App; they now use your connected GitHub account and say so when none is connected
- [Claude Tag] Added a "Use a custom connector" link to the preset connection forms in Claude Tag admin settings, so you can switch to a custom connection without starting over
- [Claude Tag] Fixed Claude replying "The API rejected the request as invalid" when the organization has run out of usage credits; the reply now says so and explains how to add more
- [Claude Tag] Fixed thread requests to edit or delete a message Claude posted at the channel's top level being answered with a correction instead of reaching the session that posted it
- [Claude Tag] Fixed **Connect** on Tool access requests under Admin settings > Review requests failing with "Authorization failed" or showing the requested access bundle as deleted

## 2.1.266

- Fixed a 2.1.265 regression affecting LLM-gateway and proxy setups: the undocumented `CLAUDE_CODE_USE_GATEWAY` environment variable, previously ignored unless `ANTHROPIC_BASE_URL` and `ANTHROPIC_AUTH_TOKEN` were both set, began forcing Cloud-gateway sign-in on its own in 2.1.265, so configurations that set it alongside an API key, `apiKeyHelper`, or custom auth headers failed every request with "Not signed in to the Cloud gateway". The variable on its own is ignored again; no configuration change is needed

## 2.1.265

- Added `user.email` and `user.groups` to the telemetry Claude Desktop and Cowork send through a Claude apps gateway, matching terminal sessions
- Added support for pointing `--plugin-dir` at a folder of plugins: each child folder with a manifest loads, and children added or removed while running are picked up
- Added a 1 GB cap on tool results saved to disk; the in-conversation preview says when a saved file was truncated
- Fixed resuming a foreground-spawned subagent changing its tool list and system prompt prefix, which broke prompt-cache reuse for that agent
- Fixed agent teammates and resumed subagents moving SubagentStart hook context and preloaded skills out of the prompt prefix on later turns, which broke prompt-cache reuse
- Fixed resume after the previous process died while a tool was running: the last prompt is no longer rewritten, and the interrupted tool call is kept and marked interrupted
- Fixed `/model opusplan[1m]` being rejected with "Model not found"
- Fixed syntax-highlighted code in permission prompts and messages sometimes omitting a character after a Ruby `?`, Erlang `$`, or Perl `$` sigil
- Fixed the fullscreen transcript jumping by one row whenever the slash-command or @-file suggestion list opened or closed
- Fixed a plugin path containing a backslash bypassing the symlink containment check on macOS and Linux
- Fixed plugin directories whose names begin with two dots being wrongly refused as outside the plugin root
- Fixed VS Code and SDK sessions occasionally requiring re-login when a session was closed while refreshing its token
- Fixed Remote Control sessions sending the end-of-turn signal before the reply's last message, which could show a reply as finished in the Claude app before its last part arrived
- Fixed background (`--bg`) sessions occasionally being retired mid-turn when a message arrived just before the idle timeout
- Fixed Claude Code's own git status and diff probes running clean filters configured by a nested repository inside the working tree
- Fixed the advisor tool and its instructions being re-decided per request from the request's model; the decision is now made once and announced in the conversation when it changes
- Fixed artifact publish accepting connector tool names the connector doesn't expose; the publish is now refused when none of the declared tools exist, and warned when only some don't
- Fixed `/add-dir <subdirectory>` refusing to load a subdirectory's agents when managed settings lock only skills to plugins, and promising agents when only agents are locked
- Fixed two-key keyboard shortcuts cancelling silently when the second key arrived more than a second later, as happens inside tmux; they now wait 3 seconds and show a notice when they time out
- Fixed forked skills (`context: fork`) not streaming their kickoff prompt and, with `--forward-subagent-text`, their text turns as progress events in stream-json
- Fixed a plugin's default component folder that the OS cannot check, such as a symlink loop, being silently skipped; it is now reported in `/plugin` with the error code
- Fixed the Claude apps gateway's OTLP telemetry relay pausing all forwarding to a collector for 30 seconds after it rejected a few payloads as malformed or too large
- Fixed `/plugin` Discover/Browse and `claude plugin list --json --available` showing no description or display name for marketplace plugins whose metadata lives only in their `plugin.json`
- Fixed `/login` showing "no gateway URL is configured" when re-run in a session that signed in to a Claude apps gateway set by managed settings
- Fixed `/model` claiming a model was "saved as your default" when the settings file couldn't be written; it now says the save failed and why
- Fixed `/clear` from Remote Control waiting on SessionStart hooks and on open terminal dialogs before completing
- Fixed the `/config` dialog changing height when switching between its tabs
- Fixed resuming a workflow run after its container restarted; a resume whose run journal is missing now fails with a clear error instead of rerunning every agent
- Fixed the `claude-api` skill's error-code reference: model access failures return 404 and unavailable beta headers return 400, not 403
- Fixed non-interactive sessions (`-p` with stream-json input, Agent SDK, cloud sessions) resetting the shell working directory at each new user message; a `cd` now persists across turns
- Fixed MCP servers configured as `http` that only speak the legacy HTTP+SSE transport never connecting; Claude Code now falls back to SSE as the MCP spec describes
- Fixed some claude.ai connectors in cloud sessions showing as needing authentication even though they are connected in claude.ai (servers that answer an unsupported request with HTTP 401)
- Fixed remote sessions keeping their sandbox container alive while a connector approval or sign-in link waits for you
- Fixed resumed sessions showing long model-facing recovery instructions in "background task didn't finish" notices instead of a short status line
- Windows: Fixed Read, Write and Edit refusing every file ("symlink resolution changed after permission was checked") when running inside an AppContainer or restricted-token sandbox
- Improved `--worktree` startup on large repositories: the new worktree is now checked out in parallel (git 2.32+)
- Improved `/workflows` agent detail: tool calls are marked running, failed or done, the subagent's task list is shown when it has one, and Enter unfolds the listed calls with their inputs and results
- Improved slash commands typed mid-prompt: matches now show in a list (Tab opens it outside fullscreen) instead of a single suggestion, and a plugin skill is now found by its bare name
- Improved remote MCP servers that need sign-in: Claude Code no longer registers an OAuth client with them until you actually authenticate
- Improved the time to resume long sessions that read many files
- Improved the error shown when an image over the size limits cannot be decoded: it now names the cause and how to fix it instead of only citing the limit
- Improved the Artifact tool's read of an artifact someone else wrote: the summary now treats the page as untrusted content and flags embedded instructions rather than relaying them
- Updated the `.claude` folder permission option to say what it actually allows: editing files in the project's `.claude` folder (or `~/.claude`) for the session
- Changed machines with `forceLoginGatewayUrl` in managed settings to be Claude apps gateway sessions from startup, like `forceLoginMethod: "gateway"`; a leftover claude.ai login or API key is not used
- Changed image processing to use the runtime's built-in image support; the CLI no longer extracts a native image module to the temp directory
- Changed plugin display metadata to prefer the marketplace entry over `plugin.json` on the Installed tab and `claude plugin details`, filling gaps from `plugin.json`
- Changed Claude apps gateway sessions to export OpenTelemetry directly to a collector the gateway's managed settings name in `OTEL_EXPORTER_OTLP_ENDPOINT`, instead of through the gateway's relay; sessions without a named collector still use the relay
- [VSCode] Added automatic archiving of sessions inactive for a set period (new "Archive inactive sessions" setting, default 14 days)
- [VSCode] Fixed the sidebar chat coming back blank after Reload Window or a restart when the conversation had been open for more than 10 minutes
- [VSCode] Fixed the timeline dot sitting below the text on the "Remote Control is active" message

## 2.1.263

- Bug fixes and reliability improvements

## 2.1.261

- Added an "Organization policy" line to `/status` and `claude doctor` that says why your organization's policy could not be loaded, such as a proxy not passing the endpoint through
- Added `bashOutputMaxChars` and `taskOutputMaxChars` settings to raise how much command and background-task output Claude receives inline before it is saved to a file, up to 128K characters
- Added `--append-subagent-system-prompt-file` to read the subagent system prompt from a file, for prompts too large to pass on the command line
- Added `/skill-doctor` to show which loaded skills go unused and what they cost in context, so you can prune them
- Fixed typed or pasted characters occasionally landing out of order or being dropped during fast input or key repeat
- Fixed `/add-dir <subdirectory>` printing a false "couldn't be resolved" error when the working directory is on a `/net` automount
- Fixed the Bedrock setup wizard hanging when AWS or an AWS credential helper never responds (it now times out with a clear error), and its model checks failing behind a TLS-inspecting proxy
- Fixed cloud sessions discarding a plugin synced from claude.ai when managed settings force-enable it in `enabledPlugins`, then falling back to a marketplace clone that could fail
- Fixed being unable to delete the character immediately before an inline `[Image #N]` chip in the prompt input
- Fixed resuming a session losing hook output and other context around parallel tool calls, which changed the resumed request
- Fixed Remote Control showing a stale permission mode when a phone, browser, or claude.ai app attaches to a terminal session or after the mode changes in the terminal
- Fixed Remote Control sessions showing as still working (stuck spinner and Stop button) after stopping a turn from a connected phone or browser, or after a local slash command like `/clear`
- Fixed SDK and cloud sessions ignoring a Stop or interrupt sent just after the first prompt, before the turn had started; the turn now stops instead of running to completion
- Fixed Remote Control uploading a session pulled with `/teleport` into the connected session, which appeared appended to the original on phone and web
- Fixed Remote Control's inbound event stream failing behind TLS-inspecting corporate proxies on native Windows
- Fixed Remote Control sessions showing the default effort level on claude.ai when the effort comes from settings
- Fixed `gcpAuthRefresh` opening a browser at startup when the Google credential check was slow, even though the credential was still valid
- Fixed claude.ai connectors staying absent for the whole session when the startup connector fetch timed out — the CLI now retries in the background
- Fixed sustained high CPU usage when a background agent could not be resumed and its wake-up was retried in a tight loop
- Fixed feature flags gated to a newer version occasionally applying to an older Claude Code version running on the same machine
- Fixed `/usage` and the VS Code usage panel dropping a model-specific weekly limit row when the usage endpoint is rate limited or when opened right after startup
- Fixed `claude -p --resume <file>` adopting a malformed session ID recorded in the transcript; it now resumes under a fresh session ID instead
- Fixed the terminal progress indicator (iTerm2, Ghostty, ConEmu) showing the session as finished while a background workflow or agent was still running
- Fixed a rare layout glitch where a box could render with the wrong height after its container switched between row and column direction
- Fixed Claude apps gateway client IP when a trusted proxy appends a port to `X-Forwarded-For`; with an access list set, an unreadable entry now gets 403
- Fixed Claude apps gateway telling Claude Desktop to export OpenTelemetry as JSON even when the terminal CLI uses protobuf, so protobuf-only collectors rejected Desktop's data
- Fixed Desktop and web showing a session as busy while it only watches an artifact for updates
- Fixed Claude in Chrome `file_upload` failing with "paths: expected array, received undefined" in local Cowork sessions run from the Claude Desktop app
- Fixed `SendMessage` to an offline Remote Control session on another machine reading as delivered; the result now says delivery is queued until that machine reconnects
- Fixed plugin install hints from CLIs run in background Bash commands: they are now detected, and the raw `<claude-code-hint>` tag no longer leaks into the conversation
- Fixed in-process agent-team teammates re-sending their first-turn tool and skill announcements on the second turn, which changed the request prefix and missed the prompt cache
- Improved the `/model` picker and the VS Code model pill to show a model's name instead of its raw Bedrock, Vertex AI, or LLM gateway ID when Claude Code recognizes it
- Improved startup on Google Vertex AI when `GOOGLE_APPLICATION_CREDENTIALS` is set: API client creation no longer re-runs Google Cloud project discovery or spawns extra `gcloud` processes
- Improved streaming performance: already-rendered blocks are no longer re-checked by layout on each update
- Improved the dangerous-`rm` safety prompt to also catch `rm -rf` on positional parameters and inside double-quoted `sh -c` scripts
- Improved handling when the API sends no response headers: the retry now waits up to `API_TIMEOUT_MS` (10 minutes by default) instead of another 3 minutes, and the messages say what to change
- Changed a Claude apps gateway 403 on the managed settings load (at startup or after `/login`) to say Claude Code may not be enabled for the organization, instead of advising a new sign-in
- Changed machines whose managed settings pin `forceLoginMethod: "gateway"` to ignore a leftover API key or claude.ai login and ask for `/login`; Bedrock, Vertex AI, and Foundry sessions are unaffected
- Changed auto mode to treat a link that packs content into a public diagram renderer's URL as an upload to that site: no longer auto-approved unless you asked for it
- Changed the prompt's word-editing keys to match Bash: Ctrl+W deletes back to whitespace, Alt+F and Alt+D stop at word end, punctuation separates words; `keybindingFlavor` no longer has any effect
- Changed `/context` token counting to use a local estimate when the token-counting API is unavailable, instead of extra small-model requests
- [VSCode] Added a "Build a custom style" walkthrough to the Output styles menu that writes a custom output style file and lists it right away
- [VSCode] Added an Add server form and a Remove action to the MCP servers dialog, so MCP servers can be added and removed without leaving the IDE
- [VSCode] Added a hollow ring in the session list for sessions open in a terminal, another VS Code window, or Claude Desktop, so they no longer look closed
- [VSCode] Added a fold button to permission and question prompts so the conversation behind them can be read without dismissing them; the space beside the prompt now scrolls the conversation
- [VSCode] Added "Archive session" to the session list's right-click menu and gave Unarchive its own icon
- [VSCode] Fixed a session teleported from Claude Code on the web treating a question that was cut off when the cloud session shut down as declined
- [VSCode] Fixed the session tab's Rename box opening empty for a tab restored with the window; it now starts with the current name
- [VSCode] Fixed collapsed sections in the session list panel briefly showing expanded each time the panel loaded
- [VSCode] Fixed Focus view showing a tool call as still running after Claude had moved on, such as while a question waited for your answer
- [VSCode] Fixed the session list's active-row highlight going stale when an unfocused Claude tab's session ID is corrected
- [VSCode] Fixed Cmd/Ctrl+Shift+T reopen and deep-link opens placing the Claude tab outside the Claude editor group when a Claude tab has focus
- [VSCode] Fixed the session tab's "Add to group" putting a session opened from Claude Code on the Web in two groups; it now moves the entry the session list shows
- [VSCode] Fixed the model picker showing models an organization has since disabled until the window was reloaded twice
- [VSCode] Fixed a tab opened from the session list jumping back to that session, and a tab opened from a Web session restarting its teleport or staying empty, after VS Code reloads the tab's view
- [VSCode] Fixed `/btw` side-question history from earlier sessions being overwritten when a question is asked right after a window reload or while a settings file has errors
- [VSCode] Fixed the pending question card not reappearing after the Claude panel reloads when signed in with a Claude.ai or Console account
- [VSCode] Fixed claude.ai-only features staying visible in a window's other Claude panels after one panel picked up a third-party provider from a settings file
- [VSCode] Fixed the sign-in screen appearing despite the Disable Login Prompt setting when Claude Code reports no login or a request fails for lack of one
- [VSCode] Fixed the next queued permission prompt keeping text typed on the previous prompt and accepting an immediate second click
- [VSCode] Fixed install-plugin links opening the Claude sidebar without the install dialog in a window where only the session list had been shown
- [VSCode] Fixed the sidebar usage meter staying empty on a new window until the Account & usage dialog was opened, and a 0% usage limit being left out of the meter
- [VSCode] Fixed "Start new session in this group" losing the group after New conversation, and a missing unread dot for a session that finished before the sidebar's unread list loaded
- [VSCode] Fixed the editor tab badge showing unread during a running turn or missing on a tab opened from the session list, and "Add Session Tab to Group" doing nothing for an archived session
- [VSCode] Fixed "Enable Remote Control for all sessions" so flipping it also applies right away to sessions open in other VS Code windows
- [VSCode] Fixed the session list's Open filter for sessions continued from claude.ai whose tab was still recorded under the web session, and labeled the filter menu's sections for screen readers
- [VSCode] Changed the model picker to one flat list of every model, with rows kept for older model spellings listed last

## 2.1.260

- Added a diff panel that opens beside the conversation in fullscreen mode and shows your uncommitted changes as Claude edits; toggle it with `/diff`
- Added a likely cause for prompt-cache misses (e.g. tool definitions or system prompt changed, idle past the TTL) to `/cost` and the status line's `prompt_cache` field
- Added `/reload-plugins` to headless sessions, so it appears in the Claude Code Desktop and SDK command lists
- Added a text form of `/advisor` (`/advisor`, `/advisor <model>`, `/advisor off`) for the desktop app, Remote Control, and other headless (`-p`/Agent SDK) sessions
- Added `oidc.scope_on_refresh` to the Claude apps gateway for IdPs that return an id_token on refresh only when asked for `openid` again
- Added Claude apps gateway support for newer Claude Desktop keys in `desktop` policy blocks, including `userPluginMarketplacesEnabled` and `userPluginUploadsEnabled`
- Fixed `Edit`/`Write`/`Read` permission rules whose path contains parentheses being dropped as invalid or ignored by the Bash sandbox, which left "read-only" folders writable
- Fixed one file permission rule with an uncompilable pattern (e.g. an unclosed `[`) making every file edit fail with `Invalid regular expression`; such a deny rule now guards the literal path it spells
- Fixed Bash permission checks auto-approving zsh commands that hide a command substitution in a REPORTTIME, REPORTMEMORY or DIRSTACKSIZE assignment; these now prompt for approval
- Fixed Bedrock model discovery, token counting and AWS SSO/STS credential calls failing with "unable to get local issuer certificate" when the corporate root CA is only in the OS certificate store
- Fixed `permissions.blockReadsOutsideWorkingDirectories` on macOS hiding the user's git config from sandboxed git and hiding a worktree-isolated sub-agent's own checkout
- Fixed managed settings not loading for claude.ai Enterprise/Team users who also had a leftover API key from an earlier `/login`
- Fixed `/status` listing a signed-in claude.ai account and a configured API key as if both were in effect; the credential not in use is now marked
- Fixed managed `skillOverrides` entries keyed on a bundled skill's alias (e.g. `checkup` for `/doctor`) not applying, and `Skill(name)` deny rules not covering a nested skill listed as `<dir>:name`
- Fixed `model: fable` agents ignoring the `[1m]` tag on an `ANTHROPIC_DEFAULT_FABLE_MODEL` pin and silently running with a 200K context window
- Fixed the `/model` picker not showing Fable 5.1 for organizations that can use it, which was only accepted when typed as `/model claude-fable-5-1`
- Fixed prompt caching on Claude Fable 5.1 not covering the context attached after tool results, so it was re-sent as uncached input on every tool-call turn
- Fixed model switching staying blocked for the rest of the session after a plugin hook load failure; each switch now re-checks and the refusal names the cause
- Fixed model switching being blocked for the session when an organization-managed plugin's marketplace could not be loaded
- Fixed SDK-provided MCP servers (e.g. Desktop connectors) sometimes missing from the first turn and only appearing on the next one
- Fixed Claude in Chrome tools failing with "Not connected" mid-task in cloud-hosted claude.ai sessions when a connector was added or removed
- Fixed flags, joined emoji and accented letters splitting across wrapped lines, and stale text staying on screen when a flag or joined emoji falls in the terminal's last two columns (now shown as `…`)
- Fixed Remote Control accepting a model pick that is not a valid model name; it is now refused with an error instead of failing on the next message
- Fixed `/rewind` and `--rewind-files` reporting success when checkpoint backup files were missing and nothing was actually restored
- Fixed `/rewind` leaving stale file-read tracking from the rewound-away turns, which caused "File unchanged since last read" stubs and full-file re-injection after external edits
- Fixed `-p --resume`/`--continue` (as used by the desktop app) failing on every retry once a session's worktree directory lost its git metadata; it now fails once, then resumes without the worktree
- Fixed a subagent that resumed another agent via SendMessage never being woken by that agent's completion (the notification went to the main conversation instead)
- Fixed agent teams: an in-process teammate's transcript losing messages, or going blank, during long API retry waits (e.g. under `CLAUDE_CODE_RETRY_WATCHDOG`) as retry notices evicted real messages
- Fixed a session that moved to the background appearing twice in ListAgents (once as a phantom "interactive" twin with the same name) and receiving SendMessage deliveries in the viewer
- Fixed intermittent "task output swap refused" errors when many sessions share a project directory
- Fixed Ctrl+Z in fullscreen leaving the shell on the alternate screen, drawn over the paused interface
- Fixed Workflow tool subagents being restarted as stalled while a long context compaction was still in progress
- Fixed plugins from a URL marketplace failing to install with "marketplace entry path does not stay inside the marketplace directory" when a host app (e.g. Claude Desktop) stores it as a directory
- Fixed an extra browser tab opening when an artifact is published in a session you're driving from claude.ai, the desktop app, or mobile (Remote Control)
- Fixed the Artifact tool's first call failing with an "Invalid tool parameters" validation error in some Cowork sessions
- Fixed IDE line selections being dropped when running a skill or slash command (the "N lines selected" context now reaches Claude)
- Fixed repository detection for GitLab projects in nested subgroups (e.g. `gitlab.com/group/subgroup/project`)
- Fixed `owner/repo#123` issue references in rendered output linking to github.com when working in a GitLab repository; they now link to the gitlab.com issue
- Glob/Grep: Fixed the search path being probed on disk before the permission check; a missing path is now reported after permission is decided, as Read does
- Reverted the 2.1.259 change applying `Read()` deny rules to Bash arguments; it denied `npm run build` under a `Read(./**/build/**)` rule in every mode and made `cd … && grep` prompt even in auto mode
- Improved structured output: Workflow `agent({schema})` rejects a JSON Schema that can never be satisfied up front, and retry-cap errors now include the last validation failure
- Improved deleting a background session whose worktree has unpushed commits: the message now names the branch and commit count, and deleting again discards the worktree
- Improved the Claude apps gateway's refresh-failure log to name the step that failed
- Improved idle CPU usage of non-interactive (`-p` / SDK) sessions
- Improved the Claude apps gateway on Amazon Bedrock: input tokens for an aborted request are now counted with AWS's free CountTokens API (grant `bedrock:CountTokens`) instead of a one-token request
- Improved the settings error for rules such as `Edit(C:\dir\(name)\**)`, where `\(` is read as an escaped parenthesis rather than a path separator, to suggest an unambiguous spelling
- Improved auto-compact for 1M-context models: Opus and Fable sessions now compact shortly before the 1M-token limit, and recovery compaction on very large contexts no longer times out at 10 minutes
- Improved `/ultrareview` and `claude ultrareview` to wait up to 45 minutes (previously 30) for long-running cloud reviews
- Improved `/effort` on Claude Fable 5.1 so changing effort mid-session no longer invalidates the prompt cache
- Updated the bundled `claude-api` skill so its Go, Java, and C# samples use current-generation model IDs, and clarified that cheaper worker or sub-agent models should be current-generation too
- Changed `ctrl+l` / `cmd+k` in fullscreen mode to clear the transcript view like a terminal `clear`; scroll up to see earlier messages
- Changed permission rules with text after the closing parenthesis (e.g. `Bash(ls) x`), which never matched anything, to be reported as invalid settings instead of being silently ignored
- Changed server-managed settings so a managed CLAUDE.md (`claudeMd`) no longer triggers the security approval dialog; hooks, shell-command, sandbox, and unsafe `env` settings still require approval
- Changed Claude in Chrome to follow your organization's Claude in Chrome admin setting; when an admin turns it off, `--chrome`, `/chrome` and the browser tools are unavailable
- Changed Claude apps gateway to send `orgPluginSettings` in the list form read by Claude Desktop 1.15200.0 and later; older desktops ignore it
- Changed Claude apps gateway to also refuse to start, naming the field, when a `desktop` policy misspells a field in a nested object of a `managedMcpServers` or `orgPluginSettings` entry
- Changed commands typed at the `!` bash-mode prompt to run outside the sandbox even when strict sandbox mode (`sandbox.allowUnsandboxedCommands: false`) is on, like typing into your own terminal
- Changed self-hosted runner `--kill-session-after-min` to release a session that is only waiting on its user (paused, resumable on the next message) instead of killing it and reporting a failure
- Removed the one-hour time limit on background commands started by subagents; they now run until they exit or are stopped, matching the main session
- [VSCode] Added the selected effort level to the footer model pill, fixed a stale effort level after switching models, and returned the footer pills to their earlier compact size
- [VSCode] Added Open and Closed to the session list's status filter menu
- [VSCode] Fixed the welcome screen disappearing in a new session when Remote Control turns on automatically
- [VSCode] Fixed the session history picker loading a session a second time when it is already open in another tab; it now switches to that tab
- [VSCode] Fixed the session tab's Rename command silently doing nothing while the tab's view was reloading; it now always applies
- [VSCode] Fixed a half-finished message, an empty tool card or an extra "Thought for" line staying on screen after Claude Code retried a dropped response
- [VSCode] Fixed "Enable Remote Control for all sessions" not applying to a session tab that was still starting when the toggle was flipped

## 2.1.259

- Added `managedMcpServers` managed setting: organizations can provide HTTP/SSE MCP servers to every user (same entry shape as `.mcp.json`); entries that name a command to run are skipped
- Added `--permission-prompts none` for unattended headless hosts: anything that would prompt is denied automatically while the active permission mode (including auto mode) keeps deciding
- Added recognition of `glab mr create/merge/close/reopen/note/update` so GitLab merge requests show as `MR !N` in the collapsed tool summary and refresh the footer MR badge
- Added `--json` to `claude plugin validate` for a machine-readable validation report
- Fixed concurrent sessions silently reverting each other's `~/.claude.json` changes — workspace trust no longer resets and MCP/project state is no longer lost when running many sessions at once
- Fixed a conversation whose thinking was rejected once being rejected again on every later turn
- Fixed Bash `Read()` deny rules not covering files given as option values (`--ignore-revs-file=.env`, `-f.env`, `@file`), `git diff`/`git grep` file operands, or `cd DIR && cat FILE` compounds; `grep -r`/`cp -r` over a directory holding a denied file now asks
- Fixed the prompt cache being invalidated when the OAuth token refreshed in sessions with telemetry disabled
- Fixed fullscreen mode showing a blank conversation after a long turn with hundreds of tool calls
- Fixed auto mode running a turn on a model it doesn't support when a command or skill's frontmatter `model:` named one; the turn now keeps the session model
- Fixed `CLAUDE_CODE_MAX_CONTEXT_TOKENS` being ignored for Vertex-style model IDs (`@YYYYMMDD` suffix) of model versions Claude Code doesn't recognize
- Fixed the live output preview of a running shell command hiding its newest lines when an earlier line wrapped
- Fixed a background GitHub connection check that ran on every launch for claude.ai users; the result is now remembered across launches
- Fixed `--resume` failing (and `--continue` opening an empty conversation) when a saved session contains an attachment entry with no payload
- Fixed frontmatter `model:` on custom commands and skills being ignored in interactive sessions
- Fixed Artifact publishing failing once with an "unexpected parameter `note`" error in conversations continued from an older version
- Fixed managed `forceRemoteSettingsRefresh` being ignored at startup when a policy helper configured by MDM or the managed settings file had already run
- Fixed worktree isolation refusing hook-created worktrees on machines where `git rev-parse` fails with a message other than "not a git repository"
- Fixed OpenTelemetry metrics and events from cloud sessions missing the `user.email`, `organization.id`, and `user.account_uuid` attributes
- Fixed MCP servers that disconnect while their tools are being listed at startup showing as connected with no tools instead of reporting the error
- Fixed the file edit permission dialog sometimes showing a changed line cut short with no indication
- Fixed repository detection dropping a known repo identity after a transient git probe failure
- Fixed managed settings silently going unenforced when the managed-settings file, a drop-in, the MDM plist, or the HKLM value cannot be parsed: Claude Code now refuses to start and names the source
- Fixed Stop not actually stopping background agents and workflows in remote-control sessions: killed tasks now stay visible and re-stoppable until their processes exit
- Fixed resuming a workflow run while its previous stopped run was still exiting, which could run duplicate copies of its agents
- Fixed marketplace repo URLs on github.com with a trailing slash or dangling `?`/`#` producing an unusable `.git` clone URL
- Fixed blocking Stop hooks causing the turn after a block to lose the model's reasoning from that turn and, on some models, miss the prompt cache
- Fixed remote (claude.ai) sessions taking 60 seconds to start a turn after a browser-hosted MCP server's page had gone away
- Fixed worktree-isolated sessions refusing common Bash loops, xargs pipelines and launcher-wrapped commands that cannot reach the main checkout
- Improved terminal resize and first-render performance for long responses by reusing text measurements
- Improved `/workflows` agent detail: JSON outcomes are pretty-printed with syntax colors and real line breaks, and long outcomes fold behind an expand toggle
- Improved headless/SDK session start: the first turn begins up to 50 ms sooner when MCP servers finish connecting
- Improved `/install-github-app` to explain it is GitHub-only and point to the GitLab CI/CD docs when run inside a GitLab repository
- Improved nested background subagent results to be saved in the parent subagent's transcript, so resumed subagents keep them and shared transcripts show the delivery
- Changed `allowedMcpServers` to govern only servers users add: a literal `managed-mcp.json` server your allowlist used to filter out now loads on upgrade; use `deniedMcpServers` to keep it off
- [VSCode] Added an Active quick filter and a status filter menu (Needs input, Working, Completed) to the session list sidebar
- Fixed remote and scheduled sessions doing nothing after a connector-tool permission prompt was approved while the session was paused

## 2.1.258

- Fixed Claude Code failing to launch on macOS 12 (Monterey), a regression introduced in 2.1.255
- Fixed remote and scheduled sessions failing with "user messages must have non-empty content" after a re-sent permission approval could not be applied

## 2.1.257

- Added Claude Fable 5.1 (`claude-fable-5-1`), now the default Fable model — 1M context, $10/$50 per Mtok with $0.25/Mtok cache reads
- Added "Time format" (`timeFormat`) and `timeZone` settings: 12-hour, 24-hour, 24-hour UTC, or a strftime pattern for the turn-end clock and transcript-view timestamps
- Added a Containment Escape rule to auto mode so cloud metadata-credential fetches, egress evasion, and cross-tenant reach are no longer auto-approved unless your environment marks them expected
- Added `CLAUDE_CODE_SUBAGENT_MODEL_FORCE` to apply `CLAUDE_CODE_SUBAGENT_MODEL` (or the main model) to every subagent, ignoring per-spawn and agent-definition model overrides
- Added `s` in `/effort` to change effort for the current session only, matching `/model`
- Added a `/doctor` warning for stale sandbox mask files left by a killed session
- Added a one-time prompt in auto mode before the first file read outside the working directories, with the option to block such reads (`permissions.blockReadsOutsideWorkingDirectories`)
- Added support for a gateway-supplied `description` on discovered `/model` picker entries (`CLAUDE_CODE_ENABLE_GATEWAY_MODEL_DISCOVERY`); entries without one still read "From gateway"
- Fixed settings in a `.claude/` folder created after startup not being picked up until restart
- Fixed sessions dispatched from an agent view opened with `←` always starting in the original session's permission mode, overriding the target directory's `defaultMode` and the agent's `permissionMode`
- Fixed `keybindings.json` rebinds of Ctrl+G being ignored in `claude agents`; its Ctrl+S / Ctrl+T are now rebindable via the new `Agents` context
- Fixed background sessions failing to start on macOS npm installs during a self-update, and on Windows when a stale daemon lock file pointed at a reused process id
- Fixed the working spinner stopping while a response streams behind a slash-command panel
- Fixed a background session's `state.json` `detail` repeating its own dispatch prompt after a scheduled wake-up
- Fixed `claude agents` keeping a background session you re-prompted buried in Completed after it finished again; Completed now orders by the latest finish
- Fixed `claude --bg` from a directory that was just deleted reporting "backgrounded" and leaving a crashed session row; it now prints the reason and exits 1
- Fixed Remote Control connecting mid-session re-sending the Bash tool definition, causing a prompt-cache miss
- Fixed a doubly-listed custom `Authorization` header overriding the configured credential on Bedrock, Mantle, Vertex, and WIF, and the Vertex setup wizard picking up a leftover Anthropic profile from `~/.config/anthropic`
- Fixed Claude apps gateway sending stray host `Authorization` or profile headers to Foundry, Vertex, and Bedrock, and Foundry Entra ID upstreams not starting when `ANTHROPIC_FOUNDRY_API_KEY` is set
- Fixed a leftover Anthropic API key or auth token being sent alongside your Foundry subscription key in API-key mode
- Fixed `/schedule` routines whose prompt was saved without a message role and then ran with nothing to do
- Fixed `claude agents` not saying that a background session is waiting for you to approve a message from another session, or who sent it
- Fixed a prompt stashed with Ctrl+S inside an opened background session being lost when the session went idle or was stopped and then reopened
- Fixed telemetry (OTEL) settings pushed through server-managed settings being ignored on warm starts, including desktop-app Code sessions
- Fixed a teammate permission request being answered twice when the leader's mailbox write was briefly locked
- Fixed a phantom duplicate slash-command row rendering below the in-flight turn while a command's auto-continued response streamed
- Fixed `policyHelper` `timeoutMs` and `refreshIntervalMs` values above the timer maximum (2147483647) causing failures or re-runs every millisecond; they are now clamped
- Fixed the token counter freezing or crawling after switching to another subagent's transcript, and made background subagents' and teammates' counters update live while a response streams
- Fixed sandbox network hosts written with a trailing dot (`example.com.`): a `deniedDomains` entry didn't block the host inside the sandbox, and "don't ask again" for such a host kept prompting
- Fixed dismissing the Remote Control consent prompt (Esc, or `n` at `claude remote-control`) counting as consent, so the next request connected without asking
- Fixed `/mcp` reconnect and enable still connecting a settings-file MCP server that a managed MCP allow/deny list or `strictPluginOnlyCustomization` loaded after startup should block
- Fixed `claude mcp remove` leaving a remote server's stored OAuth credentials behind when `strictPluginOnlyCustomization` locks MCP to plugin-only servers
- Fixed Remote Control (`claude remote-control`) sessions started from the Claude app ignoring the selected model and running on the machine's default instead
- Fixed `--disallowedTools` and session deny rules being dropped after the first settings reload when `allowManagedPermissionRulesOnly` is enabled
- Fixed `--resume` listing a backgrounded conversation twice and `--continue` reopening its stalled pre-background copy; `--continue` now also opens finished background sessions
- Fixed fullscreen mode not letting you click `!` shell command output to expand it
- Fixed background sessions left running an older Claude Code binary piling up across auto-updates instead of being retired
- Fixed `claude agents --json` briefly switching the terminal to raw mode and undoing another program's terminal settings on exit
- Fixed Proactive output style sessions busy-looping with filler messages and repeated log reads instead of idling while a background command or Monitor they started is still running
- Fixed subagents stopping when a response was cut off mid-stream by a computer sleep, dropped connection, or server error; they now automatically continue instead of ending with an incomplete response
- Fixed `←` doing nothing in the `/btw` panel inside a `claude agents` session: it now returns to the agents list (even mid-answer), and the panel comes back when you reopen the session
- Fixed sessions with an advisor model set missing the prompt cache on background requests (compaction, `/recap`, prompt suggestions) and re-sending the full conversation uncached each time
- Fixed `claude -p` exiting about 5 seconds after its final result while a Monitor the model armed was still running; it now waits for the watch to fire or time out
- Fixed a `permissions.ask` rule being skipped in auto mode when the matching command ran inside a compound command or subshell, letting it run without the confirmation prompt
- Fixed plugins being able to read files outside their own directory through a declared command, agent, skill, hooks or other component path that is a symlink; such paths are now refused with an error
- Fixed `/add-dir` rejecting a directory inside the current working directory; it now loads that directory's skills, commands, and agents like `--add-dir` does at startup
- Fixed the main agent not being told when you resume a subagent you had stopped from its transcript view
- Fixed a crash when pasting ANSI-colored text (e.g. a CI log) into dialogs like `/feedback`
- Fixed `claude mcp add/remove` hanging or exhausting memory when the project's `.mcp.json` is a FIFO or a device-file symlink; it now fails fast with an actionable message
- Fixed unbounded memory growth when non-JSONL data is piped into `claude -p --input-format stream-json`; it now fails fast with a clear error
- Fixed backgrounding a turn (`←` or Ctrl+B) while a subagent or other tool was running occasionally making the background session treat that tool as rejected instead of re-running it
- Fixed Bash `Read()`/`Edit()` deny rules not applying to `< file` redirects and reader commands like `tac` and `egrep`; a deny rule on any argument or redirect target now refuses the command
- Fixed resuming or messaging a subagent whose transcript had grown past 5 MB (for example after reading many images) failing with "No transcript found"
- Fixed worktree-isolated sessions refusing Bash loops, `$VAR` reads, `"$(…)"` and heredocs that never touch git as "too complex to verify that it stays inside the worktree"
- Fixed `/model` and `/effort` showing a prompt-cache warning after rewinding a conversation back to empty
- Fixed prompt-cache misses on every turn in long screenshot-heavy sessions once images exceeded the per-request size cap
- Fixed the Edit permission prompt's diff view rendering emoji and multi-code-point characters with incorrect widths
- Fixed WebSocket MCP server connection failures being logged as "[object ErrorEvent]" instead of the underlying error
- Fixed background sessions failing to open with "Couldn't start the background service" while another Claude Code process was downloading an npm update; the start now waits for it
- Fixed background commands that detach from their shell (for example under `timeout` or `setsid`) surviving a task stop or Claude Code exit
- Fixed Claude not being told when you stop a background command from the tasks panel or a connected client
- Fixed stopping a background subagent leaving its monitors running
- Fixed sandboxed git commands in a linked worktree losing write access to the repository's common `.git` directory after `cd` into a subdirectory
- Fixed Bedrock and Bedrock Mantle requests going silent during long hidden-thinking phases on Opus 4.7 and later, which let idle timeouts cut the connection; the stream now carries progress events
- Fixed launching Claude Code after a Claude apps gateway expired or revoked your session: it now says the session ended and offers `/login` instead of reporting a network error
- Fixed cloud sessions losing git/GitHub credentials for the rest of the session when the session's network proxy failed to start at launch; it now retries in the background and recovers
- Fixed leftover `cc-daemon-*` folders in the system temp directory after an interrupted background daemon start; the `cleanupPeriodDays` retention sweep now removes them
- Fixed Bash permission checks auto-approving certain `[[ ]]` conditionals that zsh parses differently from bash; these commands now prompt for approval
- Fixed the managed-settings approval prompt showing the generic warning instead of its telemetry wording when the settings also turn detailed tracing or raw API body logging off, or trace export on
- Fixed agent-team teammates in tmux/iTerm2 panes sometimes staying open after acknowledging a shutdown request
- Fixed the keyless Console sign-in ("Sign in with your Console account") not applying your organization's server-managed settings, and `/status` not showing the Organization for that sign-in
- Improved rendering performance: less re-render work per turn in long conversations, streaming no longer slows down as the reply grows, and background-agent updates no longer re-render the whole screen
- Improved prompt input responsiveness by reducing per-keystroke rendering work
- Improved policy helper diagnostics — refresh failures now show in `/status`, declining the managed-settings dialog prints why Claude Code exited, and helper timeouts are reported as timeouts
- Improved `/code-review --comment` to post findings on GitLab merge requests via `glab mr note` instead of reporting the target as unsupported
- Improved notifications: an MCP elicitation or permission ask queued under another dialog now sends its idle desktop notification at the same delay as a visible ask
- Improved verbose/transcript output: async hook completion notices that arrive together now appear on one line instead of one line per hook
- Improved `claude self-hosted-runner --configure-git` to also enable git push negotiation, so the first push of a new branch from a stale clone uploads only the new commits instead of the whole tree
- Improved liveness reporting to SDK hosts while a response is held open by gateway keep-alives, so long waits under a raised `CLAUDE_STREAM_IDLE_TIMEOUT_MS` are not mistaken for a hung session
- Improved MCP connection and OAuth debug/error logs so credentials carried in a server's URL or request headers are redacted
- Improved `/fork` to keep the original conversation's prompt cache in the new background session: its worktree briefing now arrives as a message instead of a system-prompt change
- Improved emoji autocomplete to accept the remaining GitHub/Slack shortcode aliases (`:satisfied:`, `:telephone:`, `:collision:`, …)
- Changed `--effort` to lift a new model's default-effort hold for that session only rather than permanently; an effort picked on claude.ai for a Remote Control session now applies during the hold
- Changed a `policyHelper` in MDM or `managed-settings.json` shadowed at launch by cached server-managed settings to run (or exit) as soon as the fetch reports them removed, not at the next launch
- Changed `managedSourcesBehavior: "merge"` to take `sandbox.credentials.awsPairs` and `sandbox.ripgrep` whole from the highest managed source that sets them instead of combining the sources' values
- Changed gateway model discovery (`CLAUDE_CODE_ENABLE_GATEWAY_MODEL_DISCOVERY=1`) to run even when `CLAUDE_CODE_DISABLE_NONESSENTIAL_TRAFFIC` is set, since it only queries your gateway
- Changed `claude --resume <session-id> --bg` to continue that session under its own ID when nothing is running it, instead of silently starting a copy; a copy is now announced
- Changed `/btw` history browsing from `←`/`→` to `Shift+←`/`Shift+→` (or `[`/`]`), stepping through your recent side questions and back to the live answer
- Changed `defaultMode: "bypassPermissions"` in `.claude/settings.json` or `.claude/settings.local.json` to be ignored, like `"auto"`; set it in user or managed settings, or pass `--permission-mode`
- Changed `fable` and `best` in Claude apps gateway sessions to keep resolving to Fable 5 for now, since gateways not yet configured for Fable 5.1 reject it; pick Fable 5.1 in `/model` to use it
- Changed `--add-dir`, `/add-dir`, and `additionalDirectories` to refuse network paths (UNC shares, `/net/<host>` automounts) with a message before touching them; on Windows use a mapped drive letter
- Changed Claude apps gateway sign-in and token refresh requests to verify the gateway's pinned TLS certificate, as the managed settings fetch already does
- Changed Cowork and claude.ai cloud sessions: reading an artifact that isn't yours now always asks you first, even in auto mode
- Removed the Ctrl+E command explanation on Bash and PowerShell permission prompts
- [VSCode] Added collapsible ACCOUNT & USAGE and SESSION MANAGER section headers to the session list panel, with the account email, the usage meter, and a View details link opening the usage dialog
- [VSCode] Added a model pill to the input footer that shows the current model and opens the model picker, with an Effort row and a "More models" page
- [VSCode] Added a collapse toggle to the Ungrouped section of the session list
- [VSCode] Added output style selection to the command menu, including custom styles
- [VSCode] Fixed third-party provider deployments (Bedrock, Vertex, and others) still showing claude.ai-only features (remote sessions, dictation, usage) and calling claude.ai with a leftover login
- [VSCode] Fixed the session list panel's usage meter staying blank after the panel loads; it now shows the last known usage immediately
- [VSCode] Fixed the "Enable Remote Control for all sessions" toggle so turning it on or off applies to sessions that are already open, not only to new ones
- [VSCode] Fixed screen reader announcements: a control character before a fence or heading no longer drops visible lines from speech, and bold markers spanning a heading are no longer mis-paired
- [VSCode] Changed the action menu to list slash commands in a filterable "Slash commands" dialog instead of inline; picking one runs it; the MCP servers dialog gained the same filter box
- [VSCode] Changed "Delete session" to "Archive session": archived sessions move to a collapsible "Archived sessions" group at the bottom of the list with an Unarchive action

## 2.1.252

- Fixed Bash commands failing with "task output swap refused (tasks dir moved or linked)" on some Macs
- Fixed "always allow" not saving in a project that has no .claude/settings.local.json yet
- Fixed Remote Control sessions hosted by Claude Desktop or VS Code stalling for minutes after a tool finished when the connection to claude.ai was degraded
- Fixed background task notifications with very large failure output (for example git errors on a full disk) making the conversation exceed the API request size limit

## 2.1.251

- Added `PreModelSwitch` and `PostModelSwitch` hook events (block, confirm, or annotate a model switch); `SessionStart` resume hooks now receive session staleness and the estimated re-cache cost
- Added live streaming of a foreground subagent's tool calls and results to Remote Control clients (background subagents, the default, still show status only)
- Added a Spend limit bar to `/usage` and a `rate_limits.spend_limit` status line field for developers behind a Claude apps gateway with spend limits
- Added a per-session prompt-cache line to `/cost` (hit ratio, misses, tokens re-cached, warm/cold) and a matching `prompt_cache` object for status line scripts
- Added `attach`, `logs`, `stop`, `respawn`, and `rm` to `claude --help`; the `--resume` message for a running background session now names the exact `claude attach <id>` command
- Fixed file tools (Read, Write, Edit) following a symlink swapped inside the working directory after the permission check, which could read or write outside the approved location
- Fixed plugin commands declared in a marketplace entry being able to point outside the plugin directory; such paths are now rejected with a path-traversal error
- Fixed project settings being able to enable detailed beta tracing or raw API body logging, and a lower-scope beta tracing endpoint bypassing an OTLP collector pinned by managed settings or a host app
- Fixed the Workflow tool reading (and quoting in errors) a `scriptPath` outside what the session may read before the permission check ran
- Fixed Grep and Glob not applying `Read(...)` deny rules to files reached through a symlinked search path
- Fixed conversations getting stuck on "text content blocks must be non-empty" errors after a turn where the model produced only thinking
- Fixed the first launch on a fresh install starting in default mode instead of auto mode for accounts whose startup default is auto mode
- Fixed Opus 5 requests failing with "effort … is not supported when thinking is disabled" when effort was xhigh/max and thinking was turned off; effort is now sent as `high` in that case
- Fixed replying to a message Claude Desktop delivered from another session: `SendMessage` to that session id now delivers through Claude Desktop instead of failing with "not reachable"
- Fixed TUI lag with many parallel subagents: per-second progress ticks now replace their predecessor instead of piling up in the transcript
- Fixed agent teams: a teammate's final answer not reaching the team lead — it now arrives in the idle notification instead of a content-free "available" notice
- Fixed background subagents being unable to reply to a message from an unnamed sibling or parent agent (`from` was the agent type, which is not an address)
- Fixed managed-settings `disableAutoMode` arriving mid-session not moving an already-running auto-mode session back to default mode
- Fixed a "switch to Opus 1M for 5x more context" tip that appeared even when the current Opus model already has a 1M context window
- Fixed Claude apps gateway sessions treating a stored Anthropic profile (e.g. a Console sign-in) as active: listing it in `/status` and retrying gateway 401s with it, though requests never use it
- Fixed cloud sessions telling Claude the model had changed when the host was only setting the session's initial model
- Fixed Remote Control reporting a failure when an organization's policy disables it; it now shows a single quiet notice instead
- Fixed `/mcp reconnect` on Remote Control showing a generic withheld-detail error instead of the real remedy when a server was disabled in another session
- Fixed `--input-format stream-json`: client-injected assistant tool calls sent without a message id were merged into the first one and their results lost, including when resuming older sessions
- Fixed session transcripts being silently overwritten when a directory change relocated a session onto an existing same-ID transcript
- Fixed background sessions and their subagents being unable to edit files inside a git worktree they created with `git worktree add`
- Fixed background sessions occasionally starting without any plugin skills (and staying that way) when another Claude Code process was refreshing the plugin marketplace at the same moment
- Fixed selecting text in an opened background session inside tmux over SSH: it now copies to the tmux buffer like a foreground session instead of falling back to OSC 52
- Fixed SDK and cloud sessions hanging indefinitely when an SDK MCP server's handshake acknowledgment was lost; the wait now times out after 70 seconds and marks only that server failed
- Fixed self-hosted runner leaving a stuck session's Bash tool processes running after the session was force-stopped
- Fixed `/usage-credits` for Team and Enterprise members whose admin set the org's usage-credit limit to $0: it now offers to ask the admin instead of saying a cap was reached
- Fixed `--worktree --tmux` with a merge-request number on a gitlab.com origin trying a doomed GitHub-style fetch first instead of fetching the GitLab ref directly
- Fixed Ctrl+G failing with "Emacs quit unexpectedly" in background sessions for editors that open `/dev/tty`, such as `emacs -nw` and `micro`
- Fixed an `additionalDirectories` entry containing a null byte crashing startup, or breaking `/add-dir` and later settings updates when it came from an SDK host, IDE, or hook; it is now skipped
- Fixed the MCP server menu's copy shortcut: it now says how the sign-in URL was copied instead of always claiming success
- Fixed italic text (such as the session recap line) rendering as highlighted blocks in GNU screen and in tmux sessions using a `screen` terminal type
- Fixed `claude mcp add --header` and `claude mcp add-json` help text naming the wrong transports
- Fixed `claude ultrareview` and `/ultrareview` waiting the full 30 minutes when the cloud session fails to start; they now stop early and report the reason
- Fixed Bash permission checks auto-approving commands that assign an arithmetic expression to an integer shell variable (e.g. `OPTIND=1/0`, `RANDOM=2+2`); these now prompt for approval
- Fixed backgrounded sessions (`←`, `/background`, `--bg`) losing a Vertex/Bedrock gateway (`ANTHROPIC_*_BASE_URL` + `CLAUDE_CODE_SKIP_*_AUTH`) exported in the shell, so every request failed
- Fixed `claude --bg --model fable` on Max plans stopping to ask for usage credits while the interactive session on the same account still had Fable allowance
- Fixed the one-time "make auto mode your default" offer appearing in unattended sessions (e.g. agent-team teammate panes), where a stray keypress could accept it unread
- Fixed the managed-settings approval prompt re-appearing after signing in again to the same Claude apps gateway when the settings are unchanged
- Fixed disabled `/bug` and `/share` reporting that `/feedback` was disabled; tips, `/help`, and refusal messages no longer suggest `/feedback` when an org policy or env var turns it off
- Fixed cloud session creation advising GitHub setup after a transient GitHub connection failure — the message now says to retry instead
- Improved CPU usage during turns in interactive sessions by cutting redundant UI re-renders
- Improved install size: the native binary is about 5 MB smaller
- Improved cloud sessions: when the session's network proxy drops a connection during a Bash command, the tool result now names the host and reason instead of only "connection reset"
- Improved `/schedule` to explain that MCP servers configured in Claude Code can't be attached to cloud routines, instead of a bare "No MCP connectors" message
- Improved framing of messages from your own subagents: Claude is told the sender is a worker inside this session, not an unrelated Claude session
- Improved the prompt placeholder to read "Message @name…" while viewing a background subagent or fork transcript opened from the subagent panel or `/tasks`
- Improved sanitization of MCP server names in error messages, menus, and command results
- Improved Amazon Bedrock session start under `CLAUDE_CODE_PROVIDER_MANAGED_BY_HOST` (e.g. Claude Desktop): a session given a Bedrock model ID or ARN no longer waits for inference-profile discovery
- Improved the managed settings approval dialog to list only the settings that changed since you last approved them
- Improved retry when the model's tool call is malformed: the broken output is now dropped from the retry context, including on Bedrock, Vertex, and Foundry
- Changed `/radio` to be available on Bedrock, Vertex AI, Foundry, and Claude Platform on AWS, and when telemetry is disabled
- Changed Claude in Chrome so browser actions always go through Claude Code's permission checks, including in sessions with telemetry disabled, which previously used the Chrome extension's own prompts
- Changed `CLAUDE_CODE_SUBAGENT_MODEL` to set the default subagent model rather than override everything: an agent definition's `model:` and an explicit per-spawn model now take precedence over it
- Changed the default commit trailer to `Co-Authored-By: Claude Code` when the active model isn't a recognized Claude model (e.g. third-party models behind a custom `ANTHROPIC_BASE_URL`)
- Changed the default model for seat-based Enterprise subscriptions to Opus 5, matching other premium plans
- Changed `/effort` to save your default effort level per model, so each model keeps its own setting when you switch
- Changed analytics to no longer turn off before sign-in solely because managed settings force gateway login (or cannot be read); they stay off once signed in to the gateway or via `DISABLE_TELEMETRY`
- Changed the footer PR badge on Bedrock, Vertex, and Foundry, and when telemetry is off, to call the GitHub API directly (via `gh auth token`, `GH_TOKEN`, or `GITHUB_TOKEN`) instead of `gh pr view`
- Changed how Bash command output files are created and read back when commands run in the sandbox, so a sandboxed command cannot redirect or replace them
- Changed plugin/LSP install suggestions and the auto-mode default offer to wait until you've sent or cleared what you're typing, so the Enter that sends your prompt can't answer them
- Changed server-managed settings that terminate sandbox TLS, route sandbox traffic through your own proxy, inject credentials, or weaken sandbox isolation to require approval before they apply
- Changed `ANTHROPIC_CUSTOM_HEADERS` from managed or project settings to require approval when it sets a credential, org/tenant, routing, or API-behavior header (e.g. `Authorization`, `Host`)
- Changed project-level `.claude/settings.json` `env` to no longer set `CLAUDE_CONFIG_DIR`, `CLAUDE_CODE_TMPDIR`, or `TMPDIR`/`TMP`/`TEMP`; set them in your shell, user, or managed settings instead
- Removed syntax highlighting for six rarely used languages (1c, gml, isbl, mathematica, maxima, sqf); the binary is 2.5 MB smaller
- [VSCode] Fixed the sign-in screen's "Bedrock, Foundry, or Vertex" button opening the docs at the top of the page instead of the third-party provider setup section
- [VSCode] Changed the Remote Control banner to a footer pill (shown while Remote Control is on or has failed) that opens the session on claude.ai/code; turn it on or off with `/remote-control`

## 2.1.250

- Bug fixes and reliability improvements

## 2.1.248

- Added `--restricted` (or `CLAUDE_CODE_RESTRICTED=1`): removes the built-in tools that run commands or code and `WebFetch` (unless named in `--tools`), keeps file tools inside the working directory, refuses `bypassPermissions`, and ignores user, project and local settings files
- Added `experimental.cacheTtl` (`"5m"` or `"1h"`) to agent frontmatter: a per-agent prompt cache TTL used when no subagent TTL setting is configured
- Added `claude self-hosted-runner --client-label <label>` (or `SELF_HOSTED_RUNNER_CLIENT_LABEL`) to override the label the runner registers with (default: hostname)
- Added server-managed settings diagnostics: a startup warning when the settings fail to load, and a `/doctor` and `/status` line explaining a load failure or why they weren't fetched (Bedrock/Vertex/third-party provider, custom `ANTHROPIC_BASE_URL`)
- Added a warning in `/web-setup` when the GitHub CLI token lacks the `workflow` scope, since pushes to very large repositories can be rejected without it
- Added `/usage-credits` for Enterprise organizations billed through AWS Marketplace, self-serve Enterprise, and Enterprise trials, so members can request a higher usage limit from their admin
- Added cross-session messaging (`SendMessage` / `ListAgents`) between sessions on the same machine on Bedrock, Vertex, and Foundry, and when telemetry is disabled
- Fixed a prompt-cache miss (and lost extended-thinking context) roughly once an hour in long sessions, caused by tool definitions being re-rendered after an OAuth token refresh
- Fixed the `ScheduleWakeup` tool definition changing between a session and its `--resume` when the account had entered usage overage, causing a full prompt-cache miss on the resumed session's first turn
- Fixed Claude Desktop and Cowork sessions disappearing after 30 days: the transcript cleanup now keeps desktop-written sessions while they are in the app (unless org policy manages retention); the new `desktopSessionCleanupPeriodDays` setting caps the exemption
- Fixed being sent to the login screen when another Claude Code process held the token refresh lock while the session token had expired; the request now fails with a retryable error instead
- Windows: Fixed the `claude agents` list not responding to the keyboard after detaching from a session, or when launched in a terminal tab left in win32-input-mode
- Fixed the recommended Console sign-in in `/login` failing with an OAuth error before showing a sign-in URL on machines where it can't be used (for example when `ANTHROPIC_API_KEY` or an API key helper is set); it now falls back to the API-key sign-in
- Fixed model names in `/model` and fast-mode switch notices to render as code, so suffixes like `[1m]` display literally instead of as a link
- Fixed `claude agents` skipping the workspace trust prompt when the `CI` environment variable is set
- Fixed `claude agents` crashing on launch when the PR-status cache held a malformed entry
- Fixed agent view resurrecting a weeks-old background session after the machine was off: such a session now shows as stopped at its real end, and opening it asks before resuming its saved conversation
- Fixed agent view sometimes opening an older conversation, and dropping the typed prompt, when starting a new session
- Fixed `claude agents`: opening a stopped session that you already resumed in another terminal no longer starts a second process on that conversation; the row now says it is open in a terminal
- Fixed `claude agents` and `claude rm` refusing to delete a session ("has commits that are not pushed anywhere") when its worktree branch was already merged into your checked-out default branch (e.g. local `main`) but not yet pushed
- Fixed background sessions waiting silently when a `PermissionRequest` or `PreToolUse` hook prints an invalid answer: the `claude agents` row now names the hook and the schema error
- Fixed hooks silently treating a stdout `{…}` object that isn't valid JSON as plain text; it's now reported as a hook error with the parse message
- Fixed `/mcp` listing a project `.mcp.json` entry that declares the claude.ai connector type under the trusted "claude.ai" heading; it now appears under its real scope
- Fixed MCP servers whose `headersHelper` supplies the `Authorization` header falling into OAuth discovery on a 401 instead of re-running the helper and retrying the call as documented
- Fixed `/login` to a Claude apps gateway hanging when the managed-settings security approval dialog was required
- Fixed gateway model discovery (`CLAUDE_CODE_ENABLE_GATEWAY_MODEL_DISCOVERY`) never running when `apiKeyHelper` is the only credential
- Fixed `claude logs` leaving mouse tracking, bracketed paste and the alternate screen switched on in the terminal it was run from
- Fixed the trust dialog's list of repo permission rules showing a garbled character when a long rule was cut off in the middle of an emoji
- Fixed the permission mode indicator staying hidden behind the "Press Ctrl-C again to exit" hint when you press shift+tab right after ctrl+c
- Fixed `/ultrareview` and locally seeded cloud sessions uploading uncommitted edits to `prod.env`-style and `*.tfvars` files, or to editor swap, temp, and backup copies of credential files (e.g. `key.pem.tmp`, `id_rsa.swo`); they now stay on your machine
- Fixed Remote Control sessions occasionally never showing a permission prompt or the latest messages on the connected device after the CLI silently reconnected
- Fixed cloud sessions occasionally failing at startup when the container's session credentials were not yet readable
- Fixed `claude remote-control` rejecting its own flags (e.g. `--spawn`, `--name`) when a global flag or a wrapper-injected option precedes the subcommand
- Fixed startup warnings (e.g. "N MCP servers need authentication") rendering one column right of the rest of the transcript
- Fixed a backgrounded worktree session losing its checkout: the background session now holds the worktree's lock while it runs, so cleanup and `git worktree remove` leave it alone
- Fixed @-mentions of other sessions not matching names typed with non-Latin characters (for example Korean entered through an IME)
- Fixed an invalid `crossSessionInbound` value being silently ignored: it now warns and holds cross-session messages (user settings) or refuses them (managed settings) until fixed
- Fixed rate-limit, usage, and fast-mode messages telling you to run `/usage-credits` when that command isn't available for your organization (e.g. hidden with `DISABLE_EXTRA_USAGE_COMMAND`)
- [VSCode] Fixed a chat tab getting stuck on "No conversation found" when its session was never saved; it now starts a new conversation instead
- Improved the Workflow tool's prompt footprint: its description is now about 1k tokens instead of 5.7k, with the script-writing reference moved into a bundled `workflow-authoring` skill
- Improved the prompt-footer PR badge to check GitHub less often while the pull request is unchanged; a push or a `gh pr` command still refreshes it right away
- Improved managed settings: client-side timeout, MCP startup-mode, and stream-watchdog env vars no longer trigger the settings-approval prompt
- Improved `/ultrareview <PR#>` to check before launch that the GitHub account connected to your Claude account can access the repository, and to explain how to fix it, instead of failing after the cloud session starts
- Improved cross-session messaging: falls back to a private per-user `/tmp` directory when the default one can't be used, and the notice and `/status` name the directory to fix
- Changed shift+enter in the agent view dispatch input to insert a newline (matching the prompt); ctrl+enter now dispatches and attaches
- Changed `/loop`: self-paced dynamic mode and the no-prompt autonomous default are now always available, including on Bedrock/Vertex/Foundry
- Changed Anthropic telemetry export failures to log at debug level as `[Anthropic telemetry]` instead of `[3P telemetry] OTEL diag error`, so they are not mistaken for your OTel collector failing
- Changed cross-session messaging in Linux user namespaces: root-equivalent trust for unmapped owners is limited to canonical system directories
- Changed `SendMessage` from a subagent to another session: the result now notes that any reply is delivered to the parent session's conversation, not to the subagent

## 2.1.247

- Added the `SendFeedback` tool: when something goes wrong in a session, Claude can draft a feedback report for you to review and send from `/feedback` (turn off with the `feedbackDrafts` setting)
- Added `{id, text, cooldownSessions, priority}` entries, `tipsFile`, and `label` to `spinnerTipsOverride`, so organizations can rotate their own tips alongside the built-in ones
- Added a tip on Bash permission prompts pointing to auto mode, with a one-keystroke "Yes, and switch to auto mode" option
- Added `/claude-api cost-optimize` to profile an existing project's Claude API spend and work through cost levers (caching, token hygiene, batch, effort, model choice) one measured change at a time
- Updated the `/claude-api` skill with Admin API coverage (organization members, invites, workspaces, API keys, rate limit reports, workload identity federation, CMEK)
- Fixed fast arrow-key + Enter sequences acting on the row above the one you navigated to in history search, `/config`, `/mcp`, `/skills`, background tasks, and `/model`
- Fixed sub-agents dying on a first-call model 404: they now use the session's fallback model chain, and the error returned to the parent includes the error type, status, request id, and model
- Fixed a hook or background agent that printed megabytes of error output being able to overflow the conversation and wedge the session on "Prompt is too long"
- Fixed Ctrl keyboard shortcuts not firing under non-Latin (e.g. Cyrillic) keyboard layouts in kitty-protocol terminals
- Fixed text like `<35;150;7M` being inserted into the prompt when a mouse report arrived split across reads right after the escape prefix
- Fixed the Bash sandbox's after-command cleanup deleting a dotfile-managed `~/.claude/settings.json` symlink (nix/home-manager, stow) when it is repointed outside the sandbox's writable area
- Fixed `/terminal-setup` overwriting your entire Zed `keymap.json` instead of merging in its keybinding
- Fixed `/rename` silently confirming when the session registry could not be updated; it now says other sessions may still show the old name
- Fixed `/compact` and "Summarize from here" in sessions started with `--agent` summarizing under the default system prompt instead of the conversation's own
- Fixed a background session showing "opening…" forever in `claude agents` after its terminal host process died; the row now fails within seconds with the reason, and Enter restarts it
- Fixed unbounded memory growth when a hook's or background task's output file could not be written; the file now notes where output was lost
- Fixed `/install-github-app` over SSH: the copy shortcut now says how the sign-in URL was copied instead of always claiming success, and the URL appears immediately when no browser can open
- Fixed shell commands carried over from the foreground logging an internal error or showing a misleading `[exited with code -1]` line when they finish in background sessions
- Fixed a version-less marketplace plugin's live cache directory being deleted and recreated on a second-scope install, which could disrupt a running session using it
- Fixed Remote Control sessions started with `/remote-control` not reporting the working-tree diff to connected clients
- Fixed self-hosted runner sessions reporting `running` before Claude Code had started, which could trigger a premature "Claude is waiting for your input" notification from the Claude desktop app
- Fixed first-run setup exiting with "Unable to connect to Anthropic services" when managed settings configure Claude apps gateway sign-in and Anthropic endpoints are unreachable
- Fixed cloud sessions (Claude Code on the web, desktop and mobile apps) sometimes showing the previous permission mode when you switch modes right after sending a message
- Fixed cloud sessions going silent when the session's container restarts between turns while a background agent, shell, or monitor is still running — the resumed session now reports the lost work
- Improved plugin marketplace hardening: names containing control or invisible characters are rejected, and marketplace-supplied text in `/plugin` and `claude plugin` output is escape-safe
- Improved Bedrock, Vertex, and Foundry sessions (and any with telemetry disabled): Claude is now told when a configured MCP server failed to connect, instead of concluding its tools don't exist
- Changed Sonnet 5's default auto-compact window to its full 1M context, so sessions on the 1M window now auto-compact at about 967K tokens instead of about 934K
- Changed cross-session peer messages to collapse by default to a one-line `Message from @<sender>: <first line>` preview; Ctrl+O expands the full body
- Changed terminal hyperlinks in rendered markdown: link targets that point at a network or automounter path, contain a control character, or lead with an invisible character now render as plain text
- Changed the prompt-footer PR badge to skip its GitHub re-check on terminal refocus when the last check is under a minute old
- Changed analytics to stay off from startup, not only after login, when managed settings force gateway login or a custom OAuth deployment is configured
- Changed Claude apps gateway sign-in requests to identify Claude Code (a `surface=claude_code` device-authorization parameter and a `claude-code/<version>` User-Agent)
- Changed organization sign-in enforcement to exit at start when the administrator's managed settings cannot be read, even if host-supplied or per-user Windows registry settings exist

## 2.1.246

- Added a startup warning for Bash allow rules with a wildcard before the subcommand (e.g. `Bash(git * main)`), since they also match options inserted before the subcommand
- Added an Auto mode tab to `/permissions` for viewing and editing auto mode classifier rules
- Added the turn's completion time to the end-of-turn duration line, e.g. `✻ Sautéed for 23s · done 6:05 PM`
- Fixed fullscreen mode showing a blank transcript after resizing the terminal and jumping to the bottom until the next keypress
- Fixed a severe transcript slowdown when a diff contained a very long single line (e.g. a base64 string); such lines now render truncated with a marker
- Fixed erratic fullscreen scrolling when positioned at an earlier message, including jump-to-bottom getting stuck mid-transcript
- Fixed background sessions failing to open after 45 seconds when Claude Code's starting directory had been deleted, the machine had slept, or the host is slow to start processes
- Fixed background sessions failing to open with "Couldn't start the background service … EACCES" when another Claude Code process was re-installing the npm package at that moment
- Fixed markdown rendering being disabled for a whole message when its first 500 characters contained no markdown, and for `+`/`N)` lists and setext headings
- Fixed MCP tool calls interrupted by an incoming message in headless/remote sessions being reported to the model as "completed with no output" instead of an explicit interrupted error
- Fixed MCP tool arguments being sent as JSON strings when the parameter's schema is empty (`{}`), instead of their real type
- Fixed a command interrupted mid-run showing as "Ran 1 shell command" with no sign it was cut
- Fixed pressing ← or running `/background` during a dynamic workflow restarting its finished subagents; it now asks first and says how many subagents would restart
- Fixed opening a just-started session in `claude agents` while its worker was still booting (common on Windows) stopping it with "was stopped while the respawn was in flight"
- Fixed `claude agents` listing a backgrounded named session twice; backgrounding the same conversation again now numbers the new row (e.g. `my-session (2)`)
- Fixed the background retention sweep removing git worktrees under `.claude/worktrees/` that you created yourself when an old background-session record pointed at them
- Fixed auto mode tool calls being denied as "temporarily unavailable" on very large sessions by scaling the safety-check deadline with prompt size
- Fixed the plugin cache creating duplicate SHA-named directories for the same plugin
- Fixed plugin skills whose frontmatter `name` already includes the `<plugin>:` prefix showing it doubled in the slash menu (e.g. `/plugin:plugin:skill`)
- Fixed `claude plugin update` failing for an installed plugin given its bare name (only the fully-qualified name worked)
- Fixed plugin installation failing when `plugin.json` was saved with a UTF-8 byte-order mark (BOM)
- Fixed `/reload-plugins` reporting 0 skills for plugins that define skills under `skills/*/SKILL.md`
- Fixed hook error messages showing a literal `${CLAUDE_PLUGIN_ROOT}` instead of the resolved plugin path
- Fixed `/rename` replacing the theme's prompt border color (including a custom theme's `promptBorder`) with the default cyan; the border now keeps your theme's color unless you pick one with `/color`
- Fixed custom theme diff colors (`diffAdded`/`diffRemoved` and their dimmed variants) being ignored in diffs and the `/theme` preview
- Fixed a `keybindings.json` binding with an unknown action name silently deadening that key; it is now skipped so the default binding keeps working, and a warning is logged under `--debug`
- Fixed `/stats` activity heatmap showing each day's activity one cell off (Sunday's count under Monday) in timezones east of UTC
- Fixed `/fork` from an already-forked or backgrounded session starting the new session with an empty conversation
- Fixed prompts beginning with `/--` (e.g. Lean doc comments) being rejected as an unknown slash command instead of being sent to Claude
- Fixed the `@` file picker staying open after the typed text stopped matching a real path
- Fixed the status line's cost and duration resetting to zero after navigating to the agents view and back
- Fixed fullscreen mode moving keyboard focus onto the control under the pointer when you clicked the terminal window only to bring it back into focus
- Fixed path completion failing when the completion token or working directory contained a null byte
- Windows/macOS: Fixed headless sessions not cleaning up stale entries in `~/.claude/sessions` left by sessions that exited uncleanly
- Fixed the UI stopping with a render error on the first tool call when a third-party Anthropic-compatible endpoint (`ANTHROPIC_BASE_URL`) streams a `tool_use` block without an `id`
- Fixed the Write tool reporting "Out of memory" or freezing for a long time after overwriting a very large existing file, even though the file had been written
- Fixed `claude plugin install <name>` exiting silently (or hanging in a terminal) instead of reporting an error when `~/.claude/plugins/known_marketplaces.json` is empty or corrupted
- Fixed resumed sessions failing every turn with a 400 when the saved history contains tool blocks the Anthropic API does not accept (typically written by a third-party API proxy)
- Fixed `curl -fsSL https://claude.ai/install.sh | bash` failing with "Raw mode is not supported" for some Team/Enterprise users with server-managed settings
- Fixed sessions that ended in plan mode resuming outside plan mode in the VS Code extension, and in `claude -p --continue`/`--resume` with a permission prompt tool, when no permission mode was set
- Fixed the `Notification` hook not firing while the sandbox "Network request outside of sandbox" permission prompt is waiting
- Fixed Bash permission checks to always require approval for malformed commands with a dangling `&&` or `||` operator
- Fixed `--strict-mcp-config` sessions prompting to approve `.mcp.json` servers they would never load, which left background sessions waiting at startup
- Fixed telemetry and metrics requests to Anthropic carrying the API key configured for a third-party gateway (`ANTHROPIC_BASE_URL`); a credential is now only sent to its own host
- Fixed a visible API error on the first prompt after idle when `apiKeyHelper` returns short-lived JWTs: an expired cached token is now refreshed before sending, and 401/403 auth errors retry quietly
- Fixed memory growing with session length in the fullscreen and Ctrl+O transcript views: each rendered message row no longer retains a full copy of the transcript-wide tool lookups
- Fixed `/ultrareview` runs and cloud sessions launched at the same time from one repository (e.g. from several worktrees) sometimes starting with another launch's uncommitted changes
- Fixed the task progress count (e.g. `3/5`) shown for background cloud sessions such as `/autofix-pr` occasionally missing a task
- Fixed Remote Control sessions keeping their placeholder name in claude.ai and the Claude app until the second prompt; the auto-generated title now appears after the first prompt
- Fixed MCP tools marked `requiresUserInteraction` still offering "Yes, and don't ask again" in their permission prompt; the option wrote an allow rule the tool then ignored
- Fixed the self-hosted runner ending its live sessions or exiting when a work-poll response is malformed (e.g. an intercepting proxy's HTML page); it now retries the poll
- Improved `/cd`: the new directory's project settings, hooks, `.mcp.json` servers (behind the usual approval prompt), skills, and agents now take effect right after the move instead of on `--resume`
- Improved Bash tool latency on bash shells by replaying snapshot functions without a base64 subshell per function
- Improved subagent results: a subagent that stops at its `maxTurns` limit now returns its output marked as partial, with a hint to continue it via `SendMessage`, instead of appearing finished
- Improved non-interactive sessions (`-p`, SDK, cloud sessions) to automatically continue a response cut off mid-stream by a server error, connection loss, or stall instead of ending with an error
- Improved attribution of usage telemetry to your organization for workload identity federation sessions, events sent while `apiKeyHelper` runs at startup, and after a login token expired while idle
- Changed `/code-review` so Claude can also start it on its own on Bedrock, Vertex AI, and Foundry, through the Claude apps gateway, and when telemetry or non-essential traffic is disabled
- `/goal`: Changed idle sessions to start at most three check-ins on long-running background work per goal; your next message allows three more
- Changed `claude install` and `claude update` to defer a pending managed-settings consent prompt to the next interactive session instead of prompting mid-command
- Changed OpenTelemetry plugin events for plugins synced from claude.ai: `plugin_id_hash` now reflects the plugin's real marketplace, and `enabled_via` is `admin-install` for admin-installed plugins
- Fixed the command sandbox's filesystem configuration not respecting `--setting-sources`

## 2.1.245

- Fixed a crash on startup on Linux distributions that ship glibc 2.44 (for example Arch Linux, CachyOS and Fedora Rawhide)

## 2.1.243

- Added a Loops breakdown to `/usage`: per-loop run count, total tokens, tokens per run, and last run, so runaway or chatty `/loop` tasks are easy to spot
- Added `modelPicker` setting: curate the `/model` picker with an ordered, labeled list of models (any id spelling, including Vertex/Bedrock ids), appended to or replacing the built-in lineup
- Added `promptCacheTtl` and `subagentPromptCacheTtl` settings so API-key and cloud-provider users can keep a 1-hour prompt cache on the main conversation while subagents stay at 5 minutes
- Added `modelPricing` managed setting so an organization's contracted per-model rates and discount multiplier are used for `/cost`, the status line, and telemetry cost figures instead of list price
- Added a keyless sign-in under `/login` → Anthropic Console: "Sign in with your Console account" (recommended) alongside creating an API key, so organizations that don't allow API keys can sign in
- Added a `Skipped sources` line to `/status` that lists managed settings sources (for example `managed-settings.json`) present but not applied because a higher-precedence managed source is active
- Added a `managed` marker in `/mcp` and `/plugins` on claude.ai connectors whose authentication is managed by your organization
- Added a tip pointing claude.ai users who haven't connected GitHub for Claude Code on the web to `/web-setup`
- Added a `/status` line showing whether GitHub is connected for Claude Code on the web (Pro/Max), pointing to `/web-setup` when it isn't
- Added the model (and effort level) each subagent ran on to `/tasks` and the agent detail dialogs
- Fixed remote MCP servers in non-interactive (`-p`) and SDK sessions never recovering after a dropped connection; they now reconnect automatically or report as failed
- Fixed MCP server sign-in started from the desktop app failing with "Invalid redirect URI" on servers that support client ID metadata documents (for example Linear)
- Fixed auto mode staying unavailable at startup when a temporary server-side disable was cached and later flag fetches failed
- Fixed auto mode tool calls being denied as "temporarily unavailable" after about a minute of waiting when the API was briefly overloaded and asked the client to retry
- Fixed the `/model` picker silently ignoring an Ultracode selection; picking Ultracode now applies it to the current session
- Fixed `/resume` only listing the 50 most recent sessions; the picker now loads more as you scroll
- Fixed cloud sessions resuming after a mid-turn restart with a pending hook or background-task notification re-sent as the prompt instead of the normal continuation message
- Fixed cross-session messaging silently turning off inside user namespaces and rootless containers after the 2.1.232 socket-directory hardening
- Fixed text that hangs outside its container (for example the sign-in URL in `/login`) losing its leading columns when another part of the screen repaints
- Fixed `spellcheck` not underlining a misspelled word typed directly after an emoji
- Fixed background subagents not waking when their last background Bash task completes
- Fixed sessions going silent for 10+ minutes when the Anthropic API never starts a response: the request now times out after ~3 minutes, retries once, then shows `API Error: No response from API`
- Fixed auth, model-availability, and other client-generated error messages rendering like model output instead of as error lines
- Fixed workload identity federation in CI: processes in one job share the exchanged token instead of re-exchanging the single-use token; a rejected exchange fails fast with the server's message
- Fixed server-managed `companyAnnouncements` not showing at startup in a session that began with signing in (for example the first launch after `/logout`)
- Fixed hook `if` conditions like `Bash(cat *)` firing on unrelated Bash commands when the command contained `$()` or backtick command substitution followed by more arguments
- Fixed plugin dependencies declared with a `marketplace` field never resolving when both plugins are loaded together via `--plugin-dir`
- Fixed `/reload-plugins` keeping the LSP tool after the last LSP plugin is disabled; it now also warns before an LSP plugin change that would re-read the conversation
- Fixed `--agents` silently ignoring invalid JSON or invalid agent definitions; it now exits with a clear error, like `--mcp-config`
- Fixed `/status` showing "Found invalid entries in: ." with no filename when `~/.claude.json` has an invalid MCP server entry
- Fixed `/clear` removing the `/rename` session name from the prompt bar even though the name was kept for the new session
- Fixed Ctrl+R history search and up-arrow history breaking when `~/.claude/history.jsonl` contains a malformed entry
- Fixed Ctrl+[ not leaving vim INSERT mode in terminals that encode modified keys (modifyOtherKeys / kitty protocol)
- Fixed the local IDE connection being routed through `HTTPS_PROXY` (and sometimes failing) when `localhost` was listed in `NO_PROXY` but not lowercase `no_proxy`; both casings are now honored
- Fixed sandbox network-violation details being dropped from the Bash tool result when the blocked command still exited 0 (for example `curl` printing the proxy's 403 page)
- Fixed the status line `rate_limits` fields and `/usage` still showing a rate-limit window's pre-reset usage percentage after the window reset while the session was idle
- Fixed `claude --teleport <session>` exiting on uncommitted changes instead of offering to stash them and continue, as the session picker already does
- Fixed `/web-setup` repeatedly asking you to log in when an older GitHub CLI (without `gh auth token`) was already authenticated
- Fixed Claude in Chrome losing its connection to Claude Code after an auto-update cleaned up the version it was set up with; the native host now launches via the stable `claude` launcher
- [VSCode] Fixed sessions started before feature flags were first fetched (for example right after install) opening in the default permission mode instead of auto mode or your configured default mode
- [VSCode] Fixed Focus view sections you expanded collapsing on their own during subagent tool activity
- Improved startup time: sandbox and MCP bring-up no longer block the first frame, bare launches skip subcommand registration, and workflow discovery, settings, and trust-store work is cheaper
- Improved native install and auto-update download size: the binary is now zstd-compressed (about 75 MB instead of 340 MB on Linux x64)
- Improved attribution of usage telemetry to your organization for sessions that authenticate with `ANTHROPIC_AUTH_TOKEN` directly against the Anthropic API, so its data-handling settings apply
- Improved native binary size: about 2 MB smaller by storing the bundled skill and prompt text more compactly
- Improved memory usage of native builds: code is now loaded on demand instead of keeping the whole bundle resident (roughly 40–70 MB less memory per session)
- Improved peak memory usage in long-running sessions (the runtime now garbage-collects sooner as the heap grows)
- Improved `/login` over SSH: the sign-in URL appears immediately, pressing `c` reports how the URL was copied instead of always claiming success, and a hint explains how to select text in fullscreen
- Improved the error when effort `xhigh`/`max` is used with thinking turned off: it now names the level, the setting that disabled thinking, and `/effort high` as the fix
- Improved `/loop`: consecutive wake-ups where Claude has nothing to do now fold into a single line in the terminal instead of printing each one
- Changed the sandboxed Bash tool prompt to no longer list allowed network hosts, so Claude attempts requests (and you can approve new hosts) instead of assuming unlisted hosts are blocked
- Updated the `/model` picker and the bundled `claude-api` skill to show Sonnet 5's $2/$10 per Mtok pricing as its standard list price rather than a limited-time promo
- Changed computer use on macOS so clicking the desktop, Dock, or a Finder window requires granting Finder via the access dialog, like any other app
- Changed `/model`, `/fast`, and `/effort` to also run immediately instead of queueing until the turn ends on Bedrock, Vertex, and Foundry and when telemetry is disabled
- Fixed `claude remote-control` exiting and stranding attached Remote Control sessions when the server drops its environment mid-session; it now recovers
- Fixed Remote Control sessions served by `claude remote-control` sometimes getting stuck after it was stopped and restarted, for Team and Enterprise members without an admin or owner role
- Changed the cross-session messaging inbox socket to close connections that send no complete line within 30 seconds; scripts posting to it should connect once their data is ready
- Improved the notice when resuming a conversation whose Remote Control is held by another terminal: it now says sessions on other machines can't be seen from, or reach, this one
- [VSCode] Improved history trimming in long sessions: older tool-activity rows are dropped first so your messages and Claude's replies stay visible
- [VSCode] Improved attribution of the extension's own usage telemetry to your organization when you are signed in with a Claude account, so its data-handling settings apply

## 2.1.241

- Bug fixes and reliability improvements

## 2.1.240

- Bug fixes and reliability improvements

## 2.1.239

- Cost estimates (`/cost`, status line, `--max-budget-usd`) now include the 1.1× US-only-inference premium for data-residency workspaces
- Added the one-time fullscreen renderer offer on Bedrock, Vertex, Foundry and other previously excluded setups; new installs there now start in fullscreen
- Added `/claude-api upgrade` to migrate Python projects from `anthropic` 0.x to 1.x, and updated the skill's Python reference for 1.x (timeouts use `anthropic.Timeout`, not `httpx.Timeout`)
- Cloud sessions: plugins synced from claude.ai now show as `name@synced`, work with `claude plugin enable/disable <name>@synced`, and never override a same-named plugin you installed
- Alpine/musl builds: native image paste, clipboard, and audio-capture add-ons now load (musl-built binaries instead of glibc ones refused by the runtime)
- The usage-limit message shown when your monthly spend limit is already used up now also says when your session or weekly limit resets
- Fixed Bedrock streaming behind proxies that strip the response Content-Type header, which silently doubled billed API calls by re-running every turn non-streaming
- Fixed Claude Code hanging at startup behind an HTTPS proxy when using Bedrock with an SSO profile and `awsAuthRefresh` — the credential pre-check now honors `HTTPS_PROXY`
- Fixed a raw crash dump when starting Claude Code from a directory that no longer exists; it now prints a clear message
- Fixed Edit and Write calls pausing for about 5 seconds in JetBrains IDE terminals when the Claude Code plugin is connected
- Fixed a race where pressing Esc with a prompt queued could let the next turn finish early, leaving the session idle while Claude was still working and letting a later resubmit repeat actions
- Fixed WebFetch retaining expired page content in memory for the whole session instead of the intended 15 minutes
- Fixed cloud sessions (Claude Code on the web, desktop and mobile apps) resuming out of plan mode after an idle worker restart
- Fixed MCP elicitation forms taller than the terminal being clipped in fullscreen mode: the form now fits the window, with hidden fields reachable by scrolling and Accept/Decline always visible
- Fixed remote MCP servers staying failed after a transient 5xx on a mid-session reconnect in cloud sessions or via SDK `setMcpServers()`
- Fixed custom session titles disappearing from `/resume` after more than ~64 KB of conversation was written following the rename
- Fixed `claude -c`/resume picking up sessions from a different directory whose path differed only by characters like `_`, `-`, or `.`
- Fixed `/resume` and the agents view showing a session as recently changed (and reordering it) when only its file was touched or it was merely reopened
- Fixed `/resume` in all-projects mode telling you to `cd` into a deleted directory (e.g. a removed worktree); such sessions now resume in the current directory
- Fixed the `dark-ansi` theme rendering expanded tool results in fullscreen mode with text the same color as the background
- Fixed the fullscreen renderer prompt reappearing on every launch when it could never be answered; it now stops after being shown on three launches
- Fixed `.worktreeinclude` patterns starting with `**/` silently matching nothing when the target lived in a gitignored directory
- Fixed agents, skills, and commands whose `.md` file starts with a UTF-8 BOM being silently ignored
- Fixed `/insights` echoing literal `<message>` tags in its response on some models
- Fixed marketplace `metadata.pluginRoot` having no effect: bare plugin source names now resolve under it as the docs describe
- Fixed mouse movement in browser-based terminals inserting text like `"35;150;7M"` into the prompt when a mouse report arrived split across writes
- Fixed custom theme overrides for the effort/ultracode status badge colors being ignored
- Fixed OpenTelemetry trace fragmentation: tool executions deferred by a `PreToolUse` hook now resume in the original turn's trace instead of starting a new trace
- Fixed vim mode in the agent view: Escape now switches to NORMAL mode and keeps your text instead of clearing the prompt
- Fixed the `selection:copy` keybinding silently dropping a text selection that had been extended with Shift+Arrow keys
- Fixed the `/voice` startup tip still appearing after voice dictation was enabled via the `voice.enabled` setting
- Fixed shell-mode (`!`) Tab completion dropping the `./` from a `./script` path, which left a command the shell couldn't run
- Fixed fullscreen mode answering a permission prompt or pressing a button when you clicked the terminal window only to bring it back into focus
- Fixed slash-command panels (e.g. `/config`, `/model`) in fullscreen mode covering the latest messages; the conversation now stays pinned above the panel
- Fixed the `/workflows` detail dialog overflowing the terminal and losing its header off-screen when opened while Claude is still responding
- Fixed the Linux sandbox making a nonexistent `.git/config.worktree` unreadable, which broke every sandboxed git command in repos with `extensions.worktreeConfig` set
- Fixed hooks failing with "posix_spawn ENOENT" after the session's working directory was deleted; they now run from the project root or home directory instead
- Fixed `claudeMdExcludes` not excluding a symlinked `.claude/rules` file when the pattern names the rules directory or the symlink rather than its target
- Fixed runaway session-title syncing to Remote Control when two Claude Code processes shared one background job's state (2.1.232 regression); title updates are now deduplicated and rate-limited
- Fixed sessions whose title starts with `/` being unaddressable by `SendMessage` and shown as "(untitled)" in `ListAgents`
- Fixed Ctrl+W, Ctrl+U, Ctrl+K, Option+Backspace, Option+D and vim `df`/`dt` leaving a broken `[Pasted text #N]` placeholder when the cursor was inside it
- Fixed masked (password-style) inputs such as the login code field letting their text be pasted back with Ctrl+Y elsewhere or saved to prompt history when cleared with double Esc
- Fixed Ctrl+Backspace deleting one character instead of a word in search boxes
- Fixed a request rejected by an organization policy check being re-sent before the rejection was shown
- Improved the reminder shown after compaction so a skill's original arguments are not re-run as a new request
- Long file paths on tool-use rows now truncate in the middle to stay on one line
- Remote sessions keep sending keep-alives while a long `SessionStart` or `Setup` hook runs, so the container is not idle-reaped mid-hook
- `/goal`: repeat check-ins on long-running background work now back off (30 min, then 1 h, then every 2 h) instead of repeating every 30 minutes
- `/goal`: resuming a session from the `claude --resume` picker now restores its active goal
- `ListAgents` now tells a session its own name (the one peers use to message it), and `SendMessage` to your own name says so instead of "no agent named …"
- `ListAgents` and `/list-agents` now list your live teammates (previously only subagents and other sessions appeared, so a reachable teammate looked absent)
- `keybindingFlavor: "readline"` now also matches Bash for word keys: Alt+F and Ctrl/Option+→ stop at the end of the word, Alt+D deletes to it (Ctrl+Y pastes it back), and punctuation separates words
- Persistent retry mode (`CLAUDE_CODE_RETRY_WATCHDOG`) now fails immediately on organization spend-limit and out-of-credits errors instead of waiting indefinitely for a reset
- Claude in Chrome: `/clear` now closes the session's Chrome tab group, and empty groups are closed on `/resume` and when Claude Code exits
- Remote sessions: images uploaded from mobile now include their saved file path, so Claude can copy them into files it creates
- Claude Code on the web: requests from Bash and other tools to non-API anthropic.com hosts (e.g. www, docs) now go through the session's network proxy, so your environment's allowed domains apply
- Remote Control: clearer message and `claude doctor` wording when Remote Control isn't enabled for your account
- Windows: cross-session messaging is now available, so Claude Code sessions across your machines can message each other with `SendMessage` and find each other with `ListAgents`, as on macOS and Linux
- [VSCode] "View usage" in the usage-limit banner now sits inline with the warning text instead of floating mid-banner

## 2.1.238

- Added a `keybindingFlavor` setting: set it to `"readline"` to make Ctrl+W in the prompt delete back to the previous whitespace, as in Bash; the default (`"classic"`) is unchanged
- Plugin marketplaces: `headersHelper` on a url marketplace or a catalog entry runs a command that mints HTTP headers (e.g. a short-lived token) for catalog and same-origin archive fetches
- A catalog entry's `headersHelper` runs only when you install or update that plugin, after its command is shown; `claude plugin install/update` ask `[y/N]` (or pass `-y`)
- Added `claude self-hosted-runner --defer-shutdown-max-min <minutes>`: on SIGTERM, keep serving attached sessions, park what is left after that many minutes, then exit
- Added `claude self-hosted-runner --proxy-authorization-command` / `--proxy-authorization-file` for egress proxies that require a freshly issued `Proxy-Authorization` header on every connection
- Fixed unbounded memory growth in long interactive sessions: subagent tool results are now released once they leave the recent display window
- Fixed custom, project, and plugin output styles drifting back to the default voice mid-session
- Fixed `CLAUDE_CODE_ENABLE_PROMPT_SUGGESTION=true` not keeping prompt suggestions on when your account is near, but not over, its usage limit
- Fixed worktree-isolation Bash refusals telling you to remove a redirect when the command had none
- Fixed self-hosted runners occasionally being removed by the server after a single slow or lost poll request, handing their healthy session to another runner
- Fixed MCP elicitation dialogs showing nothing for URLs longer than 4,096 characters, and permission prompts dropping the "don't ask again" option when the project path didn't fit the terminal width
- Fixed leftover `/tmp/claude-*-cwd` files when a Bash command is killed, times out, or is interrupted
- Fixed held Backspace being ignored on terminals that send Ctrl+H for Backspace when keystrokes arrive in large bursts (slow SSH/mosh links)
- Fixed text-wrapping in permission prompt diffs: lines containing wide multi-code-point characters (such as emoji) or tabs are no longer clipped
- Fixed killing a suspended (Ctrl+Z) session sometimes leaving the terminal in bracketed-paste mode with the cursor hidden
- Fixed stdio MCP servers receiving a `server/discover` request before `initialize`, forcing lazy servers to start their backend on every session open
- Fixed a proxy's refusal of a connection being reported as a generic network error instead of naming the proxy
- Fixed the `/model` and `/effort` cache-miss warning appearing when the prompt cache had already expired
- Fixed per-task Stop from the Remote Control tasks panel doing nothing on CLI-hosted sessions
- Fixed remote sessions exiting when a client delivered a user message without a valid role
- Fixed Remote Control sessions started by `claude remote-control` inheriting session-scoped environment variables from the launching shell
- Fixed a Remote Control session whose process crashed staying unavailable until `claude remote-control` was restarted; it can now be reused when you next message it
- Fixed Remote Control messages sent from the web or Desktop while Claude is mid-turn disappearing from the transcript after the turn finishes
- Fixed Remote Control model picks made on a phone or web not updating the model shown in the terminal
- Fixed Remote Control disconnecting with "login expired" when a brief network hiccup delays renewing your sign-in; it now retries and stays connected
- Fixed Remote Control reporting a failed reconnect on sign-out; signing out now ends the session with a clear message
- Fixed `ListAgents`/`SendMessage` reporting "Remote Control is not connected" in sessions run by `claude remote-control` (server mode) or Desktop/IDE hosts; they now list and reach Remote Control peers
- Fixed `ListAgents` and `SendMessage` exposing the idle worker that the agent view pre-warms for your next background session; it now appears only once a task claims it
- Cross-session messaging: sending to a session on this machine that refuses inbound messages (e.g. `crossSessionInbound: "refuse"`) now reports "refused" to the sender instead of a silent success
- Cross-session messaging: a session whose inbox drops your messages (rate limit or full queue) now tells your session, instead of the messages vanishing silently
- Improved startup: bare `claude` starts sooner on macOS
- Improved Bash tool permission checking for zsh-specific syntax in shell conditionals
- Improved Remote Control connection resilience: brief HTTP 403 refusals from a network edge, VPN, or proxy are now tolerated for up to 3 minutes, with the refusing party named when a block persists
- Improved startup responsiveness: the automatic update check now runs about 10 seconds after launch instead of competing with startup for CPU
- Updated the bundled `claude-api` skill for the Managed Agents Aug 19 release: web search/fetch domain settings and memory stores on self-hosted sandboxes
- Changed Ctrl+L and Cmd+K in fullscreen to always just repaint — the double-press `/clear` shortcut was removed, and 1-row nvim terminals no longer trigger automatic `/clear` loops
- Changed `claude mcp list` and `claude mcp get` to show disabled servers as `⊘ Disabled` instead of connecting to them for a health check
- MCP `headersHelper` in a project `.mcp.json`, and inline MCP servers in project or `--add-dir` agent files, now require that folder's trust dialog to have been accepted (also under `claude -p`)
- MCP `headersHelper` from a project `.mcp.json`, plugin, or agent file runs without inherited credential env vars; user, managed and claude.ai-scope helpers now run from the Claude config dir

## 2.1.237

- Fixed prompt caching for sessions using an LLM gateway or custom base URL
- Added a built-in "Concise" output style: Claude leads with results and skips preamble and narration, while doing the work just as thoroughly. Select it under Output style in /config.

## 2.1.236

- Added `ANTHROPIC_DEFAULT_MODEL` environment variable: sets the model new sessions start on, while a `/model` pick still overrides it and persists across restarts (unlike `ANTHROPIC_MODEL`)
- Added `notify_when_idle` to cross-session `SendMessage`: ask another Claude Code session on this machine to send one notice when it next goes idle — opt-in, one-shot, no polling (macOS and Linux)
- Sandbox: on macOS, wildcard read-deny rules (e.g. `**/.env`) now take precedence inside allowed read regions, cover matched directories' contents, and can't be bypassed by renaming the denied file
- Fixed clipboard copy, background housekeeping, background sessions, and local MCP logs breaking after the directory a session had switched into was removed (since 2.1.229)
- Fixed the fullscreen renderer failing permanently after a single failed start: it now falls back to the classic renderer instead of exiting on every subsequent launch
- Fixed the `/model` picker rendering taller than the terminal: it now shows only as many models as fit the window, with the rest reachable by scrolling
- Fixed `SendMessage` calls being rejected when a malformed closing tag left the message text inside the summary field
- Fixed unhandled promise rejections when a subprocess fails to start, for example `powershell.exe` on WSL with Windows interop disabled (regression in 2.1.234)
- Fixed fullscreen mode sometimes not showing a newly sent message until the next update after the terminal was resized
- Fixed a blank band that could remain above the prompt after clearing a multi-line prompt, and panes not repainting after resizing the terminal away and back, in fullscreen mode
- Fixed the managed-settings approval prompt sometimes not appearing at startup while still capturing the first keypress as approval
- Fixed terminal tab titles jumping in tmux (iTerm tmux integration): the title is now written only when its text changes instead of animating every 960ms
- Fixed an unclear error when the cloud environments list came back empty or malformed
- Fixed the Fable 5 first-time usage-credits prompt auto-selecting the fallback model after 60 seconds with no answer when using Remote Control
- Fixed spinner tips never appearing, with a repeated background error, when the cached guest-pass reward in `~/.claude.json` was malformed
- Fixed skills hot-reload in SDK/VS Code sessions raising an error on every skills change after the session's working directory was deleted (2.1.229+)
- Fixed self-hosted runner sessions released on idle, retire, or startup timeout occasionally resuming on another runner before the post-session hook had finished
- Fixed the Clawd mascot's eyes and feet rendering unevenly in iTerm2 at some font sizes
- Fixed occasional runaway session recaps: recap text (automatic and `/recap`) is now capped at 400 characters, cut at a word boundary
- Improved startup performance: the session counter is now written in the background
- Improved auto mode: `Monitor` allow rules are now set aside while auto mode is active, so Monitor commands are reviewed the same way Bash commands are
- Improved auto mode on Bedrock, Vertex AI, and Foundry, and when telemetry is disabled: the classifier now uses the same defaults as on the Claude API, including severity-scored classification
- Improved auto mode: the git status check can no longer be fooled by a repo's `status.showUntrackedFiles=no` setting into reporting a clean tree
- Changed the `/model` picker to highlight only the newest model's name, so the highlight marks the new release rather than an arbitrary subset of the list
- `/goal`: an idle session whose goal is parked behind long-running background work now checks in automatically after 30 minutes (then 1h, 2h) instead of waiting for you to return
- `/usage` now shows the usage-credits spend row for Team and Enterprise members, and shows a capped row at 0% before anything is spent
- SIGTERM in print/SDK mode no longer records an interrupted turn or synthetic tool denials before exiting; running commands are still terminated and the process still exits with code 143
- Pressing Enter on a slash-command typo or a command unavailable in this session now reports it instead of running the closest fuzzy match; prefixes and aliases still run
- Remote Control now marks a session offline within seconds when the CLI exits or its terminal closes
- `SendMessage` now refuses further messages to a session up front once a rapid burst would exceed what that session's inbox accepts, instead of reporting them sent while they were dropped
- Aligned the session title chip on the prompt border with the footer's right edge
- Right-aligned footer items (goal indicator, session state, background agent status) and truncated notices now share a consistent right margin with the rest of the prompt area
- [VSCode] Added screen reader support for the transcript: live announcements for replies, permission requests, errors, and status changes, plus per-turn heading navigation

## 2.1.235

- Added an optional `spellcheck` setting that underlines misspelled words in the prompt input as you type, using your installed `aspell`, `hunspell`, or `ispell`
- Fixed whole-prompt-cache invalidation when a language server disconnected or reconnected mid-session
- Fixed nested markdown list items misaligning at depth 3+ and added a hanging indent to wrapped list items in the terminal UI
- Fixed prompt input highlights (slash commands, keywords, mentions) appearing shifted by one or more characters in some multi-line prompts
- Fixed Shift+Tab inside the permission prompt's comment field approving the edit and granting session-wide edit permission instead of closing the field
- Fixed the Agent tool advertising a general-purpose default in sessions where that agent is unavailable: an omitted `subagent_type` there now gets a clear error listing the available agents
- Fixed notebook cell delete/replace approval dialogs silently omitting the existing cell content when the notebook or cell could not be read; the dialog now says why
- Fixed slash commands run while Claude is responding showing HTML entities instead of the actual characters
- Fixed the prompt footer not showing the "Update installed" restart notice after a background auto-update
- Fixed the expanded task list (`ctrl+t`) always starting collapsed when resuming or relaunching into a session that still has open tasks
- Improved memory and CPU usage while cloud sessions such as `/ultrareview` or `/autofix-pr` run in the background — their event streams are no longer re-scanned and re-rendered on every update
- Improved permission dialogs: display text and "don't ask again" options now always match what a grant would cover, and "don't ask again" is withheld when contents cannot be fully displayed
- Improved the embedded `grep` in native macOS/Linux builds: pathological patterns now fail fast instead of exhausting memory, and `-m N` with `-A/-C` prints correct context
- Improved the context-limit error to say when auto-compact is off and point to `/config` to re-enable it
- Vim mode: NORMAL mode and cursor position are now preserved when toggling the detailed transcript (ctrl+o) or closing a panel
- Dialogs: arrow keys and Enter pressed in quick succession now select the option you navigated to instead of the previously highlighted one
- `SendMessage` now refuses messages too large for cross-session delivery up front instead of silently dropping them
- Remote Control: `claude rc` now applies the same enterprise-gateway availability check as interactive startup
- [VSCode] Fixed focus jumping between open Claude tabs on its own when a window with several Claude panels is restored or reloaded

## 2.1.234

- Added the optional `CLAUDE_CODE_PROJECT_DIR_NAME` environment variable: hosts that give each session its own config directory can choose a short name for the per-project transcript directory
- Added the `selection:clear` keybinding action, so a key can be bound to clear an in-app text selection; also works in the agents view
- Added a GitLab merge request badge to the footer and statusline: repos with a GitLab remote and an authenticated glab CLI show MR !N with draft/pending/green states
- Claude Code now continues your session automatically when a claude.ai usage limit resets; turn it off in `/config` ("Continue automatically at usage limit")
- Claude is now told to use your account email only to identify you, and not to send it to unrelated services unless you ask
- Security: remote file reads, session restore, CLAUDE.md includes, workflow scripts and file uploads now reject Windows NT-namespace (`\??\`) paths, hardening the remaining pre-approval file accesses against the NTLM credential-leak vector
- Fixed auto mode in very long sessions repeatedly re-checking and denying sandboxed commands' network access after the conversation had been compacted
- Fixed session-scoped permission answers (including denies) being dropped when answering background subagent tool permission prompts
- Fixed a crash when an API response on the non-streaming fallback path (typically via third-party gateways) contained a thinking block missing its thinking field or a text block missing its text field
- Fixed markdown rendering becoming extremely slow for some messages containing unusual Unicode sequences
- Fixed `SendMessage` rejecting a recipient copied from `ListAgents` when the session name is at the 200-character cap or emoji-heavy
- Fixed repository detection mis-reading the host of git remotes with unusual userinfo, producing links and repo-specific behavior for the wrong host
- Fixed MCP diagnostics printing resolved secrets: scope-conflict warnings now show the configured `${VAR}` form, and connection-failure details show only the server origin
- Fixed `strictKnownMarketplaces` allowlists accepting SCP-style git marketplace sources whose host differs from the one git would actually connect to
- Fixed modal text such as the `/login` OAuth URL losing characters when copied in fullscreen
- Fixed a `---` horizontal rule in rendered markdown running into the line after it
- Fixed consecutive shell commands splitting into multiple "Ran 1 shell command" rows when todo/task updates were interleaved between them
- Fixed dialogs like `/permissions` opened while a `!` shell command was running being dismissed when the command finished
- Fixed a queued `!` shell command being sent to the model as plain text after pressing up-arrow to edit the queued input
- Fixed queued messages reappearing in the prompt history while still queued, Esc while selecting a queued message no longer interrupts the turn, and `!` mode no longer sticks after a mid-turn submit
- Fixed accepting the "Try the new fullscreen renderer?" prompt restarting the session without its permission mode (e.g. `--dangerously-skip-permissions`), tool allow/deny rules, model or effort flags
- Fixed `/tui` dropping launch `--allowed-tools`/`--disallowed-tools` rules when it restarts; it now declines to switch, with the reason, when the session has restrictions a restart can't carry over
- Fixed trust prompts omitting the repository-wide scope warning when the directory was first seen before the repository existed there
- Fixed a case where an IDE diff tab closing during a permission re-prompt could answer the new prompt with the previous input
- Fixed: files sent to the user during Remote Control sessions hosted by Claude Code Desktop or VS Code now upload, so they open on phone and web instead of showing an empty card
- Fixed: after `/login` while `CLAUDE_CODE_OAUTH_TOKEN` is set, the stale-token reminder no longer leaks into Claude's automatically resumed turn — it now appears only to you
- Fixed: permission previews now relay only to channel servers admitted by the inbound trust gate, and a server's explicit permission-capability opt-out is honored
- Fixed: credential masking on relayed permission previews can no longer hide commands, paths, or destinations from the approver; oversized private-key blocks now redact under full-strength redaction
- Fixed: provider API tokens that mask on permission previews now mask even when directly followed by shell delimiters
- Fixed Claude Desktop inter-session messages being silently dropped by the recipient session when cross-session messaging read as disabled, which left the sender's query "thinking" for many minutes
- Remote Control: signing this computer in to a different claude.ai account or organization now stops the running session within seconds and says why, instead of a misleading HTTP 404 hours later
- Remote Control sessions started from Claude Code Desktop or VS Code now keep phones and claude.ai/code updated on the session's permission mode (and claude.ai/code on the model) as they change
- Remote Control: effort picks made on a phone or on claude.ai/code now apply to terminal- and Desktop/VS Code-hosted sessions, and the session publishes its effort level to connected clients
- `SendMessage` and `ListAgents` now say when your account's session list was too long to check completely, instead of treating unseen sessions as absent
- Expired Anthropic profile credential now points you at `/login` when a claude.ai login would take precedence
- Improved the transcript: your own prompts now render markdown (highlighted code blocks, inline code, lists) the same way replies do
- Improved the "API returned an empty or malformed response" error to say what came back (content type, body kind, size, request ID) and why the original streaming request failed
- Improved auto-generated session titles to read as short, specific names (e.g. "Login button bug") rather than sentences restating your request (e.g. "Fix the login button on mobile")
- Reduced the context cost of loading the built-in `claude-api` skill from ~200k+ tokens to ~25k by loading reference docs on demand
- `/permissions` can now be opened while Claude is working — rule changes apply to the rest of the current turn
- `/add-dir <path>` can now be used while Claude is working; `/add-dir`, `/autocompact`, `/theme`, `/help`, `/config` and `/advisor` dialogs open mid-turn in the fullscreen TUI
- `/goal` now clears itself with a notice when a turn dies on an unrecoverable error (e.g. revoked auth, an exhausted credit balance, or a context overflow) instead of staying armed
- `/goal`: when background tasks keep a goal waiting for 30+ minutes, Claude now checks in on them instead of waiting indefinitely (set `CLAUDE_CODE_GOAL_CHECKIN_MINUTES=0` to opt out)
- `claude setup-token` now rejects unexpected extra arguments instead of silently ignoring them
- Changed Esc in fullscreen mode to no longer clear a mouse text selection: it interrupts or dismisses as usual and the selection stays highlighted
- Removed the redundant "Allowed by auto mode classifier" line that auto mode showed under every Agent tool call
- Removed the "Default teammate model" setting from `/config`; agent-team teammates now use the leader's model unless the spawn names one
- Dimmed the elapsed-time counter on the running tool header so it no longer competes with the bold counts
- Background task notifications delivered between turns are now sent to the model inside `<system-reminder>` tags, matching mid-turn delivery
- Mantle: skip the admin-pin availability probe at startup when a main-loop model is already picked
- Windows: startup no longer stalls on repeated rename retries when `~/.claude.json` is read-only

## 2.1.233

- Added GitLab merge request URL support to the `--worktree` flag and the `claude agents` view (where MRs display as `!N`)
- Added an opt-in `forward_user_identity` apps gateway setting on Anthropic upstreams that sends the signed-in user's identity as headers, so a proxy behind the gateway can attribute spend per user
- Added opt-in memory cgroup support for Bash tool commands on Linux (`CLAUDE_CODE_TOOL_MEMORY_LIMIT`) so a runaway build can't stall the session
- Added `CLAUDE_CODE_WEBFETCH_CACHE_TTL_MS` environment variable to configure the WebFetch session URL cache TTL (default unchanged: 15 minutes)
- Fixed cloud sessions occasionally being marked as lost when the environment shut down while Claude was waiting on a permission prompt
- Fixed MCP v2 connections endlessly reopening the subscriptions/listen stream against servers that terminate long-held streams on a fixed timeout (e.g. serverless hosts)
- Fixed Notification hooks not firing for permission prompts when running under Claude Desktop or VS Code
- Fixed idle sessions on Linux sometimes keeping one CPU core at 100% when sandboxing is enabled
- Fixed bundled skill aliases like `/checkup` and `/review` reporting "Unknown command" in `-p` mode or with plugins/MCP loaded when a user or project skill shadows the bundled skill
- Fixed skill/command argument substitution to prevent argument values from being re-expanded as template markers
- Fixed Windows paths spelled with the NT `\??\` device prefix bypassing UNC path validation, closing an NTLM credential-leak vector
- Improved `claude self-hosted-runner` session start time: the session branch is now created without rewriting the working tree, and two server round trips no longer block the agent's launch
- Improved apps gateway error forwarding: 400/413 errors from Vertex, Foundry, and Claude Platform on AWS upstreams now carry the upstream's own message; fixes a bug with auto-compact on apps gateway
- Improved `claude plugin validate` to check a bare `.claude/skills` directory, reporting SKILL.md files whose frontmatter fails to parse
- Improved screen reader mode: the `/effort` selector renders as a numbered list with a typed-number prompt, and hint and dialog text is no longer clipped
- Improved print mode diagnostics: a `[claude-code:unrecognized_model]` line is written to stderr when a request goes out for a model ID Claude Code doesn't recognize; map it with `modelOverrides` to silence
- Changed the GitHub app setup tip to no longer appear in repositories whose origin remote is on gitlab.com or bitbucket.org; the enterprise marketplace tip now covers non-GitHub internal git hosts
- Todo/task-tracking tools (TaskCreate/Get/Update/List, TodoWrite) are no longer available on Opus 4.8, Sonnet 5, Fable 5, Mythos 5, and newer models; set `CLAUDE_CODE_ENABLE_TODO_TOOLS=1` to bring them back
- Windows: fixed auto mode repeatedly stopping for manual approval on ordinary `cd <dir> && <command> > file` Bash commands (a 2.1.232 regression)
- Reverted the 2.1.232 Bash permission changes for Cygwin-style symlinks on Windows and for input redirections (`< file`); a narrower version will return in a later release

## 2.1.232

- Subagent forking is now on by default: a `subagent_type: "fork"` subagent inherits the full conversation and prompt cache, and non-teammate agent spawns in interactive sessions now run in the background by default
- Type `@` in the prompt to mention another Claude session by name; Claude then uses `SendMessage` to reach that session directly
- `SendMessage` now delivers to a bare name that exactly matches one live session, instead of asking to confirm with a ref first
- Interactive sessions on one machine now keep unique names: starting or renaming a session to a name another live session already uses gives it a `name-word-word` variant and tells you
- Added `/config` rows for "Dialog expiry" and "Messages from your other sessions" (cross-session inbound accept/hold/refuse)
- Added secret redaction for GitLab token families (`glrt-`, `gloas-`, `glptt-`, `glagent-`, `glimt-`, `glsoat-`, `glcbt-`, `glft-`, `glffct-`) and full redaction of routable `glpat-`/`gldt-` tokens; the `glab` CLI config store gets the same sandbox and credential-path protection as `gh`
- Added GitLab support to plugin marketplaces: bare `gitlab.com` repo URLs (including nested subgroups) now clone like `github.com` URLs, and clone auth-failure hints name your actual git host
- Settings: `additionalMarketplaces` and `allowedMarketplaces` are now accepted as friendlier aliases for `extraKnownMarketplaces` and `strictKnownMarketplaces`
- Enterprise policy: a url-typed `blockedMarketplaces` entry for a bare repo URL keeps blocking that URL when the CLI classifies it as a git clone
- Gateway: the `desktop:` overlay now accepts every released Desktop setting (was 11 hand-listed keys), validated at boot against Desktop's own schema; unknown or invalid keys fail boot
- Gateway: empty `managed.policies[].match.groups`/`admin.admin_groups` entries and malformed `email_domain` values (empty, or containing `@`, whitespace, or commas) now fail at boot instead of silently matching no one or granting admin access
- Fable 5 is offered as an advisor in `/advisor` again for organizations with Fable access, with usage-credits consent set up through `/model fable`
- Fixed a PowerShell permission bypass where variable-writing parameters could silently overwrite `$PSDefaultParameterValues` and redirect later commands' file access
- Fixed a Windows permission bypass where Git Bash followed Cygwin-style symlinks that path validation saw as regular files; writes through them now require permission approval
- Fixed nested git repositories inheriting trust from a parent directory; each repository now requires its own trust confirmation
- Fixed MCP connections hanging for the full 30-second connect timeout when a server fails to answer or sends a malformed reply to the protocol-version probe
- Fixed Remote Control sessions hosted by a bridge inside a cloud session inheriting that session's transcript or credentials
- Fixed Remote Control sessions started from Claude Desktop or an IDE appearing as a new claude.ai session each time the local session was resumed; they now reattach to the existing one
- Fixed Remote Control sessions appearing unreachable to newly attached clients while idle
- Fixed Remote Control bridge sessions not restoring conversation history when the session worker restarts
- Remote Control: resuming a conversation whose session was deleted from claude.ai or the app now starts a replacement instead of failing with a message about your login (regressed in v2.1.227)
- Fixed Cloud gateway `/login` exiting silently or leaving an unresponsive terminal after "Press Enter to continue" when managed settings failed to load; the reason is now shown
- Fixed voice mode on native builds getting stuck on "listening…" when the voice service rejected the connection; the rejection is now shown immediately
- Fixed mTLS client certificate rotation requiring a restart; Claude Code now reloads the rotated cert and key automatically on connection errors
- Fixed malformed AWS or Vertex region values being used to build request URLs; they now fall back to the default region
- Fixed stream idle timeout errors failing the request instead of recovering on Bedrock, Vertex, and gateway deployments
- Fixed content-sized overlays containing truncated text rendering one column too wide, and start-truncated text collapsing to an ellipsis
- Fixed a stray garbled character where a long shell-command or agent-description preview was cut off mid-emoji
- Fixed a startup race that could silently unregister a plugin marketplace due to concurrent writes to `known_marketplaces.json`
- Fixed `/update` and `/tui` refusing to restart while work that survives the relaunch was running
- Fixed usage-limit guidance suggesting unavailable slash commands in SDK and remote sessions
- Fixed the consent message for interactive `--advisor fable` launches, which told you to run `/model fable` in an interactive session that had just exited
- Improved fullscreen streaming: long sessions stay responsive because the whole conversation is no longer re-normalized on every update
- Improved the managed settings approval dialog: shows endpoint URLs, uses clearer wording for telemetry-only changes, skips routine OpenTelemetry options, and requires approval for server-managed sandbox binary overrides (`sandbox.bwrapPath`, `sandbox.socatPath`, `sandbox.ripgrep`)
- `/feedback` and `/bug` now open immediately when invoked while Claude is responding, instead of waiting for the turn to finish
- `/plugin install plugin@marketplace` now refreshes the marketplace first, so newly published plugins install without a manual marketplace update
- `/code-review` at high, xhigh, and max effort now runs in a background agent like the other levels
- Pasted and clipboard images are read without blocking the event loop
- Remote Control now keeps reconnecting for about 30 minutes after a network blip and no longer drops after a few blips spread across an hour
- Remote Control: resuming a conversation no longer silently takes Remote Control away from another Claude Code on the same machine that still has it; run `/remote-control` there to move it
- Updated agent panel: completed subagents hide immediately with a `/tasks` footer hint, and the "↓ N more" overflow indicator moved left for visibility
- Remote Control: the terminal now says whether a session was taken over by another device, ended from another app, or deleted, and stops suggesting a reconnect that would undo it
- Bash input redirections (`< file`) are now permission-checked like their argument spellings on all platforms
- Shortened the message shown when resuming a completed background agent
- Cowork sessions no longer inline external @-imports from user-scope memory files
- Hardened the auto-generated cross-session messaging socket directory on shared `/tmp`: a pre-planted symlink or another user's directory is now refused instead of used
- Hardened the Linux filesystem sandbox against a protected-path bypass
- Changed `sandbox.ripgrep` to be honored only from user, managed, and `--settings` settings; project settings can no longer override the sandbox's ripgrep binary
- Removed the startup tip suggesting you create custom subagents, and the matching nudge in the `/powerup` tour

## 2.1.231

- Fixed MCP OAuth sign-in failing with a redirect URI mismatch for servers that use a pre-registered OAuth client, such as Slack

## 2.1.229

- Documented `claude remote-control --continue` for resuming the most recent Remote Control session
- Added server-supplied Claude Code hook support for self-hosted runner sessions, matching managed-environment behavior
- Added SSE keepalive pings to gateway streaming responses during long thinking pauses, preventing idle-timeout disconnects on Vertex and Bedrock upstreams
- Added plugin marketplace `command` sources: a local command (e.g. an IDE) prints the plugin directory, which is re-resolved each session and applied without a restart; `mode: "link"` uses it in place
- `ListAgents` now marks disconnected Remote Control sessions as `offline` and labels your cloud sessions as `cloud`
- Fixed long responses partly disappearing while streaming and being printed twice in the terminal
- Fixed a crash to the error screen (including on `--resume` of the affected session) when a tool call had a non-string `glob`, `file_path`, or `command` value
- Fixed a RangeError crash when a progress bar or markdown table rendered in a very narrow terminal window (could also crash `claude --continue`/`--resume` at startup)
- Fixed a crash on Windows when a tool call or message referenced a file by an extended-length (`\\?\`) or UNC path
- Fixed auto mode failing on every tool call for users who disable the attribution header via `CLAUDE_CODE_ATTRIBUTION_HEADER` (direct Anthropic API connections)
- Fixed `/model` rejecting Sonnet/Opus 1M for claude.ai subscribers using a custom `ANTHROPIC_BASE_URL` gateway
- Fixed MCP OAuth with strict authorization servers by using `127.0.0.1` instead of `localhost` in the redirect URI
- Fixed Remote Control clients showing a stuck working spinner after a slash command typed in the laptop terminal
- Fixed the Claude Code Review workflow generated by `/install-github-app` completing without posting its review on the pull request
- Fixed multi-second UI stalls after editing a file with thousands of IDE diagnostics while the IDE extension is connected
- Fixed one-shot `claude plugin` commands leaving a stray liveness file that could prevent cleanup of outdated plugin versions
- Fixed dynamic workflows inside CPU-limited containers using the host machine's core count instead of the container's CPU limit
- Fixed a file-watcher handle leak after atomic file replacements, and an uncaught error on Windows when the scheduled-tasks watcher failed on a network or virtual filesystem
- Fixed SDK and `--input-format stream-json` sessions getting a 400 API error when a whitespace-only message was submitted
- Fixed conversations whose messages alone exceed the API's 32 MB request limit retrying compaction when no images or documents can be stripped; they now fail once with a clear message
- Fixed OpenTelemetry export from Claude Desktop sessions being rejected by the Desktop-managed gateway when that gateway is also the telemetry endpoint
- Fixed self-hosted runner and other remote sessions exiting at startup when `managed-mcp.json` is deployed and the server delivers MCP servers; those servers are now skipped with a warning
- Fixed self-hosted runner repository preparation hanging on a Git Credential Manager prompt; git now fails fast when credentials are missing
- Improved workflow fan-outs to stagger same-prefix sibling agents so subsequent agents read the cached prompt prefix instead of re-paying it (`CLAUDE_CODE_WORKFLOW_PREFIX_STAGGER_MS=0` disables)
- Improved "prompt is too long" errors to explain why automatic compaction could not recover instead of only suggesting `/compact`
- Improved sandbox: IPv6 literals in network domain lists are now bracketed (`[::1]:443`), and ambiguous spellings are enforced fail-closed and flagged by `/doctor`
- Updated `/login` to repeat the `CLAUDE_CODE_OAUTH_TOKEN` override warning after a successful login
- Changed `/commit-push-pr` so git/gh commands with dangerous flags (`--force`, `--amend`, `--no-verify`, etc.) are no longer auto-approved
- Changed self-hosted runner Windows startup to require an explicit `--base-dir`; there is no default checkout directory on Windows
- [VSCode] "Report a problem" and `/bug` now open the built-in feedback dialog instead of a retired survey link
- [VSCode] Made the `/btw` side-question panel resizable by dragging its boundary, in both side-docked and stacked layouts
- [VSCode] Added session groups in the sidebar — right-click to create, rename, or delete; Cmd/Ctrl- or Shift-click to move several sessions at once

## 2.1.228

- Fixed interactive sessions that could stop redrawing entirely, while the process kept running, after a rare internal layout error
- Fixed `git` / Git Bash not being found on Windows when Claude Code is launched from a parent folder of the git installation
- Fixed `/tui` reverting the session to an earlier model when `/model` had been changed since the last response
- Fixed cross-session messaging sometimes starting without an inbox in the first session after install or upgrade
- Fixed Remote Control `/resume` while connected leaking the resumed conversation's title or history into the connected session
- Fixed `claude self-hosted-runner` sessions failing on every fresh runner when the `checkout` hook fails for a repository the session doesn't push to; that repository is now skipped with a warning
- Fixed self-hosted runners ending sessions in the gap between a background task finishing and the follow-up turn starting
- Fixed session cleanup deleting contents inside a project's memory folder
- Fixed background plugin-cache cleanup deleting a plugin's cache when its only version is a symlinked development checkout
- Fixed a settings-merge issue where a marketplace entry redefined in a higher-precedence settings tier could inherit another tier's custom headers; marketplace entries now merge as whole entries
- Fixed the deferred-tools reminder occasionally being sent to the model twice after a skill invocation
- Hardened skills synced from claude.ai: they no longer shadow local commands or MCP prompts, their descriptions are sanitized and labeled, and on your machine their bodies don't run `!` commands or expand `@` files
- Improved cross-session messages: the sender and body now display inline instead of a collapsed line, and messages to Remote Control sessions on other machines show your Remote Control session name as the sender
- Improved Vertex AI credential handling: expired or missing Google Cloud credentials now fail within seconds instead of retrying for minutes
- Improved compaction progress: the retry countdown and stall hint now appear during compaction instead of only a progress bar
- Updated terminal title busy-spinner glyphs to reduce tab-bar jitter on some terminals
- Changed the Write tool so newer models can overwrite an existing file they haven't read this session, matching the Edit tool's rules; older models still require the read first
- Removed the outdated note about auto mode sessions costing slightly more from the first-use notice for Pro, Max, and Team plans

## 2.1.227

- Fixed feature flags being evaluated without the user's subscription tier when a session started with an expired login token, which could wrongly prompt Max plan users to enable usage credits for Fable
- Fixed every Bash command failing under `claude-code-action` with `allowed_non_write_users` on GitHub-hosted runners
- Fixed `/tui` bringing back a conversation that had been rewound to before its first message
- Improved slash-command menu: blue now marks only the selected row, matched characters are bolded instead of recolored, and emoji or accented names keep their glyphs
- Improved performance: fewer event-loop stalls on file-not-found suggestions and at-mention size checks

## 2.1.226

- Bug fixes and reliability improvements

## 2.1.225

- Added gateway spend-limit support to Claude Code's usage warning; the limit-reached message now names the cap, its reset time, and the operator's message (requires the gateway on 2.1.225)
- Added a workspace trust prompt to `claude agents` for untrusted directories, matching the behavior of `claude`
- Fixed a transient 401 replacing a long-lived `CLAUDE_CODE_OAUTH_TOKEN` with a stored login's short-lived token, breaking headless sessions until restart
- Fixed MCP OAuth servers on macOS intermittently failing with a burst of 401 errors, as if never authenticated, after a keychain read timed out
- Fixed auto mode counting a safety-filter refusal of its own permission check toward the consecutive-block limit; the action is still denied, but the model is now told to move on rather than retry
- Fixed cross-session messages staying parked without a notice or expiry in headless sessions and during startup
- Fixed conversation history breaking on Remote Control session resume after very large conversations were compacted
- Fixed hovering over a session in another project in the agents list changing the directory the next agent starts in
- Fixed `claude self-hosted-runner` registering and then failing every session when `--base-dir` cannot be created or written; it now exits at startup with a clear error
- Fixed Claude Code on the web sessions being misreported as stuck, re-sending a growing event backlog on every reconnect
- Improved Remote Control: photos attached from the Claude app are now shown to Claude directly instead of being read from disk with a separate tool call
- [VSCode] Fixed Focus view folding away the latest to-do list, a pending question's context, and settled answers; thinking-only folds show "Thought for Ns" and re-collapse when their turn completes
- SendMessage can now start a conversation with your Remote Control sessions on other machines by name (`ListAgents` shows them as `name [ref]`), instead of only replying after they message you first
- SendMessage: a Remote Control recipient you already confirmed is never swapped for a same-named session on this machine when its own list couldn't be checked

## 2.1.224

- Added self-hosted environments: `claude self-hosted-runner` turns your own machines or containers into a place Claude Code web, mobile, and desktop sessions can run, on Team and Enterprise plans
- Added `archive` plugin source: install plugins from a zip over HTTPS without git or npm, with optional SHA-256 pinning
- Added a cancel-and-confirm step when removing an unavailable paste changes a command's text
- Added `ANTHROPIC_BEDROCK_REGION_PREFIX` env var for Bedrock to prefer a specific cross-region inference profile over the `AWS_REGION`-derived one
- Added `crossSessionInbound` and `dialogExpiry` settings: cross-session messages sent to a session running with bypassed permissions are held for your approval, and messages to other sessions auto-deliver
- Added sandbox credential-masking options: `extract` and `onExtractNoMatch` for structured env values, `decode: "jwt"` with `maskClaims` for JWT-aware masking, and `awsPairs`/`sigv4` for AWS SigV4 re-signing; these need `network.tlsTerminate` and are honored only from user, managed, or `--settings` settings
- Added cross-session `SendMessage`: Claude Code sessions can now message each other, on any of your machines, with `ListAgents` to discover them (macOS and Linux)
- Fixed long (>200 char) project paths resolving to another project's session directory under a shared sanitized prefix; session list, rename, fork, delete and `/resume` no longer cross projects
- Fixed `SendMessage` reporting "Message sent" when the write to a teammate's inbox had actually failed; failed deliveries are now reported as errors
- Fixed sandbox filesystem deny entries written with a trailing slash (e.g. `denyRead: "~/.aws/"`) being silently bypassable on Linux and macOS
- Fixed sandbox violation details never appearing in Bash tool results; Claude now sees which file or network access was denied and why
- Fixed MCP tools that connect mid-turn being deferred for tool search without their names announced to the model
- Fixed plugin install records being silently corrupted when the same plugin is installed in multiple projects
- Fixed recalled or restored paste content occasionally attaching wrong data or silently losing text when the paste had aged out or placeholder numbers collided
- Fixed copy-on-select on Wayland sometimes not reaching the clipboard; the two selection writes no longer race
- Fixed the feedback survey's transcript share silently failing on long sessions; a failed share now shows an error instead of a success message
- Fixed Remote Control auto-start intermittently failing with "Remote credentials fetch failed" on a cold start with a stale login token
- Fixed Remote Control and SDK clients showing a blank "(no content)" message after `/clear` and other output-less commands
- Fixed a Remote Control session recreated after its server session expired uploading prior local conversation history into the new session
- Improved fullscreen mode to keep the full pre-compaction history in scrollback across repeated compactions, instead of only the most recent interval
- Improved Remote Control: attached web and mobile clients now see compaction progress and the post-compaction boundary instead of a silent pause; `/clear` resets now propagate to attached clients
- Improved Remote Control: connection failures now show a persistent failure indicator with details and a reconnect shortcut, instead of only an 8-second toast
- Removed the 200-subagent-per-session spawn cap; long-running sessions no longer refuse new agents (concurrency and depth limits still apply)
- Changed managed settings: the approval prompt no longer re-appears after re-login or org switching when the organization's settings are unchanged
- Changed the feedback-survey transcript share: with your consent it now also uploads the last request's model settings — the system prompt (which includes your `CLAUDE.md` instructions), tool definitions, and model parameters. Secrets are redacted as before, and these fields are dropped first if the share is too large
- Changed the Bash tool description to always note that command output is displayed to the model, not reliably to the user
- Changed recalled paste placeholder numbers to renumber when accepted into the input
- Changed Remote Control to archive the stale server session instead of leaving a dead one listed when a fresh session is minted after compaction or `/resume`
- [VSCode] Fixed the extension showing Remote Control as connected after the connection failed
- Fixed a session resume silently reconnecting Remote Control after the user turned it off (`--resume`, SDK hosts, and the VS Code extension)
- [VSCode] Fixed sessions not honoring `remoteControlAtStartup` when explicitly enabled

## 2.1.223

- Added owner wildcard entries (`"owner/*"`) to the `strictKnownMarketplaces` and `blockedMarketplaces` managed settings for allowing or blocking all marketplace repos under a GitHub org
- Added a warning when workflow agents, forked skills, slash commands, or resumed background agents' requested subagent model is restricted and the parent model runs instead
- Added a `/teleport` hint in cloud sessions showing how to continue locally with `claude --teleport <session id>`
- Fixed a Bash permission bypass where a crafted command could hide parts of itself from permission checks
- Fixed permission prompts so commands padded with tabs or invisible Unicode can no longer hide part of the command from the approval dialog
- Fixed workflow scripts being able to use dynamic `import()` to run code outside the workflow sandbox
- Fixed a permission gap where an agent definition's `bypassPermissions` mode ignored the org bypass-permissions disable policy
- Fixed resuming a session after a mid-session `/cd` coming back empty
- Fixed gateway model discovery hiding Claude models registered under provider-prefixed IDs such as `vertex_ai/claude-*` or `bedrock/anthropic.claude-*`
- Fixed `modelOverrides` keys that aren't Anthropic model IDs being treated as the session's canonical model ID; unknown keys are now ignored as documented
- Fixed managed settings: server-delivered settings no longer disable the env block of a machine-local `managed-settings.json` or MDM profile; admin env now merges per key
- Fixed sandboxed commands failing to start on Linux when `sandbox.filesystem.denyWrite` covers the working directory
- Fixed forked background agents getting stuck "already resuming" for the rest of the session when rebuilding the fork's parent prompt failed during resume
- Fixed a resumed session failing every turn, or leaving the interactive app on an unresponsive error screen, when its history held a malformed diagnostics attachment
- Fixed a rare hang when parsing unusual `git push` output
- Changed `CLAUDE_CODE_DISABLE_1M_CONTEXT` to hold every Claude model with a native 1M window to 200K via auto-compaction, not just a fixed list; a startup warning now appears when auto-compaction isn't holding the session to 200K
- Changed auto-compact to keep sessions on unrecognized model IDs within the assumed context window instead of letting them grow past it; set `CLAUDE_CODE_DISABLE_UNKNOWN_MODEL_WINDOW_ENFORCEMENT=1` to restore the previous behavior
- Changed `/review` to be an alias of `/code-review`, which reviews the current diff or a PR (`/code-review <level> <pr#>`); use `/code-review ultra` for a deep cloud review
- Changed `/code-review` with no effort level to reuse the level you typed last; type a level like `/code-review high` to change it

## 2.1.222

- Fixed worktree-isolated sessions and their subagents being able to run destructive git commands against the main checkout; isolation now applies to file edits and Bash in every session type
- Fixed PreToolUse auto-allow hooks bypassing tool restrictions in background agent tasks (summaries, compaction, renames)
- Fixed `/usage-credits` on Team and Enterprise showing "you've already sent a usage credit request" for members whose earlier request was dismissed, blocking them from sending a new one
- Fixed the startup connectivity check hanging and then failing behind an HTTPS proxy; it now uses the same proxy-aware transport as API requests and times out with a clear message
- Fixed "Connection closed mid-response" errors being reported on responses that had actually completed
- Fixed `/usage` overattributing usage to MCP servers: a server's share now reflects only the requests that actually consumed its tool results, instead of every turn after any call to it
- Fixed sessions not linking to pull requests created after the branch was pushed, including through the GitHub REST API
- Fixed org-restricted `model: opus`-style subagent and teammate family aliases dropping to the parent model instead of stepping down to the newest org-allowed model in the family
- Fixed stream idle timeout firing on custom `ANTHROPIC_BASE_URL` gateways despite server keep-alive pings arriving on the wire
- Fixed claude.ai connectors being falsely marked as needing authorization when the session token is invalid — they now show a `/login` hint instead
- Fixed tool errors not being displayed for tools no longer available locally, for example after an MCP server is removed
- Fixed `SendMessage` rejecting a long summary — it now truncates instead, so sends no longer fail on a character limit
- Fixed the spinner's effort label in a subagent's transcript view showing the session's effort level instead of the subagent's own `effort:` setting
- Fixed rare crashes when a file watcher hit a filesystem error or during file-watcher teardown
- Fixed screen readers re-reading the whole input line on every backspace in `--ax-screen-reader` mode — end-of-line deletions now echo just the deleted characters
- Fixed host model-selection keys not taking precedence over a stale on-disk `managed-settings.json` when `CLAUDE_CODE_PROVIDER_MANAGED_BY_HOST` is set
- Improved auto mode safety: messages sent to other agent sessions via `SendMessage` are now evaluated by the permission classifier before dispatch
- Improved the refusal when Claude tries to invoke a skill with `disable-model-invocation`: Claude is now told to ask you to run the skill instead of replicating its workflow
- Improved the `/diff` view, the Remote Control workspace diff, and file-edit diffs in Claude Code on the web sessions to use raw git blob content, ignoring workspace-configured diff drivers and textconv
- Changed Remote Control auto-start so repo-local settings (`.claude/settings.json` or `.claude/settings.local.json`) can no longer turn it on (they can still turn it off); enable it at user scope via `/config`
- Removed ultraplan feature

## 2.1.221

- [VSCode] Added Focus view: a chat-menu toggle that hides tool activity behind an expandable per-turn summary with a live running-tool indicator, toggled with `Ctrl+Alt+F` or the "Claude Code: Toggle Focus view" command
- Added `mode: "mask"` for sandbox credential files on Linux and WSL — sandboxed commands read a sentinel copy (the whole file, or just the spans captured by an `extract` regex) while the sandbox proxy substitutes the real value on egress; on macOS file masking falls back to `deny`
- Added warnings to `claude plugin validate` when a marketplace or plugin name would be rejected by Claude Desktop's managed marketplace sync
- Added a `prompt-audit` subcommand to the `claude-api` skill for auditing prompts and tool descriptions for patterns written for older models
- Fixed a Bash tool permission-check bypass where zsh could execute hidden commands in `[[ ]]` regex conditionals; affected commands now prompt for permission
- Fixed PowerShell permission checks mishandling paths containing quote characters on Windows; such paths now prompt for approval
- Fixed the thinking toggle having no effect for the rest of a session that started with thinking off; disabling an MCP server mid-connect no longer silently reverts
- Fixed MCP servers from `--mcp-config` not being connected before the first turn in print mode (`-p`), which made the model emit tool calls as literal text
- Fixed @-mentioned files being silently dropped when pressing Esc to retract a prompt and resubmitting it
- Fixed a crash when preparing API requests for SDK MCP tools named after built-in object properties such as `constructor`
- Fixed WebSearch failing with a 400 error at effort `xhigh`/`max` when thinking is disabled
- Fixed sandboxed large uploads failing with TLS errors through the sandbox proxy
- Fixed Team and Enterprise spend-limit message incorrectly blaming the org's monthly limit instead of your individual spend limit
- Fixed Bedrock authentication with AWS SSO named profiles failing in desktop-managed sessions on Windows machines that set a stray `HOME` environment variable
- Fixed `CLAUDE_CODE_RESUME_INTERRUPTED_TURN=0` not disabling interrupted-turn auto-resume; falsy values are now honored
- Fixed a rare wake-from-sleep race where two Claude Code processes could both refresh the same MCP connector or WIF OAuth token at once, forcing re-authentication
- Fixed renaming a session from Claude Code Desktop or claude.ai not updating the CLI's session name; session names from every rename surface are now sanitized
- Fixed plugin- and org-delivered skills named after terminal-only built-ins (e.g. `/help`, `/feedback`) being un-invocable in non-interactive sessions
- Fixed the "Plugins changed" notification lingering after plugins were reloaded instead of clearing
- Fixed Vim mode: the yank register now survives dialogs, history search, and the transcript view instead of being silently emptied
- Fixed Vim mode: undoing back to an empty prompt now arms the "press ← again" confirm before returning to the agent view
- Improved tool search on Google Vertex AI: re-enabled for Claude 4.5-generation and newer models
- Improved auto mode: permission checks for parallel tool calls are now cache-efficient, and switching modes while a check is pending reliably prompts instead of applying the stale result
- Reduced prompt-cache costs for auto-mode permission checks by reusing the cached conversation prefix across decisions
- Improved Stats panel to count cache tokens in its token totals, with a breakdown by input, output, cache read, and cache write
- Improved `/ultrareview` error messages when a repo shares no history with its base: a checkout with no branches is now refused up front with advice to create one, and refusal hints no longer suggest `git fetch --unshallow` on clones that are already complete
- Improved Windows startup: process creation times are now read via a native kernel32 call instead of spawning PowerShell, so endpoint security tools that gate `powershell.exe` no longer prompt
- Changed background sessions to commit and push to preserve work, open a draft PR only when the task calls for one, follow your CLAUDE.md git instructions, and always end by reporting where the work lives
- Changed `/plugin install` to refresh a stale marketplace catalog and retry before reporting a plugin not found
- Changed plugins installed from `/plugin` to activate immediately when safe, instead of always requiring `/reload-plugins`
- Changed plugins to accept `"."` as a `skills` path, and the root-level `SKILL.md` validation error now suggests using the plugin root
- Changed `/status` to show the session kind: `interactive`, or a background job that is `attached` or `unattended`
- Changed emoji autocomplete to accept common alternate shortcodes like `:thumbsup:`, `:thumbsdown:`, and `:love:`
- Changed sessions forked with `/fork` to create a new worktree of their own instead of working in the original session's checkout
- Changed Claude in Chrome to close the browser tabs it opens once it no longer needs them
- Changed fast mode to report on the stream when usage credits run out mid-session, instead of failing silently
- Changed Monitor: a watch that exits without producing any output now says so instead of reporting "stream ended"
- Changed the Gateway `model` field validation: non-string values are rejected with a 400 instead of being forwarded
- Removed the repeated "Permission mode changed while the auto-mode classifier call was queued" notice from approval prompts

## 2.1.220

- Bug fixes and reliability improvements

## 2.1.219

- Added Claude Opus 5 (`claude-opus-5`), now the default Opus model — 1M context, fast mode at $10/$50 per Mtok
- Added `sandbox.network.strictAllowlist` setting to deny non-allowlisted hosts for sandboxed commands without prompting
- Added `DirectoryAdded` hook that fires after `/add-dir` or the SDK `register_repo_root` control request registers a new working directory mid-session
- Added `mcp_server_errors` to the headless stream-json init event, listing `--mcp-config` entries skipped by config validation; terminal runs print a startup warning
- Added the `workflowSizeGuideline` settings key so the advisory Dynamic workflow size guideline can be set from any settings file; the `/config` row is hidden while one does
- Added nested subagent forwarding in stream-json: subagents spawned at depth-2+ now appear when `--forward-subagent-text` is set, keyed by their spawning Agent `tool_use` id
- Fixed `claude -p` text output dropping the answer already produced when a turn dies on a mid-stream API error
- Added HTTP status and error text to `claude mcp list` and `/mcp` when a server fails to connect, and a warning for MCP config values with hidden leading or trailing whitespace
- Fixed the Fable model row showing "Requires usage credits" for plans that include it, when a stale cache had baked the label in
- Fixed the `/model` picker showing the merged Opus row as plain "Opus" instead of "Opus (1M context)"
- Fixed copy-on-select inside GNU screen printing base64 into the terminal instead of copying the selection
- Fixed Remote Control clients keeping a stale fast-mode status after a model switch, reconnect, or failed org check
- Fixed `CLAUDE_CODE_GIT_BASH_PATH` on Windows exiting or being used as bash when the path isn't a bash/sh binary; it's now ignored with a warning
- Fixed Vim mode: pressing ← on an empty prompt now returns to the agent view from NORMAL mode, not just INSERT
- Fixed screen-reader mode rewriting the entire input line on every keystroke instead of echoing only the typed character
- Improved the "Remote Control is only available via api.anthropic.com" error to name the specific setting that caused it
- Improved `claude --teleport` to show which repo your current checkout points at when it doesn't match the session's repo
- Changed dynamic workflows to default to a medium size guideline (aim for fewer than 15 agents); pick another size or unrestricted with Dynamic workflow size in `/config`
- Changed managed MCP allowlist/denylist `${VAR}` entries to resolve from the startup environment and managed-settings env instead of settings-file env
- Changed the `/model` picker to highlight only the newest model's name, so the highlight marks the new release rather than an arbitrary subset of the list
- Added the current default workflow size to the running-workflow status line, with a pointer to `/config` for changing it
- Removed Opus 4.7 from fast mode; `/fast` now applies to Opus 5 and Opus 4.8
- Updated the claude-api skill to default to Claude Opus 5, with a migration path from Opus 4.8
- Subagents can now spawn nested subagents up to depth 3 by default (was 1); set CLAUDE_CODE_MAX_SUBAGENT_SPAWN_DEPTH=1 to disable nesting

## 2.1.218

- Changed `/code-review` to run as a background subagent, so review work no longer fills your conversation and keeps stacked slash commands as its review target
- Added screen-reader announcements of deleted text for word and line deletions (`Option+Delete`, `Ctrl+W`, `Cmd+Backspace`, `Ctrl+U`, `Ctrl+K`) in `--ax-screen-reader` mode
- Fixed Windows paths with `\u`-prefixed segments (like `C:\Users\unicorn`) being corrupted into CJK characters in tool inputs, which made those files inaccessible
- Fixed the left arrow key discarding the conversation with no undo: presses right after editing now ask to confirm, and Esc in the agent view returns to the conversation it backgrounded
- Fixed multi-line paste collapsing into one line with `j` in place of newlines in terminals that encode pasted newlines as Ctrl+J
- Fixed `/context` reporting stale pre-compact token usage after compacting from the message picker
- Fixed `/ultrareview` failing on descriptive arguments like "review my auth changes" — they now run a review of your current branch with the text applied as a note to the findings
- Fixed `/code-review ultra` silently running a local review in non-interactive sessions — it now launches the cloud review
- Fixed gateway spend metering to price Bedrock application-inference-profile ARNs and other config-mapped upstream model IDs at the configured model's rates
- Fixed mojibake when a long IDE selection was truncated mid-emoji, and a case where a tool executor error could be silently dropped
- Fixed an engine teardown race that could start and abandon a phantom turn, and made input pushed after close consistently rejected
- Fixed spurious "[Request interrupted by user]" messages after interrupted tool calls, and an unpaired `tool_use` block left in the transcript when a tool aborted mid-response
- Fixed VoiceOver reading "new line" instead of echoing the typed space at the end of the input in `--ax-screen-reader` mode
- Fixed plugin and settings panels not moving the terminal cursor to the focused row, so screen readers and magnifiers can follow arrow-key navigation
- Fixed crashes (maximum call stack exceeded) when a deeply nested watched directory tree was deleted or moved, and when rendering deeply nested UI trees
- Fixed pull request events occasionally being lost when a session exited immediately after creating or linking a PR
- Fixed the Bedrock setup wizard failing profile verification for assume-role profiles in partitioned AWS regions and on proxy-only networks
- Fixed rare negative or incorrect turn duration measurements after a system clock adjustment by timing turns with a monotonic clock
- Fixed the "N MCP servers need authentication" startup notice over-counting claude.ai connectors that aren't connected in claude.ai
- Fixed prompt history entries being dropped or duplicated when history writes raced or failed
- Fixed a retry loop that re-sent identical doomed requests after a context-overflow error with a large thinking budget; `Ctrl+B` backgrounding now applies the same background-shell caps as other paths
- Fixed agent frontmatter hooks running from untrusted folders: hooks now require the agent file's own folder to have accepted workspace trust
- Fixed fork-session lineage being lost after compaction in headless and SDK sessions
- Fixed a resumed session failing every turn, or crashing on resume, when its history held a malformed delta attachment
- Improved `/ultrareview` error feedback so Claude can correct an invalid argument instead of retrying it unchanged
- Improved auto mode: the dangerous-rm, background-`&`, and suspicious-Windows-path checks no longer open permission dialogs; the auto-mode classifier adjudicates them instead
- Improved sandbox command restrictions for IDE interactions
- Improved trust dialogs to name the repository root the grant covers
- Changed `/deep-research` to start only when invoked manually; Claude no longer launches it on its own
- Changed plan mode with auto to no longer prompt for Bash commands the static analyzer can't prove read-only; the auto-mode classifier judges them instead
- Added an announcement when fast mode changes as a result of switching models via `/config model=<x>` or Remote Control
- Changed server-managed settings so benign feature and cost toggles no longer trigger the settings-approval prompt
- Changed agent markdown files to reject agent names containing `:`, which is reserved for plugin namespacing
- Changed skills with `context: fork` to run in the background by default; opt out per skill with `background: false`
- Added `yes`/`no`/`on`/`off`/`1`/`0` (case-insensitive) as accepted values for skill and plugin frontmatter booleans, alongside `true`/`false`
- Fixed remote sessions continuing to send heartbeats after their worker was replaced, which left long-lived desktop and IDE processes retrying a rejected request every few seconds forever

## 2.1.217

- Added emoji shortcode autocomplete in the prompt input: type `:heart:` to insert ❤️, or `:hea` for suggestions — disable with the `emojiCompletionEnabled` setting
- Added warnings when transcript writes are failing (e.g. disk full) or when session saving is off due to an inherited environment variable, instead of losing transcripts silently
- Fixed a memory leak where truncated MCP tool outputs kept the full untruncated result in memory for the rest of the session
- Fixed Windows auto-update failures that could leave `claude.exe` missing; failed updates now restore the preserved executable automatically
- Fixed background session isolation not canonicalizing symlinked working directories, which could let sessions escape their workspace folder
- Fixed auto-compact never triggering for Claude Opus 4.8 on Bedrock and `/compact` failing once over the limit
- Fixed corporate mTLS, TLS-verify, OAuth scope, and proxy settings being ignored in Claude Desktop sessions
- Fixed screen reader mode's startup announcement being cut off by the first prompt render, and the thinking status row re-rendering every few seconds to update elapsed time and token counts
- Fixed managed settings that set `OTEL_EXPORTER_OTLP_ENDPOINT` not governing all signals — lower-scope signal-specific overrides no longer redirect telemetry away from the managed endpoint
- Fixed `--resume`/`--continue` and `/resume` failing with a TypeError when a transcript has a malformed attachment entry
- Fixed Remote Control sessions not showing a pending permission prompt or dialog to viewers that connected after it appeared
- Fixed background shells sometimes becoming impossible to stop after a session is sent to the background (`/background` or `←`) or when the session exits on a heavily loaded machine, most visible on Windows
- Fixed a `CLAUDE.md` or `SKILL.md` paths frontmatter value with many brace groups OOM-killing or stalling the CLI at startup — brace expansion is now budget-bounded
- Fixed the transcript preview sitting flush against the input area when attaching to a starting background session; it now leaves the same one-line gap as the live layout, so the transcript no longer shifts when the session takes over
- Improved footer PR badge links to be clickable hyperlinks even when terminal support can't be detected (e.g. over ssh/tmux); set `FORCE_HYPERLINK=0` to opt out
- Changed the login-expiry warning to appear 3 days before expiry instead of 5
- Capped the frontend-design plugin suggestion tip at 3 lifetime impressions instead of repeating indefinitely
- Added a cap on concurrently-running subagents (default 20, override with `CLAUDE_CODE_MAX_CONCURRENT_SUBAGENTS`) so one message can't fan out unbounded background agents
- Changed subagents to no longer spawn nested subagents by default; set `CLAUDE_CODE_MAX_SUBAGENT_SPAWN_DEPTH` to allow deeper nesting
- Fixed `--max-budget-usd` not stopping background subagents: once the cap is reached, new spawns are denied and running background agents are halted

## 2.1.216

- Added `sandbox.filesystem.disabled` setting to skip filesystem isolation while keeping network egress control
- Fixed a slowdown in long sessions where message normalization cost grew quadratically with the number of turns, causing multi-second stalls and slow resumes
- Fixed auto mode denying commands with "HTTP 401" classifier errors after the OAuth token expired or rotated mid-session
- Fixed AskUserQuestion telling Claude to continue even when your answer asked it to wait or explain first — free-text answers now get neutral wording
- Fixed Claude Code on the web re-asking the same question and dropping your answer after the session sat idle for a few minutes
- Fixed @-mentions silently attaching nothing after file-modifying hooks, vim dot-repeat of `c`-operators and paste, statusline running twice on resume, and resume-picker hangs on failure
- Fixed resumed background agent sessions reverting to the default agent: the agent's prompt and tool restrictions are now restored
- Fixed worktree-isolated subagents redirecting git into the shared checkout via `git -C`, `--git-dir`, or `GIT_DIR`/`GIT_WORK_TREE`
- Fixed worktree sessions landing in another project's leftover worktree when the working directory did not match the selected project
- Fixed background sessions whose worktree has no git repository being undeletable
- Fixed `claude daemon stop --any` potentially terminating an unrelated process via a stale legacy daemon lockfile
- Fixed Esc-Esc at an idle prompt not opening the rewind picker in long-running sessions with background tasks
- Fixed Bash command permission checking for compound statements with redirects inside `&&` lists or negations
- Fixed pressing Ctrl+X twice in the agent list failing to delete a session, and deleted sessions reappearing when their background worker had died
- Fixed background subagents getting cancelled when a high-priority message arrives during their startup window
- Fixed mouse and focus garbage in the terminal while a GUI editor from `/memory`, `/plan`, `/keybindings`, or Ctrl+G is open; `/memory` no longer waits for the editor to close
- Fixed Claude-in-Chrome 403-looping on reconnect when the session's OAuth token lacks a required scope
- Fixed workflow saves and scheduled-task writes following a symlink at `.claude`, which could redirect writes outside the project
- Fixed MCP re-authenticate revoking working credentials before the new sign-in succeeds, and the reconnect needs-auth message in background sessions pointing at an unusable command
- Fixed read-only commands on Windows accessing network paths without a permission prompt
- Fixed Bash command parsing of non-ASCII characters to match real shell word boundaries
- Fixed PowerShell tool permission validation of commands containing invisible Unicode characters
- Fixed dialogs in fullscreen mode stretching past the right-hand edge of their panel
- Fixed the `/config` settings list in fullscreen mode clipping its keyboard-hint footer
- Fixed the transcript-mode (Ctrl+O) footer hint wrapping on terminals narrower than 104 columns
- Fixed the Prometheus metrics endpoint (`OTEL_METRICS_EXPORTER=prometheus`) emitting invalid `# UNIT` lines
- Fixed skills and commands changed during a session not appearing in the slash menu until restart
- Fixed plugin skills with a `name` frontmatter field losing their plugin prefix in slash-command autocomplete
- Fixed telemetry misreporting permission denials: failed permission-prompt requests no longer count as user rejections, and user interrupts are now reported as user aborts instead of rejections
- Improved the `/fork` confirmation to one line with the new session's name, `claude attach` id, and a note when the copy shares your checkout
- Improved validation of `git` and `gh` command arguments in the PowerShell tool
- Improved the `/ultrareview` diff-too-large error to show configured limits, measured diff size, and largest contributing files
- Improved `/code-review ultra` empty-diff message to name the exact base ref and suggest passing an explicit base
- Improved the spend limit adjustment prompt to show the server's reason when a spend limit change is rejected
- `/context` now shows an explicit warning when the conversation exceeds the context window, and a failed `/compact` displays as an error
- `/rewind` no longer restores or deletes files through symlinks or hard links at tracked paths and reports how many paths it skipped
- Background sessions: `/mcp` and `/install-github-app` now park a "needs input" request in the agent view when no client is attached
- Updated the bundled dataviz skill: reordered the default chart palette and fixed guidance that suggested direct labels for four-series charts
- [VSCode] Fixed right-to-left text (Arabic, Hebrew, Persian) rendering in the wrong order when mixed with English or code
- Fixed cloud sessions dropping the in-flight message when the session's container restarts mid-turn — the interrupted turn now re-runs on resume instead of leaving the session unresponsive

## 2.1.215

- Claude no longer runs the `/verify` and `/code-review` skills on its own; invoke them with `/verify` or `/code-review` when you want them

## 2.1.214

- Fixed single-segment `dir/**` allow rules like `Edit(src/**)` auto-approving writes to nested `dir/` directories anywhere in the tree instead of only `<cwd>/dir`
- Fixed a permission-check bypass affecting commands run in Windows PowerShell 5.1 sessions
- Fixed Bash permission checks to fail closed on file-descriptor redirect forms that bash parses differently than the permission analyzer
- Fixed Bash permission checks misjudging very long commands — commands over 10,000 characters now always prompt instead of running automatically
- Fixed Bash permission checks treating zsh variable subscripts and modifiers in `[[ ]]` comparisons as inert text — these commands now prompt for approval
- Fixed Bash permission checks to no longer auto-approve certain `help` and `man` commands that could run unsafe options, command substitutions, or backslash paths
- Fixed permission prompts on remote sessions that could proceed before the local confirmation dialog
- Added the EndConversation tool: Claude can end sessions with highly abusive users or jailbreak attempts, as on claude.ai since 2025 — see https://www.anthropic.com/research/end-subset-conversations
- Added a periodic progress heartbeat for long-running tool calls that previously went silent
- Added an ISO `modified` timestamp to memory file frontmatter
- Added `message.uuid`, `client_request_id`, and `tool_source` attributes to OpenTelemetry log events for message-level correlation and tool provenance
- Added `CLAUDE_CODE_OTEL_CONTENT_MAX_LENGTH` to configure the 60 KB truncation limit on OpenTelemetry content attributes
- Added reasoning effort to the `subagentStatusLine` payload, so custom agent rows can render model and effort
- Added permission prompts for `docker` commands (including the Podman `docker` shim) carrying daemon-redirect flags (`--url`, `--connection`, `--identity`, and Podman's remote mode) that previously ran without one
- Fixed a crash when a feature flag evaluates to null, and a bug where a malformed flag payload could wipe the cached feature flags
- Fixed Bash tool killing the Claude session when a `pkill -f` pattern accidentally matched the CLI's own process (Linux)
- Fixed unbounded memory growth when `--settings` points at a device file or multi-GB file; oversized (>2 MiB) settings files now fail at startup with a clear error
- Fixed streaming turns failing with "Socket is closed" behind corporate proxies on Windows
- Fixed stream-json output truncation at exit for slow-reading SDK/pipeline consumers; the exit drain now scales with queued bytes instead of a flat 2s cap
- Fixed scheduled tasks refusing their own configured prompt as untrusted input — the fired prompt is now delivered as the session's assigned task
- Fixed PowerShell tool commands hanging until timeout when a child process waited on standard input (Windows)
- Fixed Python scripts under the PowerShell tool crashing with UnicodeDecodeError when reading non-UTF-8 data from standard input (Windows)
- Fixed Python scripts run via the PowerShell tool crashing with UnicodeEncodeError on non-ASCII output, and PowerShell 7 error messages containing raw ANSI escape sequences (Windows)
- Fixed the PowerShell tool reporting `where.exe`, `fc.exe`, and `diff.exe` as errors when they return a valid negative answer (Windows)
- Fixed `>` and `>>` under the PowerShell tool on Windows PowerShell 5.1 writing UTF-16LE files that other tools couldn't read as UTF-8
- Fixed a displaced background daemon deleting its successor's control socket on shutdown, which made the next client kill the healthy replacement daemon
- Fixed background sessions parked with `←` or `/background` and left idle keeping the background daemon and a worker process alive indefinitely
- Fixed completed background sessions being impossible to remove via `claude rm` or the agent view once the background service had gone idle
- Fixed background sessions dispatched from a non-git folder being impossible to delete from the agents view
- Fixed reopening a stopped background session failing to restore its saved conversation when an unreadable folder exists in the session store
- Fixed the Remote Control "session ready" push notification firing for sessions where Remote Control was not explicitly enabled
- Fixed `/install-github-app` and the `/mcp` settings menu being blocked in agent-view sessions — they're now refused only in background sessions with no terminal attached
- Fixed plugins enabled via the `--settings` CLI flag not loading (regression since v2.1.181)
- Fixed feature flags going stale in long-running sessions after the OAuth token rotates
- Fixed `/ultrareview` refusing to run in repos with no merge base — it now offers to review all tracked files
- Fixed `claude update` and `claude doctor` hanging silently, and the `/status` System diagnostics section going blank, when a shell-config path is a directory
- Fixed memory frontmatter values being silently truncated at an inline `#` when memory files are saved
- Fixed session cost and token telemetry double-counting on streams that emit multiple cumulative `message_delta` frames
- Fixed a spurious "check your network" warning that appeared while the advisor was thinking
- Fixed hooks with exit code 2 not blocking as documented when the hook's stdout JSON fails schema validation
- Fixed OTel log events emitted outside the turn's async context missing the interaction span's trace context
- Fixed MCP transient errors during prompts/resources refresh clearing the server's slash commands and resources
- Improved the `claude rc` workspace-trust error in the home directory to say trust there is never saved and to suggest running from a project directory
- Changed single-segment `dir/**` hook `if:` conditions to match only `<cwd>/dir`; write `**/dir/**` for any-depth matching. `deny`/`ask` permission rules keep their any-depth match.
- Changed `file` commands using `-m`/`--magic-file` or `-f`/`--files-from` to require permission instead of being auto-allowed as read-only
- Changed keep-alive connection pooling to disable after a stale-connection error, so retries open a fresh socket
- Changed SessionStart hooks to report source `"fork"` when a session begins as a fork instead of `"resume"`

## 2.1.212

- `/fork` now copies your conversation into a new background session (its own row in `claude agents`) while you keep working; the in-session subagent it used to launch is now `/subtask`
- Added `claude auto-mode reset` to restore the default auto-mode configuration, with a confirmation prompt (pass `--yes` to skip)
- Added a session-wide limit on WebSearch tool calls (default 200, tunable via `CLAUDE_CODE_MAX_WEB_SEARCHES_PER_SESSION`) to stop runaway search loops
- Added a per-session cap on subagent spawns (default 200, override with `CLAUDE_CODE_MAX_SUBAGENTS_PER_SESSION`) to stop runaway delegation loops; `/clear` resets the budget
- MCP tool calls running longer than 2 minutes now move to the background automatically so the session stays usable; configure the threshold or disable with `CLAUDE_CODE_MCP_AUTO_BACKGROUND_MS`
- Typing `/resume` in the agent view now opens a picker of past sessions — including sessions deleted from the list — and resumes your pick as a background session
- Fixed plan mode auto-running file-modifying Bash commands (e.g. `touch`, `rm`) without a permission prompt or SDK `canUseTool` callback
- Fixed worktree creation following a repository-committed symlink at `.claude/worktrees`, which could create files outside the repository
- Fixed a `continue:false` hook's halt being dropped when the tool fails or completes mid-stream, and hook infrastructure errors being misreported as user rejections
- Fixed SIGTERM during a running Bash tool orphaning the command's process tree in print/SDK mode; the CLI now aborts the turn, kills the tree, and exits 143
- Fixed `/background` and `claude --bg` failing with "EUNKNOWN: unknown error, uv_spawn" on Windows when Group Policy blocks PowerShell 5.1; the daemon now prefers PowerShell 7
- Fixed shell mode (`!`) not executing commands containing file paths while the path autocomplete popup was open
- Fixed auto-mode denial notifications rendering broken characters when a long denial reason was truncated mid-emoji
- Fixed Ctrl+J not inserting a newline in the agent view dispatch input on terminals with extended key reporting, and surfaced the newline shortcut in the `?` help overlay
- Fixed `/ultrareview` rejecting PR references like `#123`, `PR 123`, and pasted PR URLs; error hints now name the command you actually typed
- Fixed `/ultrareview <branch>` not fetching the branch from origin when it exists remotely; it now suggests the closest branch name on typos
- Fixed `/ultrareview` skipping the billing confirmation in a new conversation after `/clear`
- Fixed `/ultrareview`'s "not a git repository" error on Claude Desktop now suggesting the project's repository folder instead of terminal commands
- Fixed hosted (host-managed) sessions failing at startup when repository settings configured mTLS certs, extra CA bundles, or OAuth scopes; these transport settings are now ignored with a warning
- Fixed a spurious "File has not been read yet" error when editing a file that had been read with offset/limit before resuming a session
- Fixed `ExitWorktree` failing with "no active EnterWorktree session" after resuming a session with `--continue`/`--resume` in print/SDK mode
- Fixed the workflow agent grid staying empty for Remote Control clients that join a session mid-run
- Fixed streaming-mode control requests being marked complete before their handler finished, which could lose the request on session restart
- Fixed background sessions created with `/fork` losing their live-parent protection after a state write failure
- Fixed reopening a stopped background session from the agent view failing silently — it now resumes the session, or shows why it can't and lets you force a restart
- Fixed agent teams: a stopping teammate could send the leader duplicate idle notifications when team initialization re-ran within a session
- Fixed the plan-approval dialog footer splitting "ctrl+g to edit in <editor>" apart when the file path is long
- Fixed the welcome banner keeping its old panel widths after a combined width+height terminal resize in fullscreen mode
- Fixed diff previews losing their line numbers and +/- markers in narrow layouts
- Fixed @-mentions attaching nothing after a partial file read, plugin uninstall targeting the wrong marketplace, and false "Command timed out" on exit code 143
- Fixed OpenTelemetry HTTP exports being rejected with 411/400 by Azure Monitor and other endpoints that don't accept chunked transfer encoding
- Fixed OTLP event log records missing `trace_id`/`span_id` when `TRACEPARENT` is set in SDK/headless mode
- Fixed conversations with many images incorrectly failing with "Request too large" errors, and improved the error message to explain the actual cause
- Fixed web search and web fetch returning "API Error" text as search results or page content when the API was overloaded
- Improved web search and web fetch reliability by retrying 529 errors and rate-limited requests with bounded backoff
- Improved prompt caching: the mid-conversation system block now works behind LLM gateways and custom base URLs (Bedrock, Vertex, 1P)
- Improved background agent attach: cold-attaching now instantly shows the formatted transcript while the session boots, instead of a blank wait
- Reduced token usage in inter-agent messaging: `SendMessage` bodies are no longer duplicated into replayed history and tool results
- Changed `/fork` to name the copy after your prompt when the session has no title, so the row is recognizable in the agent view
- Changed bare `/btw` to reopen the side-question panel on your most recent exchange so you can browse earlier answers
- Changed the `←` footer hint to pulse `N done` for a moment when a background agent finishes while nothing needs your input
- Deprecated the Task tool's `mode` parameter (now ignored); subagents inherit the parent session's permission mode by default
- Changed Enterprise `forceLoginMethod` to be enforced for VS Code extension, SDK, `setup-token`, and `install-github-app` logins, not just the terminal
- Changed session transcripts to record the reasoning effort level on each assistant message
- Changed headless/SDK sessions to apply a `set_model` control request mid-turn; the next model round-trip uses the new model instead of waiting for the next turn
- Changed agent view / `claude agents --json`: sessions waiting on a sandbox, MCP-input, or managed-settings prompt now show as "Needs input" instead of "Working"
- Updated the auth status panel title from "Cloud authentication" to "Authentication"
- Corrected an earlier release note (2.1.200): tmux through the 3.6 series lacks synchronized output; newer tmux with support is detected automatically

## 2.1.211

- Added `--forward-subagent-text` flag and `CLAUDE_CODE_FORWARD_SUBAGENT_TEXT` environment variable to include subagent text and thinking in stream-json output
- Fixed permission previews relayed to chat channels not neutralizing bidirectional-override, zero-width, and look-alike quote characters, so tool inputs cannot visually alter the approval message
- Fixed auto mode overriding a PreToolUse hook's `ask` decision for unsandboxed Bash — a hook `ask` now floors the decision at a prompt
- Fixed parallel Claude Code sessions all logging out simultaneously after wake-from-sleep when many sessions share one credential store
- Fixed plugin MCP servers not reconnecting after an idle web session woke, leaving MCP calls failing until the next message
- Fixed Claude Code on Vertex and Bedrock attempting the default Opus model at startup and printing a spurious fallback notice when a model is explicitly configured
- Fixed subagents spawned with an explicit model override reverting to the parent's model when resumed or sent a follow-up message
- Fixed nested `.claude/rules/*.md` files loading even when setting sources exclude project settings
- Fixed file upload validation: filenames ending in a DOS device suffix (`.prn`) or trailing dot are now accepted, and files with multiple hard links are refused
- Fixed file uploads to Claude in Chrome from remote and CLI sessions
- Fixed edits that leave the input as "?" being silently swallowed and toggling the shortcuts panel
- Fixed a startup hang when the Claude in Chrome extension is enabled but Chrome is not running
- Fixed a 300ms delay revealing async content (Settings tabs, Stats, diff views, and other loading states)
- Fixed reopening a just-stopped background session from the agents view starting a blank conversation under the same session id
- Fixed `/loop` hiding the session from `/resume` after a single use
- Fixed screen reader users losing the audible terminal bell after `/terminal-setup` or onboarding terminal setup
- Fixed background jobs on LLM gateway auth (`ANTHROPIC_AUTH_TOKEN` + `ANTHROPIC_BASE_URL`) coming back "Not logged in" after the daemon respawns them
- Fixed `claude agents` jobs becoming permanently undeletable when git no longer recognizes their worktree — the row now shows why the delete was refused instead of silently reappearing
- Fixed `/clear` not resetting the session cost counter — the statusline's cost now starts at $0 after `/clear`
- Fixed Claude in Chrome setup pages failing to open in the browser on Windows
- Fixed headless print-mode sessions on Windows crashing or silently exiting when stdin is unreadable
- Fixed background session titles in the agents view showing the naming model's refusal text when the prompt contains a link
- Fixed background agents killed by the user auto-respawning, and revived agents re-running stale prompts from old sessions
- Fixed routines with no schedule reporting a next run time in the year 1
- Hardened synced skill/plugin directory naming on Windows and kept CCR web fetch/search proxies working after `/clear`
- Improved terminal layout and rendering performance
- Improved background agent result reporting — Claude now reports the status of still-running agents and waits for the real completion instead of fabricating results
- Improved the memory index over-limit warning to measure only loaded content, excluding frontmatter and HTML comments
- Updated integer environment variables (timeouts, token budgets, retry counts) to accept scientific notation and digit-separator spellings like `1e6` and `64_000`
- Updated documentation links to the current docs sites
- Changed "always allow" permission rules to save at the repository root, so approvals granted in a git worktree persist across sessions and worktrees
- Changed `/usage-credits` to ask for confirmation before sending a request to organization admins
- Changed Vim mode `s` and `S` (substitute char/line) to work in NORMAL mode, matching vim behavior
- [VSCode] Updated the Remote Control banner to describe what it does
- Claude in Chrome: hardened file-upload path validation
- Claude in Chrome: `save_to_disk` on screenshot actions now writes the image to disk and returns the path; previously it did nothing
- Fixed a prompt-caching regression on Bedrock, Vertex, Mantle, and Foundry that billed the trailing system context block as fresh input tokens on every request.

## 2.1.210

- Added a live elapsed-time counter to the collapsed tool summary line so long-running tool calls visibly tick instead of looking stuck
- Added a startup warning for `Write(path)`, `NotebookEdit(path)`, and `Glob(path)` permission rules — use `Edit(path)` or `Read(path)` instead
- Fixed `isolation: 'worktree'` subagents being able to run git-mutating commands against the main repo checkout instead of their own isolated worktree
- Fixed the `ultracode` keyword opt-in firing on non-human-originated input such as webhook payloads and relayed PR comments
- Fixed a rendered text fragment leaking into crash telemetry when a UI component returned content outside a styled text element
- Fixed paste markers leaking into external editors opened from Claude Code, which could appear as stray È/É characters around pasted text
- Fixed `claude attach` sometimes failing with "job not found" or "agent is still starting" errors during session transitions — attach now waits for the daemon to settle, and terminal resizes during a slow attach are applied once it completes
- Fixed a session crash when a tool's result renderer returned a numeric bigint value or plain text instead of a UI element
- Fixed a hook callback timeout being misreported to the model as a user rejection, which made unattended sessions stop and wait
- Fixed Claude assuming a `cd` took effect after its command was moved to the background; the tool result now states the working directory is unchanged
- Fixed plugin-provided MCP servers being torn down when MCP servers are re-synced mid-session
- Fixed plan approvals without edits being labeled "(edited by user)" and overwriting the plan file with a stale snapshot
- Fixed `/doctor` skipping its auto-mode-default proposal on Bedrock, Vertex, and Foundry, where auto mode no longer needs an opt-in
- Fixed Grep content mode claiming "No matches found" when paginating past the end of results
- Fixed unmatched `$1`/`$2` positional placeholders in skills and commands being silently stripped; they are now preserved verbatim
- Fixed plugin cache writes leaving temp files behind on failure and failing on locked-file renames on Windows and network filesystems
- Fixed background workers crash-looping when a client resets its connection to the background service
- Fixed `claude agents --effort ultracode` not reaching dispatched sessions; the value was silently dropped
- Fixed pressing ← to open the agents view dropping the task tracker when returning to the session
- Fixed the agents dashboard retaining pasted images from abandoned reply drafts after their session was deleted
- Fixed killed background sessions leaving a permanent `git worktree lock` behind; the periodic sweep now releases locks whose owning process is gone
- Fixed SDK MCP servers registered via an `initialize` control request waiting until the next turn to start connecting
- Fixed returning to the agents view from a session leaving overlapping ghost frames with `CLAUDE_CODE_DISABLE_ALTERNATE_SCREEN=1`
- Fixed late-appearing `.claude/*` symlinks not being reconciled into the sandbox deny-write list
- Hardened the Agent tool against indirect prompt injection via content a subagent read
- Improved the Bash/PowerShell tool message when a command hits its timeout and is auto-backgrounded, so the model can distinguish a hang from an explicit background request
- Improved auto mode: the permission classifier now defaults to Sonnet 5 for external sessions, validated on the session's first request and pinned for the session
- Improved the bundled dataviz skill's chart color validation with perceptual OKLab color difference and recalibrated color-blindness thresholds
- Memory writes that leave a MEMORY.md index over its read limit now produce an explicit error instead of silent truncation
- Screen reader mode now announces permission mode changes aloud when cycling modes with Shift+Tab
- The agents footer hint now shows how many background agents are waiting on your input, with a brief color emphasis when the count changes
- Agent view: the session you pressed ← from stays visibly marked even after mouse hover or arrow keys move the selection
- Fable temporarily shows as unavailable in the advisor picker while a server-side issue causing Fable advisor failures is fixed

## 2.1.209

- Fixed /model and other dialogs being blocked in `claude agents` background sessions (reverts an overly broad guard)

## 2.1.208

- Added screen reader mode: opt-in plain-text rendering for screen reader users. Run `claude --ax-screen-reader`, set CLAUDE_AX_SCREEN_READER=1, or add "axScreenReader": true to settings.
- Added `vimInsertModeRemaps` setting: map two-key insert-mode sequences like `jj` to Escape in vim mode
- Added `CLAUDE_CODE_PROCESS_WRAPPER`: agent view and the background service now honor a corporate launcher by running every Claude Code self-spawn through a required wrapper executable
- Added mouse-click support for multi-select menus and "Other" input rows in fullscreen mode
- Changed the Fable 5 usage-credits consent prompt to start with the decline option focused
- Fixed fast mode staying off after switching back to a model that supports it — it now restores automatically when enabled in settings
- Fixed replies typed to a background agent being lost when delivery fails — the text is now saved and delivered when the session restarts
- Fixed background-session attach failing permanently ("Couldn't start the background daemon") after an update replaced the binary a running `claude agents` process was launched from
- Fixed the context window (and auto-compact indicator) briefly resetting to 200k after the CLI auto-updates, causing a false "100% context used" when resuming long-context sessions
- Fixed supervised and background sessions crashing when a server closed an HTTP/2 connection with a GOAWAY while requests were in flight
- Fixed truncated stream-json/JSON output and missing result message when piping large responses from `claude -p`
- Fixed `CLAUDE_CODE_MAX_OUTPUT_TOKENS` and similar env vars silently using the mantissa of scientific-notation values (`1e6` became `1`)
- Fixed very large markdown tables stalling rendering or using excessive memory; tables over 200 rows show the first 200 with a "… N more rows" notice
- Fixed the Edit tool failing on files modified after reading when the target text still matches uniquely
- Fixed Read reporting empty files as "shorter than offset", Grep silently returning "No files found" for invalid regex patterns, Grep count mode under-reporting totals when paginated, and Glob crashing with an unclear error when the pattern, path, or working directory contained a null byte
- Fixed `apiKeyHelper` script failures being hidden behind a generic 401 after ~10 silent retries; the script's own error is now shown within 3 attempts
- Fixed Bedrock streaming requests failing with a misleading "Truncated event message received" when a gateway transforms the response — the error now names the content-type and points at the proxy
- Fixed `/upgrade` showing a login flow instead of the upgrade URL when the browser fails to open
- Fixed stream-json input killing the session on blank CRLF or whitespace-only lines from Windows-style SDK hosts
- Fixed headless stream-json sessions hanging permanently when a `control_request` carried a non-string `set_model` payload; the CLI now answers with an error response
- Fixed repeated "No completion record was found" notices on session resume — orphaned background tasks now collapse into a single summary
- Fixed Remote Control clients attaching to a terminal-hosted session not seeing background agents and workflow progress until a task started or stopped
- Fixed the Agent tool launching with no tools when a subagent's `tools` list resolves to nothing — it now returns a clear error naming the unrecognized entries
- Fixed `/usage` showing stale cached bars over fresher data, and `/mcp` not reclassifying placeholder servers after config edits
- Fixed "Change directory" in SDK hosts (e.g. Claude Desktop) failing with "A turn is in progress" on idle sessions that have a running background task
- Fixed the workflow save dialog showing `~/.claude/workflows/` instead of the `CLAUDE_CONFIG_DIR` location for user-scope saves
- Fixed `/release-notes` adding the viewed notes to the model's context — "Show all" previously injected the entire changelog into every subsequent request
- Fixed a memory leak in the agent view where pasted images were retained for the screen's lifetime after sending peek replies
- Fixed SDK sessions losing agents defined via the initialize request when a plugin refresh ran before the client attached
- Fixed several memory leaks in long sessions: MCP stdio server stderr accumulating up to 64 MB per server, LSP documents staying open indefinitely (now LRU with 50-doc cap), async hook output retained after backgrounding, and unbounded growth in headless/SDK sessions from large tool-result payloads
- Fixed a memory blowup when reading files with extremely long single lines using offset/limit — the read now returns a clean error instead of loading the whole line
- Fixed multi-second per-turn slowdowns in sessions with many permission deny/ask rules — rule matchers are now compiled once and cached
- Improved input responsiveness while agent task lists update — task updates no longer re-render the entire UI
- Reduced per-tool-call CPU overhead in print/SDK sessions with many MCP tools by caching tool-pool assembly (up to 7x faster tool rounds at high tool counts)
- Reduced memory usage by bounding the file edit read cache to 16 MB instead of pinning up to 1,000 full files
- Reduced session transcript size (up to 79x in edit-heavy sessions) and bounded checkpoint disk usage by pruning superseded file-history backups
- Reduced memory usage when resuming sessions with background agents or forks spawned from large conversations
- Completed background agents now stay listed in `/tasks` until cleanup instead of vanishing the moment they finish
- Attaching to a stopped background agent now shows its transcript immediately while the session warms up, instead of a blank "Session is starting" screen
- Background sessions: an older daemon no longer silently restarts workers spawned by a newer version onto the older binary
- Agent view: Ctrl+X now deletes renamed-branch worktrees, never destroys unpushed commits, keeps the session row when a worktree is kept, and reused worktree names reset to the current base
- Catastrophic removals (e.g. `rm -rf ~`) in commands containing `$(…)`/backticks/`<(…)` now prompt in `--dangerously-skip-permissions` and auto mode, matching the plain form
- `/install-github-app` and the `/mcp` settings menu no longer open in background sessions
- MCP servers configured with an empty URL now show as "not configured" in `/mcp` instead of a config error
- `/usage` now shows your last-known usage bars with an "as of" note when the usage endpoint is rate-limited, instead of an error screen
- Fixed Bedrock auth failing with "Session token not found or invalid" for AWS SSO profiles whose sso_region differs from the Bedrock region (2.1.207 regression)

## 2.1.207

- Auto mode is now available without `CLAUDE_CODE_ENABLE_AUTO_MODE` opt-in on Bedrock, Vertex AI, and Foundry; disable via `disableAutoMode` in settings
- Fixed the terminal freezing and keystrokes lagging while streaming responses containing very long lists, tables, paragraphs, or code blocks
- Fixed remote managed settings from a non-interactive run (`claude -p`, the SDK) being permanently recorded as consented without ever showing the security consent dialog
- Fixed spurious prompt-injection warnings triggered by benign system-generated conversation updates
- Fixed the auto-updater overwriting a custom launcher script or symlink at `~/.local/bin/claude` on every release; `/doctor` now reports an externally managed launcher
- Fixed compound commands with `cd` prompting for permission when the only output redirect was to `/dev/null`
- Fixed the transcript jumping above the start of the answer when a response finishes streaming
- Fixed `extensions.worktreeConfig` being left in the repo's `.git/config` (breaking go-git tools like `tea`) after the last `worktree.sparsePaths` worktree was removed
- Fixed malformed bracket patterns in rules globs, skill paths, `.ignore`, and `.worktreeinclude` breaking file reads, file suggestions, and worktree creation
- Fixed a crash loop in agent teams where a malformed teammate mailbox message caused repeated errors every second until the mailbox file was manually deleted
- Fixed background sessions auto-named by accepting a plan not showing that name on their agent-view row
- Fixed background sessions that entered a git worktree resuming blank after a cold reopen from the agent list
- Fixed Remote Control task status updates being lost when the connection recovered from a network interruption or credential refresh
- Fixed Remote Control sessions hosted by the desktop app not showing background agent and workflow progress on mobile and web
- Fixed Deep research runs labeling every Fetch-phase agent "unknown" — chips now show the source hostname
- Fixed Bedrock repeatedly requesting fresh AWS SSO credentials from IAM Identity Center on every API request
- Improved agent view: pasting the same text again now expands the collapsed `[Pasted text #N]` placeholder instead of adding a second one
- Improved agent view: blocked session peeks now lead with the question and show a worded staleness clock (`waiting 3m`) instead of the same timestamp twice
- Changed Bedrock, Vertex, and Claude Platform on AWS to default to Claude Opus 4.8
- Changed auto mode to no longer read `autoMode` from `.claude/settings.local.json` (repo-resident); use `~/.claude/settings.json` instead
- Fixed an indefinite hang on Windows when AWS credential resolution stalls (e.g. a stuck `credential_process`): the 60-second stall guard now fires instead of waiting forever.
- Plugin hooks/monitors/MCP headersHelper: `${user_config.*}` in shell-form commands is now rejected (shell-injection fix). Hooks: use exec form (`args` array) or `$CLAUDE_PLUGIN_OPTION_<KEY>`; monitors and headersHelper: read the value inside the script (config file or the server's `env` block).
- Plugin option values (`pluginConfigs`) are no longer read from project-level `.claude/settings.json`; only user, `--settings`, and managed settings are honored
- Fixed `/usage-credits` amount inputs silently stripping malformed values (e.g. a pasted timestamp) to digits; malformed amounts are now rejected with an error, and amounts over $1,000 require a typed confirmation

## 2.1.206

- Added directory path suggestions to `/cd`, matching `/add-dir` behavior
- Added a `/doctor` check that proposes trimming checked-in `CLAUDE.md` files by cutting content Claude could derive from the codebase
- `/commit-push-pr` now auto-allows `git push` to the repo's configured push remote (`remote.pushDefault`, or the sole remote when only one is configured) in addition to `origin`
- Gateway: `/login` now supports Anthropic-operated public gateway endpoints
- `EnterWorktree` now asks for confirmation before entering a git worktree outside the project's `.claude/worktrees/` directory
- Background agents now upgrade to a new version in the background right after a Claude Code update, instead of paying a slow stale-session upgrade when you attach
- Fixed an expired login failing every model with a misleading "There's an issue with the selected model" error instead of prompting to run `/login`
- Fixed `claude --resume` and `--continue` not responding to keyboard input on startup
- Fixed MCP servers configured via `--mcp-config` or `.mcp.json` ignoring a per-server `request_timeout_ms`, which caused long-running MCP tool calls to time out at the 60s default in fresh sessions
- Fixed `CLAUDE_CODE_EXTRA_BODY` being silently ignored by `claude agents` / `--bg` background workers; the shell-exported override now follows the dispatching session
- Fixed OAuth MCP servers requiring manual re-authentication after a single failed token refresh
- Fixed `--permission-prompt-tool` pointing at an MCP server crashing with "MCP tool not found" on cold start before the server finishes connecting
- Fixed `/model` picker rows printing a price for a different model than the row named, and stopped quoting first-party list prices on providers that don't bill them
- Fixed server-provided model rows being misplaced in the `/model` picker when an entitlement or allowlist restriction drops the row they were positioned against
- Fixed desktop sessions getting stuck showing "running" after a slash command was sent mid-turn
- Fixed keyboard input being ignored in the agents view when a setup prompt appeared before a bare `claude --resume` on Windows
- Fixed `claude rm` leaving the removed job in the daemon roster, causing the row to reappear in `claude agents`
- Fixed `/remote-control` showing "Unknown command" when logged out — it now explains how to sign in
- Fixed left arrow not stepping back out of a phase or agent in the workflow detail view
- Fixed `/status` listing the same broken-install warning twice
- Fixed false "disused plugin" tips and skewed disuse telemetry for LSP plugins
- Fixed `/doctor`'s update check to compare Homebrew installs against their cask's channel instead of the settings channel
- Fixed the fullscreen jump-to-bottom pill suggesting Ctrl+End on macOS, not showing rebound chords, and wrapping over the transcript
- Bedrock: fixed a multi-minute startup hang when using an `awsCredentialExport` helper on networks with restricted egress
- Improved `/code-review` findings quality on claude-opus-4-8 across all effort levels
- Improved agents view: status column now uses full terminal width instead of truncating at 64 characters
- Changed agents view: Ctrl+X now permanently removes a completed session, and sessions no longer render twice; deleted background jobs stay deleted

## 2.1.205

- Added an auto mode rule that blocks tampering with session transcript files
- Fixed `--json-schema` silently producing unstructured output when the schema was invalid, and schemas using the `format` keyword being rejected
- Fixed a message sent while Claude was working being silently lost when the turn ended at the `--max-turns` limit
- Fixed Windows worktree removal deleting files outside the worktree when an NTFS junction or directory symlink existed inside it
- Fixed background agents staying shown as "failed" or "completed" in the agent list after being resumed with `SendMessage`
- Fixed background jobs flipping from "needs input" back to "working" in the agent list when the agent's turn contained no readable text
- Fixed `claude attach` erroring when a background agent was mid-upgrade restart instead of waiting for it to come back
- Fixed session-to-PR linking missing a PR created in a Bash call whose output exceeded the 30K inline limit
- Fixed `claude mcp add-from-claude-desktop` getting stuck when a server name contains unsupported characters; invalid names are now reported and remaining servers still import
- Fixed a plugin LSP server that fails to initialize preventing a valid LSP server from another plugin handling the same file extension
- Fixed a Windows crash when the directory Claude was launched from is deleted, locked, or unmounted while a command is running
- Fixed a crash when a file watcher was closed while a directory scan was still in flight
- Fixed project verify skills being rewritten on every session instead of only when a documented command changed
- Fixed the agent view rendering one line too high and clipping its header when the job list slightly overflowed the screen
- Fixed background tasks in the web and mobile Remote Control panels showing stale "Running" status by forwarding full task state on every membership change
- Improved auto mode to ask before running `rm -rf` on a variable it can't resolve from context
- Auto-update binary downloads now stream to disk instead of buffering in memory, cutting the updater's peak memory usage by roughly 400 MB
- Background task notifications now explicitly state that no human input has occurred, preventing fabricated in-transcript approvals from being acted on
- Improved agent view: sessions that edit, merge, comment on, or push to an existing PR now link it in `claude agents`
- Improved agent view: rows now show a colored state word and a classifier-written headline instead of raw tool call text, and the peek opens with full status including the exact ask for blocked sessions
- `/doctor` is now a full setup checkup that can diagnose and fix issues; `/checkup` is its alias
- Reserved the "Claude Browser" MCP server name (alongside "Claude Preview") ahead of the Claude Desktop pane rename; user-configured MCP servers can no longer register under either name
- Fixed Cowork VM-mode local-agent sessions failing to start with "Not logged in · Please run /login" on CLI 2.1.203+

## 2.1.204

- Fixed hook events not streaming during SessionStart hooks in headless sessions, which could cause remote workers to be idle-reaped mid-hook

## 2.1.203

- Added a warning when your login is about to expire, so you can re-authenticate before background sessions are interrupted
- Added a grey ⏸ badge to the footer when in manual permission mode, making the active mode always visible
- Added the session's additional working directories to MCP `roots/list`, with `notifications/roots/list_changed` sent when the set changes
- Fixed opening or switching background agent sessions on macOS stalling for 15–20 seconds due to a false low-memory detection (regression in 2.1.196)
- Fixed background sessions becoming permanently unresponsive to attach, replies, and stop when the daemon's session token went stale — the session now recovers automatically
- Fixed returning to `claude agents` silently stopping running subagents and re-running the prompt from scratch — their work now carries over
- Fixed a memory and per-turn CPU regression in interactive sessions: the context-usage indicator no longer re-analyzes the entire transcript after every turn
- Fixed background agents inheriting a stale `PATH` from the daemon instead of the dispatching shell, causing missing tools on Windows
- Fixed background and agent-view sessions dropping a shell-exported `ANTHROPIC_BASE_URL`, which sent API keys to the default endpoint and failed with 401
- Fixed Bash failing with "argument list too long" in repos with many git worktrees
- Fixed worktree-isolated subagents sometimes running shell commands in the parent checkout instead of their own worktree
- Fixed worktree creation rejecting nested repositories in multi-repo workspaces, leaving background sessions unable to isolate and edit
- Fixed background agents crash-looping when their working directory was deleted, replaced by a file, or became an invalid path — they now fail once with a clear error
- Fixed a background daemon auto-upgrade failure silently killing all running background sessions
- Fixed `TaskStop` and `TaskOutput` failing to find background agents spawned by another agent — errors now list running agents by id and description
- Fixed the `claude agents` composer discarding your typed message when a slash command isn't available there
- Fixed the agent list crashing when opening a stopped session whose conversation was already open in another session
- Fixed background sessions showing "Needs input" in the agent list after the question was already answered
- Fixed background agent startup failures showing only "exit_with_message" instead of the actual error
- Fixed background sessions ignoring `effortLevel` changes in settings.json when forked through the daemon
- Fixed attached background sessions ignoring `CLAUDE_CODE_DISABLE_MOUSE` and `CLAUDE_CODE_DISABLE_MOUSE_CLICKS` opt-outs
- Fixed `/exit` incorrectly warning about running background agents after all named agents had completed
- Fixed background sessions started from a non-git directory unable to edit files when a `WorktreeCreate` hook was configured
- Fixed the `@` directory picker in `claude agents` not showing registered git worktrees
- Fixed background task output on Windows being permanently replaced by an empty file after `/clear`
- Fixed content jumping when scrolling up through long transcript history
- Fixed the terminal flickering and jumping while typing in bash mode when a shell-history suggestion was shown
- Fixed literal `^[[I` / `^[[O` escape codes being printed when reattaching to a background session
- Fixed LSP-only plugins being incorrectly flagged for disuse when their language servers deliver diagnostics or answer navigation requests
- Improved responsiveness while long responses stream: live-preview updates no longer re-render the whole screen
- Improved subagent behavior: agents are now less likely to re-delegate their entire task to another subagent
- Reduced binary size by ~7 MB and startup memory by ~7 MB by loading a large bundled dependency lazily instead of inlining it
- Changed left arrow to no longer close the background tasks, diff, and workflow detail views — press Esc instead
- Changed the empty `claude agents` view to always show the organized sections (Needs input / Working / Completed) with descriptions
- Removed the startup "claude command missing or broken" warnings — they now appear in `/doctor` and `/status` instead
- Removed a redundant navigation hint from the `claude agents` footer
- [VSCode] Added a Settings toggle for "Enable Remote Control for all sessions"

## 2.1.202

- Added a "Dynamic workflow size" setting in `/config` for controlling how large Claude generally makes dynamic workflows (small/medium/large agent counts) — an advisory guideline, not an enforced cap
- Added `workflow.run_id` and `workflow.name` OpenTelemetry attributes to telemetry emitted by workflow-spawned agents, so a workflow run's activity can be reconstructed from OTel data
- Fixed a crash in the inline Ctrl+R history search when accepting or cancelling while the search was still scanning the history file
- Fixed `/rename` on background sessions being reverted when the job restarts, which broke addressing the session by its new name
- Fixed transient mTLS handshake failures when settings were re-applied during an in-place client certificate rotation
- Fixed commands sent from Remote Control (mobile/web) into an interactive session failing with "Unknown command"
- Fixed images and files sent from the Remote Control mobile or web app without a caption being silently dropped
- Fixed the sign-in URL printed by `claude auth login` and `claude mcp login --no-browser` not being reliably clickable when it wraps over SSH — it is now emitted as a single hyperlink
- Fixed opening a chat from `claude agents` sometimes failing with "currently running as a background agent" followed by a worker crash/respawn loop
- Fixed workflow scripts with unicode quote escapes in strings being corrupted before parsing; workflow parse errors now show the offending line instead of always blaming TypeScript
- Fixed voice dictation retrying in an unbounded loop when the microphone or audio recorder fails — repeated capture failures now pause voice input
- Fixed `/remote-control` sessions showing the wrong permission mode in the mobile and web apps
- Fixed resuming a session by name, or opening the resume picker, taking minutes and using a large amount of memory in repositories with many git worktrees
- Fixed installer and updater downloads failing immediately with "aborted" when a proxy or network drops the connection mid-download — transient connection drops now retry
- Fixed re-invoking an already-loaded skill appending a duplicate copy of its instructions to context
- Improved `/workflows` agent list layout: wider titles, a dedicated time column, shorter model names, and no per-row tool-call counts
- Improved MCP error messages: clearer error when a server config has `url` but no `type`, suggesting `"type": "http"` instead of the misleading "command: expected string"
- Changed `/review <pr>` back to a fast single-pass review; use `/code-review <level> <pr#>` for the multi-agent review at a chosen effort level

## 2.1.201

- Claude Sonnet 5 sessions no longer use the mid-conversation system role for harness reminders

## 2.1.200

- Changed `AskUserQuestion` dialogs to no longer auto-continue by default; opt into an idle timeout via `/config`
- Changed the "default" permission mode to "Manual" across the CLI, `--help`, VS Code, and JetBrains; `--permission-mode manual` and `"defaultMode": "manual"` are accepted alongside `default`
- Fixed a crash at startup when `disabledMcpServers` or `enabledMcpServers` in `.claude.json` is set to a non-array value
- Fixed background sessions silently stopping mid-turn after sleep/wake or when reopening a stalled session
- Fixed background sessions re-running a turn cancelled with Esc after a stall respawn
- Fixed background agents never starting again after a crash left a stale `daemon.lock` whose PID the OS reused
- Fixed background-agent daemon handover so a reinstalled older build can no longer take over the daemon; build recency is now judged by the version's embedded build timestamp
- Fixed background-agent roster issues: transient corruption permanently disabling orphan cleanup, older binaries not preserving fields written by newer versions, and socket auth tokens being stripped during daemon restarts
- Fixed subagents cut off by a rate limit before producing any text output returning an empty result instead of failing cleanly
- Fixed control bytes from background-agent output reaching the terminal in the agent view
- Fixed `claude agents --plugin-dir <dir>` not showing the plugin's agents and skills in the agent view when the flag is placed after `agents`
- Fixed project-scoped plugins not loading correctly from git worktrees of the same repository
- Fixed `/mcp` server list not tracking focus for screen readers and magnifiers
- Fixed voice dictation showing a misleading "Voice connection failed" message when a recording captures no audio
- Fixed rendering flicker under tmux 3.4+ by enabling synchronized terminal output
- Improved screen-reader output: decorative glyphs are now hidden, transcript symbols read as short labels, and nested tables read as `Header: value.` lines
- Improved the install script to explain when installation is killed by the system running out of memory

## 2.1.199

- Stacked slash-skill invocations like `/skill-a /skill-b do XYZ` now load all leading skills (up to 5), not just the first
- Fixed SSL certificate errors (TLS-inspecting proxies, missing `NODE_EXTRA_CA_CERTS`, expired certs) burning retries before showing actionable guidance — they now fail immediately with the fix hint
- Fixed streaming responses being discarded when the API emits a mid-stream overloaded/server error after partial output — the partial is now kept with an incomplete-response notice
- Fixed subagents cut off by a rate limit or server error silently failing instead of returning their partial work to the parent
- Fixed subagents reporting API errors (e.g. usage limit reached) as successful results — the error is now reported to the parent agent
- Fixed the background-agent daemon on Linux killing itself and every running agent every ~50 seconds after an unclean shutdown left a corrupted worker record
- Fixed background agents failing to cold-start over SSH on macOS with "Could not switch to audit session" (regression in 2.1.196)
- Fixed `claude stop` being silently undone when it raced a background-agent respawn — the respawn now honors the stop
- Fixed background job progress indicators stalling for minutes while the job ran long commands
- Fixed background sessions on memory-starved machines showing a generic error — they now indicate low memory and suggest freeing resources
- Fixed remote sessions briefly flapping between Working and Idle in the agent view when a background agent completes
- Fixed idle subagents vanishing from the agent panel while other subagents were still working; surplus idle agents now collapse into an expandable summary row
- Fixed typing `/model` or `/fast` while viewing a subagent silently opening the lead's model picker — a notice now explains the command applies to the lead
- Fixed `SessionStart`, `Setup`, and `SubagentStart` hooks silently hiding stderr when exiting with code 2 — the error is now shown in the transcript
- Fixed `claude --dangerously-skip-permissions daemon <subcommand>` being treated as a chat prompt instead of running the subcommand
- Fixed `SendMessage` silently misrouting when a re-spawned agent reuses a previous agent's name — the tool now detects the mismatch and asks the caller to retarget
- Fixed opening or resuming a session with no new messages needlessly growing the transcript file
- Fixed backgrounding a session with `←` or `/background` dropping its `/color` from the agent view row
- Fixed resetting a corrupted config file from the startup recovery dialog destroying it unrecoverably — it now backs up the file first
- Fixed Claude in Chrome repeatedly opening the reconnect page when sessions run from different builds or config directories
- Fixed plan mode not prompting for state-changing browser tool calls; read-only `browser_batch` calls are now correctly auto-allowed
- Transient server rate-limit errors (429s unrelated to your usage limit) are now retried automatically with backoff for subscribers instead of failing the turn
- `CLAUDE_CODE_RETRY_WATCHDOG` now raises the default retry count for non-capacity transient errors to 300 and lifts the cap of 15 on `CLAUDE_CODE_MAX_RETRIES`
- `claude agents` session rows now show pull-request links as bare `#N` without the redundant "PR" label

## 2.1.198

- Subagents now run in the background by default, so Claude keeps working while they run and is notified when they finish (previously a gradual rollout)
- Claude in Chrome is now generally available
- Added background agent notifications in `claude agents` — sessions that need input or finish now fire the `Notification` hook (`agent_needs_input` / `agent_completed`)
- Added `/dataviz` skill for chart and dashboard design guidance with a runnable color-palette validator
- Gateway: added Claude Platform on AWS (anthropicAws) as an upstream provider; model-not-found responses now advance the failover chain
- Background agents launched from `claude agents` now commit, push, and open a draft PR when they finish code work in a worktree, instead of stopping to ask
- The built-in Explore agent now inherits the main session's model (capped at opus) instead of running on haiku
- Subagents and context compaction now inherit the session's extended thinking configuration, improving output quality on delegated tasks
- Fixed brief network drops mid-response aborting the turn — transient errors like ECONNRESET now retry with backoff instead of failing
- Fixed excessive background classifier requests when sandboxed processes repeatedly accessed the same network host
- Fixed background tasks in web, desktop, and VS Code task panels getting stuck on "Running" after they finish or after resuming a session
- Fixed agent teams: a teammate that dies on an API error now reports "failed" to the lead, and messaging a stuck teammate wakes it to retry immediately
- Fixed the `/diff` panel not refreshing when you switch branches or commit outside the session
- Fixed markdown tables overflowing and wrapping their right border when rendered in fullscreen mode
- Fixed Claude Platform on AWS and Mantle sessions dead-ending with "Please run /login" when the STS token expires — `awsAuthRefresh` now runs automatically
- Fixed "no route to host" for local-network hosts in macOS background agent sessions by declaring Local Network entitlements
- Fixed `/desktop` failing with "Cannot determine working directory" after entering and exiting a worktree
- Fixed background agents repeatedly showing "Reconnecting…" every ~52 seconds on macOS while the agents view was open
- Fixed pressing `←` inside `claude attach <id>` exiting to the shell instead of opening the agent view
- Fixed `claude --bg` silently creating an unattachable session when combined with `--print`/`-p`; the conflicting flags are now rejected up front
- Fixed the workflow progress view dropping the earliest agents from the list while the phase counter stayed correct in SDK and desktop-app sessions
- Fixed `.claude/rules/` conditional rules not loading when the target file is reached via a symlinked path
- Fixed Cmd+click not opening URLs in fullscreen mode in Warp on macOS
- Fixed double-click word selection in fullscreen mode to select the entire URL including the scheme
- Fixed plan mode not auto-allowing read-only tool calls when a session starts in plan mode
- Fixed `/branch` deriving its default fork name from the compaction summary instead of the first real prompt
- Improved focus mode: subagents launched in a turn now appear in its activity summary, and completed background notifications fold into a single count
- Improved syntax highlighting accuracy in code blocks, diffs, and file previews by upgrading to highlight.js 11
- Keyboard shortcut hints now show opt/cmd instead of alt/super when connected from a Mac over SSH
- Improved API retry UX: the error reason is now shown after the second attempt, and a status page link replaces the spinner tip when the API is overloaded
- `/login` now opens the sign-in dialog from the `claude agents` view instead of saying it isn't available
- Subagents now treat messages from the agent that launched them as normal task direction; an agent's message is still never treated as the user's approval
- Removed the `/agents` wizard; ask Claude to create or manage subagents, or edit `.claude/agents/` directly

## 2.1.197

- Introducing Claude Sonnet 5: now the default model in Claude Code, with a native 1M-token context window and promotional pricing of $2/$10 per Mtok through August 31. Update to version 2.1.197 for access. https://www.anthropic.com/news/claude-sonnet-5

## 2.1.196

- Added support for organization default models — admins set it in the org console; it shows as "Org default" (or "Role default") in `/model` when you haven't picked one yourself
- Added readable default names for sessions at start, making them easier to identify and message
- Added clickable file attachments in chat — Cmd/Ctrl-click reveals the file in Finder/Explorer
- Security: `claude mcp list`/`get` no longer spawn `.mcp.json` servers that a repo self-approved via a committed `.claude/settings.json`; untrusted workspaces show `⏸ Pending approval`
- Fixed waking a background job permanently deleting its conversation and re-running the original prompt when the transcript probe misread a real transcript; the file is now set aside, never deleted
- Fixed the rate-limit warning flickering off and rate-limit telemetry being over-counted when multiple parallel requests were in flight at the moment a usage limit was hit
- Fixed duplicate recap lines after a background session's turn: a schema-rejected StructuredOutput attempt no longer renders alongside its retry
- Fixed PowerShell `git diff`/`git grep`, `egrep`/`fgrep`, and quoted search patterns containing `|` being reported as failures when they exit 1, matching Bash behavior
- Fixed multiple `claude agents` side panel issues: keyboard focus getting stuck when opening an agent, background jobs losing their subagent types on every open, and sessions showing incorrect status while actively running
- Fixed `claude agents --dangerously-skip-permissions` silently falling back to auto mode instead of showing the bypass disclaimer and applying bypass mode to spawned agents
- Fixed mid-turn crash recovery for Remote sessions — sessions interrupted by a server restart now auto-resume on the next worker
- Fixed sessions moved with `/cd` reappearing in the old directory's resume list after a non-graceful exit when the old path contained special characters
- Fixed `claude plugin validate` skipping local plugins whose source is "." and stopping after the first error class
- Fixed Esc Esc at an idle prompt not opening the rewind menu (regression); use Ctrl+C or Ctrl+X Ctrl+K to stop background agents
- Fixed MCP OAuth requesting the authorization server's full `scopes_supported` catalog when no scope is specified, causing `invalid_scope` failures on GitLab self-hosted and other enterprise IdPs
- Fixed `/context` showing 0 tokens for all tool groups on Bedrock
- Fixed `/deep-research` misreporting verifier failures as "all claims refuted" instead of `unverified`
- Fixed plugin dependency version pins not being honored when the marketplace was added as a local folder path backed by a git repo
- Fixed `claude agents` session status: completed rows no longer flip between "Done" and "Needs your input", stalled agents are now labeled "Needs attention", and results that mention a PR show a clickable link
- Fixed voice dictation swallowing spaces and spuriously starting a recording during very fast typing when voice mode is enabled
- Improved background session reliability: long-running commands and workflows now survive the session's process being stopped, restarted, or updated — including on Windows, where background shells are handed off instead of being killed
- Improved background agents: workers killed by a daemon restart are now automatically resumed from where they left off the next time the agents view opens
- Improved `/code-review` workflow: merged five cleanup finders into one, cutting token usage by roughly 25%
- Reduced per-frame rendering work in the terminal UI by skipping no-op subtree walks during streaming
- The streaming idle watchdog is now on by default for all providers — it aborts and retries when a response stream produces no events for 5 minutes. Set `CLAUDE_ENABLE_STREAM_WATCHDOG=0` to disable.
- Remote Control is now disabled when `ANTHROPIC_BASE_URL` points at a non-Anthropic host, matching the existing behavior under `CLAUDE_CODE_USE_BEDROCK`/`_VERTEX`/`_FOUNDRY`
- Changed opening the agents view from a foreground session to require a single `←` press instead of two, matching the behavior in background sessions

## 2.1.195

- Added `CLAUDE_CODE_DISABLE_MOUSE_CLICKS` to disable mouse click/drag/hover in fullscreen mode while keeping wheel scroll
- Fixed hook matchers with hyphenated identifiers (e.g. `code-reviewer`, `mcp__brave-search`) accidentally substring-matching — they now exact-match. Use `mcp__brave-search__.*` to match all tools from a hyphenated MCP server.
- Fixed voice dictation on macOS capturing silence in long-running sessions after the default input device changes
- Fixed voice dictation auto-submit never firing for languages written without spaces (Japanese, Chinese, Thai)
- Fixed external plugins enabled only by project `.claude/settings.json` not requiring explicit install consent on every loader path
- Fixed `/plugin` Enable/Disable not working when a plugin's `plugin.json` `name` differs from its marketplace entry name
- Fixed background jobs disappearing from `claude agents` or losing data when written by a newer Claude Code version
- Fixed reopening a crashed background task showing a blank screen for up to 5 seconds instead of its restart
- Fixed background agent daemons running unreachable when the control socket fails to start, blocking restarts
- Improved voice mode on Linux: now distinguishes "no microphone" from "SoX not installed" when SoX is present but no audio capture device exists
- Improved `claude agents` completed list to fill available vertical space; on short terminals the header compacts so live sessions stay visible
- Improved Remote session startup with a provisioning checklist while the container starts

## 2.1.193

- Added `autoMode.classifyAllShell` setting to route all Bash/PowerShell commands through the auto-mode classifier instead of only arbitrary-code-execution patterns
- Added auto-mode denial reasons to the transcript, the denial toast, and `/permissions` recent denials
- Added `claude_code.assistant_response` OpenTelemetry log event containing the model's response text. Redacted unless `OTEL_LOG_ASSISTANT_RESPONSES=1`; when that var is unset it follows `OTEL_LOG_USER_PROMPTS`, so deployments that already log prompt content will start receiving response content on upgrade — set `OTEL_LOG_ASSISTANT_RESPONSES=0` to keep prompts-only.
- Added live file path autocomplete to bash mode (`!`)
- Added a startup notice when MCP servers need authentication, pointing at `/mcp`
- Added automatic memory-pressure reaping for idle background shell commands (disable with `CLAUDE_CODE_DISABLE_BG_SHELL_PRESSURE_REAP=1`)
- Fixed `/model` and other client-data-gated UI showing stale/empty state immediately after `/login`
- Fixed backgrounding (←←) spuriously cancelling with "N background tasks would be abandoned" when all running tasks carry over to the new session
- Fixed pinned background agents being re-prompted to "Continue from where you left off" after every auto-update
- Fixed backgrounding the main turn spawning a phantom "general-purpose (resumed)" subagent that re-ran the main conversation
- Fixed agent panel hiding sibling agents when viewing a subagent
- Improved background agents: the launch result no longer instructs Claude to "end your response" — it keeps working on other tasks while the agent runs
- Improved MCP `headersHelper` auth: the helper now re-runs and reconnects automatically when a tool call returns 401/403
- Improved plugin auto-rename: marketplace `renames` maps are now followed automatically, updating your settings to the new name
- Improved `/add-dir` message when the directory is already a working directory

## 2.1.191

- Added `/rewind` support for resuming a conversation from before `/clear` was run
- Fixed scroll position jumping to the bottom while reading earlier output during a streaming response
- Fixed background agents resurrecting after being stopped — stopping an agent from the tasks panel is now permanent
- Fixed `/voice` showing a generic "not available" message when disabled by an organization's policy — it now explains the restriction
- Fixed `/login` URL opening truncated in Windows Terminal when it wraps across lines
- Fixed Cmd+click on links in fullscreen mode for Ghostty over ssh/tmux
- Fixed `claude agents` sending builtin slash commands like `/usage` to background sessions as prompt text instead of showing a hint
- Fixed `claude agents` job rows showing full filesystem paths for pasted images instead of the `[Image #N]` placeholder
- Fixed hooks with comma-separated matchers (e.g. `"Bash,PowerShell"`) silently never firing
- Fixed `/permissions` Recently-denied tab: approving a denial now persists on close instead of being silently discarded
- Fixed the agent panel jumping by one row when scrolling the roster past the overflow cap
- Fixed the welcome splash art overflowing the default 80×24 macOS Terminal window
- Fixed managed settings: `forceRemoteSettingsRefresh` now takes effect when set via MDM or file policy, and the fetch sends `Cache-Control: no-cache` to prevent proxies from serving stale responses
- Improved sandbox network permission dialog: hosts you allow with "Yes" are now remembered for the rest of the session instead of re-prompting on every connection
- Improved MCP server reliability: capability discovery (`tools/list`, `prompts/list`, `resources/list`) now retries transient network errors with short backoff
- Improved MCP OAuth: discovery and token requests now retry once after transient network errors, and headless environments skip the browser popup and go straight to the paste-the-URL prompt
- Improved MCP error messages: HTTP 404 errors now show the URL and point to your MCP config
- Improved vim mode prompt-history search (NORMAL `/`) to hint how to reach slash commands
- Reduced CPU usage during streaming responses by ~37% by coalescing text updates to 100ms
- Reduced long-session memory growth from terminal output cache

## 2.1.190

- Bug fixes and reliability improvements

## 2.1.187

- Added `sandbox.credentials` setting to block sandboxed commands from reading credential files and secret environment variables
- Added org-configured model restrictions to the model picker, `--model`, `/model`, and `ANTHROPIC_MODEL`, with a "restricted by your organization's settings" message when a restricted model is selected
- Added mouse click support to select menus (permission prompts, `/model`, `/config`, etc.) in fullscreen mode
- Fixed `--resume` failing with "No conversation found" when the original `-p` run produced no model turns
- Fixed `--json-schema` and workflow `agent({schema})` structured output: the model can no longer re-call `StructuredOutput` indefinitely after a successful call, and follow-up turns now reliably return structured output
- Fixed remote MCP tool calls that hang with no response for 5 minutes — they now abort with an error instead of blocking indefinitely (override with `CLAUDE_CODE_MCP_TOOL_IDLE_TIMEOUT`)
- Fixed Claude Code Remote sessions taking ~2.7s longer to start after the agent proxy CA system-trust install was added
- Fixed pasted Korean/CJK text turning into mojibake in terminals that deliver paste as per-byte extended-key events
- Fixed `/update` over Remote Control hanging when a startup trust dialog would have shown
- Fixed background jobs in the agents view getting stuck in "working" indefinitely when the agent ended a turn without producing structured output
- Fixed channel connections dropping after navigating to the agents view and back, and after `/bg`, `/tui`, or `/update`
- Fixed agent stop notifications not correctly attributing who stopped the agent, and improved wording ("finished"/"stopped" instead of "came to rest")
- Fixed subagent depth tracking: resumed subagents now restore their original spawn depth, and forked subagents now count toward the depth cap
- Fixed leaked agent worktree registrations: locked `.git/worktrees/` entries from killed agents are now cleaned up automatically
- Fixed Cmd+click not opening URLs in fullscreen mode in Ghostty on macOS
- Fixed `claude --help` not listing the `--bg`/`--background` flag
- Fixed Esc, Ctrl-C, and Ctrl-D not working while `/share` is uploading
- Improved `/install-github-app`: GitHub Actions workflow setup is now optional — you can install just the GitHub App and skip the workflow/secret steps
- Improved `/btw` with ←/→ arrow navigation to step through earlier answers
- Improved `/plugin` to surface plugins you haven't used recently so you can clean them up
- [VSCode] Fixed extension becoming unresponsive when resuming a large session

## 2.1.186

- Added `claude mcp login <name>` and `claude mcp logout <name>` to authenticate MCP servers from the CLI without opening the interactive `/mcp` menu, with `--no-browser` stdin redirect support for completing over SSH
- Added status filtering (press `f`) to the `/workflows` agent detail view
- Added a "Skills" section to the `/plugin` Installed tab
- Added `teammateMode: "iterm2"` setting with a warning when auto mode cannot find the `it2` CLI
- Added "Claude Platform on AWS - refresh credentials" option to `/login` when `awsAuthRefresh` is configured
- `!` bash commands now trigger Claude to respond to the output automatically; set `"respondToBashCommands": false` in settings.json to keep the previous context-only behavior
- Fixed streaming requests failing with "Content block not found" or JSON parse errors after the machine wakes from sleep
- Fixed subagent transcript scroll position bleeding into the main transcript on exit
- Fixed background task previews flashing raw tool names before the agent's plan loaded
- Fixed Chrome tab-group isolation not applying when the in-product permissions gate is off for concurrent CLI sessions
- Fixed background session recaps being duplicated; the agent's own end-of-turn summary now shows as the recap line
- Fixed opening a background session from `claude agents` leaving the previous screen painted behind it
- Fixed `Agent(type)` deny rules and `Agent(x,y)` allowed-types restrictions not being enforced for named subagent spawns
- Fixed Esc and Ctrl+C not responding while background agents are still running after the main turn ends
- Fixed misaligned option numbers in permission prompts when the option text overflows
- Fixed pressing `x` on a finished subagent in the agent panel not dismissing it
- Fixed a misleading "MCP server disconnected" notice for intentionally retired tools when resuming older sessions
- Fixed `/plugin` Installed showing a "more above" indicator when already scrolled to the top
- Fixed `~~strikethrough~~` showing literal tildes in assistant messages instead of rendering as strikethrough
- Fixed `--tools` allowing feature-gated tools to slip through before flags loaded on a cold first launch
- Fixed background job status in `claude agents` showing a stale "needs input" message after replying
- Fixed a dark-theme flash when opening a background session from `claude agents` on a light terminal
- Fixed mouse-selected text staying highlighted after deleting it in `claude agents`
- Fixed session cost not showing for usage-based Enterprise and Team subscribers
- Fixed agent teams: teammates spawned via tmux/pane backends now inherit the leader's `--effort` level
- Fixed Workflow `agent({schema})` subagents looping forever on repeated schema validation failures instead of aborting after 5 attempts
- Improved `claude mcp get` and `claude mcp remove` to suggest the closest configured server name on a typo and truncate long server lists
- Improved memory: the agent is now reminded to compact its `MEMORY.md` index when nearing the size limit
- Improved skill frontmatter: `display-name`, `default-enabled`, `fallback`, and `metadata.*` keys now accept kebab-case, snake_case, and camelCase
- Improved malformed `SKILL.md` YAML frontmatter handling: loads the skill body with empty metadata instead of failing silently
- Changed `CLAUDE_CODE_MAX_RETRIES` to cap at 15; for unattended sessions, use `CLAUDE_CODE_RETRY_WATCHDOG` instead
- Changed background subagents to surface permission prompts in the main session instead of auto-denying; the dialog shows which agent is asking, and Esc denies just that tool
- Changed `/review <pr>` to use the same review engine as `/code-review medium`

## 2.1.185

- The stream-stall hint now reads "Waiting for API response · will retry in …" instead of "No response from API · Retrying in …", and triggers after 20s of silence instead of 10s

## 2.1.183

- Improved auto mode safety: destructive git commands (`git reset --hard`, `git checkout -- .`, `git clean -fd`, `git stash drop`) are now blocked when you didn't ask to discard local work, `git commit --amend` is blocked when the commit wasn't made by the agent this session, and `terraform destroy`/`pulumi destroy`/`cdk destroy` are blocked unless you asked for the specific stack
- Added a warning when the requested model is deprecated or automatically updated to a newer model, shown on stderr in print mode (`-p`) and now also covering models set in agent frontmatter
- Added `attribution.sessionUrl` setting to omit the claude.ai session link from commits and PRs in web and Remote Control sessions
- Added `/config --help` to list all available shorthand keys for `/config key=value`
- Changed `/config` toggle behavior: Enter and Space both change the selected setting, and Esc now saves and closes instead of reverting
- Removed the startup "setup issues" line under the logo — run `/doctor` to see configuration issues or use `--debug`
- Fixed `thinking.disabled.display: Extra inputs are not permitted` 400 errors on subagent spawns and session-title generation for affected configurations
- Fixed WebSearch returning empty results in subagents
- Fixed the terminal cursor being stranded above the prompt after navigating history in vim mode with the native cursor enabled
- Fixed fullscreen TUI corruption (statusline mid-screen, duplicated spinner rows, merged text) in Windows Terminal under heavy nested-subagent load
- Fixed turns silently completing with no visible output when the model returned only a thinking block; Claude now re-prompts once
- Fixed user-level skills appearing multiple times in slash-command autocomplete when multiple plugins are enabled
- Fixed MCP servers requiring authentication exposing auth-stub tools to the model in headless/SDK mode
- Fixed tmux teammate panes failing to launch when the shell has slow rc-file initialization, and keystrokes typed during agent spawn leaking into the new tmux pane instead of the leader prompt
- Fixed background tasks started by a teammate being killed when the teammate finishes a turn
- Fixed scheduled task and webhook trigger deliveries being treated as keyboard input; they now classify as task notifications and can no longer approve a pending action or set the session title in auto mode
- Fixed focus mode showing "Ran N PostToolUse hooks" timing lines under each response

## 2.1.181

- Added `/config key=value` syntax to set any setting from the prompt (e.g. `/config thinking=false`) — works in interactive, `-p`, and Remote Control
- Added `sandbox.allowAppleEvents` opt-in setting that lets sandboxed commands send Apple Events on macOS
- Added `CLAUDE_CLIENT_PRESENCE_FILE` environment variable: point it at a marker file to suppress mobile push notifications while you're at the machine
- Upgraded the bundled Bun runtime to 1.4
- Improved streaming of long paragraphs: text now appears line-by-line instead of waiting for the first line break
- Improved auto-retry: API connection drops mid-thinking now automatically retry instead of showing "Connection closed while thinking"
- Improved the subagent panel: idle subagents auto-hide after 30s, the list caps at 5 rows with scroll hints, and keyboard hints now show in the footer
- Improved the MCP OAuth browser page to match Claude Code's visual style and auto-close on success
- Changed fullscreen mode URL opening to require Cmd+click (macOS) / Ctrl+click, matching native terminal behavior
- Changed the `Improved N memories` line to no longer list individual files outside verbose mode
- Fixed prompt caching not reading on custom `ANTHROPIC_BASE_URL` and on Foundry due to a per-request attestation token changing every turn
- Fixed Write/Edit producing 0-byte or truncated files on network drives and cloud-synced folders
- Fixed `open`, `osascript`, and browser-based auth flows failing with error -600 on macOS by adding the Apple Events entitlement
- Fixed a startup regression (~120ms per launch in fresh environments, introduced in 2.1.169): the first prompt no longer waits for the managed-settings fetch when no MCP servers are configured
- Fixed startup blocking with a blank terminal for up to 15 seconds when the account settings fetch is slow on a degraded network
- Fixed startup crash (`TypeError: Cannot read properties of null`) when `.claude.json` contains corrupted null project entries
- Fixed macOS TUI freezing at session start (Ctrl+C unresponsive) when Spotlight is busy reindexing
- Fixed long-running idle sessions losing their history when another Claude Code process ran the 30-day transcript cleanup
- Fixed foreground subagents spawning unbounded nested chains; they now respect the same 5-level depth limit as background subagents
- Fixed `/recap` and conversation forks using the previous model immediately after a model switch
- Fixed subagent "Thinking" duration showing the parent agent's elapsed time instead of the subagent's own
- Fixed subagents blocked on a nested agent showing a ticking elapsed time instead of "waiting" in the agent panel
- Fixed the API retry indicator ("Retrying in 0s · attempt N/10") staying on screen after the retry succeeded
- Fixed AWS `awsCredentialExport` credentials with a short remaining lifetime causing credential refreshes every minute, and now accepts the JSON shape from `aws configure export-credentials`
- Fixed `claude mcp get`/`list` showing `✓ Connected` when tools/list fails; they now show `! Connected · tools fetch failed` with the error detail
- Fixed `/remote-control` leaving a stale "connecting…" line; it now confirms in the transcript once connected
- Fixed ExitWorktree refusing to remove a clean worktree with "Could not verify worktree state" when bare `git` cannot be resolved on Windows
- Fixed settings changes (such as `/effort` or `/model`) failing with ENOENT when `~/.claude/settings.json` is a relative symlink under a symlinked `~/.claude`
- Fixed IDE selection line numbers in context reminders being off by one (IntelliJ and VS Code)
- Fixed Ctrl+C in fullscreen after a native terminal selection (modifier+drag) overwriting the clipboard with the app's prior selection
- Fixed Ctrl+V showing "No image found in clipboard" instead of pasting when the clipboard contains text
- Fixed agent creation failing with "EEXIST: file already exists" when the agents directory already exists (Windows/OneDrive)
- Fixed AskUserQuestion preview content being cut off at the dialog edge instead of word-wrapping
- Fixed AskUserQuestion multi-select questions silently dropping a typed "Other" free-text answer when submitting
- Fixed `/stats` "Most active day" and daily token chart dates showing one day early in UTC-negative timezones
- Fixed `/copy` and copy-on-select on Linux not detecting a clipboard utility installed after Claude Code started
- Fixed tab-indented code rendering with incorrect indentation in the Write (create-file) preview
- Fixed user prompts queued mid-turn not showing a full-width background highlight in the transcript
- Fixed the activity spinner's pulse dwelling on the wrong glyph size in Ghostty

## 2.1.179

- Fixed mid-stream connection drops: partial responses are now preserved instead of showing a raw error, and the spinner no longer gets stuck at "running tool"
- Fixed mouse-wheel scrolling in WSL2 under Windows Terminal and VS Code (regression in 2.1.172)
- Fixed a sandbox `denyRead`/`allowRead` glob over a large directory tree making the Bash tool description enormous and the session unusable on Linux
- Fixed the feedback survey capturing a single-digit reply as a session rating immediately after a turn completes
- Fixed the welcome screen stacking multiple promotional banners — at most one promo now shows per session
- Fixed Ctrl+O not showing the subagent's transcript when viewing a subagent
- Fixed clicking the prompt input not returning focus from the subagent/footer panel
- Fixed remote session background tasks appearing stuck as "still running" between turns
- Improved plugin loading performance in remote sessions

## 2.1.178

- Agent teams: removed the `TeamCreate` and `TeamDelete` tools. With `CLAUDE_CODE_EXPERIMENTAL_AGENT_TEAMS=1` set, every session now has one implicit team — spawn teammates directly with the Agent tool's `name` parameter, no setup step needed. The `team_name` parameter on the Agent tool is still accepted but ignored.
- Added `Tool(param:value)` syntax for permission rules to match a tool's input parameters (with `*` wildcard), e.g. `Agent(model:opus)` to block Opus subagents
- Skills in nested `.claude/skills` directories now load when working on files there; on a name clash, the nested skill appears as `<dir>:<name>` so both stay available
- Nested `.claude/` directories: the agent, workflow, and output-style closest to the working directory now wins when names collide; project-scope workflow saves now target the closest existing `.claude/workflows/`
- Improved auto mode: subagent spawns are now evaluated by the classifier before launch, closing a gap where a subagent could request a blocked action without review
- Improved `/doctor` with consistent flat tree layout across all sections, clearer section status icons, and highlighted command names
- Improved the skill listing truncation warning to show how many skill descriptions are affected
- Changed the workflow prompt keyword to use a purple shimmer highlight and trigger only on explicit phrases like "run a workflow" or "workflow:", not on any mention of the word
- Improved Remote Control error messages: connection failures now show a persistent red "/rc failed" indicator in the footer, and the "not yet enabled" error now explains whether it's a gate, a check failure, stale entitlement, or org policy
- `/bug` now requires a description before submitting, and no longer uses model-refusal text as the GitHub issue title
- Fixed a crash (out-of-memory) when the CLI inherits a stale websocket/OAuth file-descriptor environment variable from a parent process
- Fixed Claude in Chrome silently failing to connect when the OAuth token belongs to a different account than the Claude Code login
- Fixed nested `.claude/skills` skills with directory-qualified names being blocked by permission prompts in non-interactive runs
- Fixed several subagent issues: viewing a subagent's transcript now shows tool results and live progress, messages sent while it finishes its turn are no longer dropped, and backgrounding a running subagent (ctrl+b) no longer restarts it from scratch
- Fixed `claude agents` workers failing with `401 Invalid bearer token` when the daemon was started from a shell with a custom API gateway via `ANTHROPIC_BASE_URL` and `ANTHROPIC_AUTH_TOKEN`
- Fixed compaction not honoring `--fallback-model`: compaction now falls back to the configured fallback model chain on overload or model-availability errors
- Fixed model requests continuing to fail with auth errors after credentials were refreshed outside the session, due to a stale cached request configuration
- Fixed background sessions created with `/bg` or `←←` after a turn finished showing "Working" forever in the agents list
- Fixed Linux sandbox failing to start when `.claude/skills` or `.claude/hooks` is a symlink
- Fixed `CLAUDE_CODE_PLUGIN_KEEP_MARKETPLACE_ON_FAILURE=1` preventing fresh marketplace installs from cloning
- Fixed MCP server-level specs (`mcp__server`, `mcp__server__*`, `mcp__*`) in subagent `disallowedTools` being silently ignored
- Fixed vim mode undo: `u` now steps through NORMAL/VISUAL-mode commands one at a time instead of merging commands in quick succession into a single undo step
- Fixed statusline links with custom URI schemes (e.g. `vscode://`) not opening when clicked in `claude agents`
- [VSCode] Fixed pressing Esc to dismiss a CJK IME candidate window canceling the running Claude task

## 2.1.176

- Session titles are now generated in the language of your conversation (set the `language` setting to pin a specific language)
- Added `footerLinksRegexes` setting for regex-matched link badges in the footer row, configurable via user or managed settings
- Improved Bedrock credential caching: credentials from `awsCredentialExport` are now cached until their `Expiration` instead of a fixed 1 hour
- Fixed `availableModels` enforcement: alias model picks can no longer be redirected to a blocked model via `ANTHROPIC_DEFAULT_*_MODEL` environment variables, and `/fast` now refuses to toggle when it would switch to a model outside the allowlist
- Fixed auto mode failing on Fable 5 for organizations without Opus 4.8 enabled — the classifier now falls back to the best available Opus model
- Fixed hook `if` conditions for Read/Edit/Write tool paths: documented patterns like `Edit(src/**)`, `Read(~/.ssh/**)`, and `Read(.env)` now match correctly
- Fixed Linux sandbox failing to start when `.claude/settings.json` is a symlink with an absolute target
- Fixed `/copy` and mouse-selection copy not reaching the system clipboard inside tmux over SSH, and tmux paste buffer not loading on versions older than 3.2
- Fixed Remote Control connecting from web/mobile silently switching the session's model
- Fixed Remote Control disconnect notifications showing a bare numeric code instead of a human-readable reason, and connection failures adding a duplicate line to the conversation transcript
- Fixed Remote Control sessions not disconnecting when you sign in to a different account
- Fixed `/cd` and worktree moves leaving the session reporting the previous directory's git branch
- Fixed `claude agents`: pressing back in one window no longer detaches other windows attached to the same session
- Fixed backgrounded sessions showing "Working" forever when `/bg` mid-turn had nothing left to continue
- Fixed background agent search by PR URL: PRs opened during scheduled wakeups or while a job was blocked now appear in `claude agents` search
- Fixed the agents view input showing no text cursor on Windows
- Fixed `claude --bg -cn <name>` not seeding the session name
- Fixed background sessions to neutralize Windows network paths in persisted state before respawn
- Fixed background-session respawn rejecting malformed resume IDs from corrupted state files
- Fixed the Windows background-service daemon not starting when `~/.claude/daemon` has the ReadOnly attribute set
- Fixed cloud sessions failing with "Could not resolve authentication method" when idle for too long before being claimed
- Background sessions now show clearer guidance when a window left open across an auto-update can't submit a reply, and `claude daemon status` explains version-skew behavior

## 2.1.175

- Added `enforceAvailableModels` managed setting — when enabled, the `availableModels` allowlist also constrains the Default model (a Default that would resolve to a disallowed model now falls back to the first allowed model), and user or project settings can no longer widen a managed `availableModels` list

## 2.1.174

- Added `wheelScrollAccelerationEnabled` setting to disable mouse-wheel scroll acceleration in fullscreen mode
- Fixed the `/model` picker hiding the model family that Default resolves to — Opus now appears as its own row on Max/Team Premium/Enterprise plans, Sonnet on Pro/Team plans, and Opus on pay-as-you-go API accounts
- Fixed `/model` picker showing a hardcoded Sonnet version label when `ANTHROPIC_DEFAULT_SONNET_MODEL` pins a different Sonnet
- Fixed the "Fable 5 is now consuming usage credits" banner incorrectly showing for enterprise accounts with usage-based billing
- Fixed Bedrock GovCloud regions (`us-gov-*`) deriving the wrong inference profile prefix (`global` instead of `us-gov`), causing 400 errors on derived model IDs
- Fixed background sessions inheriting another session's `ANTHROPIC_*` provider env (gateway URL, custom headers, `/model` aliases) from the shell that started the background daemon
- Fixed a 1-2 second pause when exiting Claude Code shortly after a shell command was interrupted or killed on macOS and Linux
- Fixed git commit co-author attribution showing an incorrect model name for some models
- Fixed the `/advisor` dialog pre-selecting a saved advisor model that is blocked by the `availableModels` allowlist
- Fixed skill hot-reload re-sending the entire skill listing when a single skill changed; only changed skills are now re-announced
- Fixed Workflow tool `agent()` subagents missing per-agent attribution headers
- [VSCode] Added usage attribution to the Account & usage dialog (`/usage`) showing cache misses, long context, subagents, and per-skill/agent/plugin/MCP breakdowns over the last 24h or 7d
- Fixed pre-warmed background workers failing with "Could not resolve authentication method" when claimed after sitting idle

## 2.1.173

- Fixed Fable 5 model names with a `[1m]` suffix not being normalized — Fable 5 includes 1M context by default, so the suffix is now stripped automatically
- Fixed a spurious "sandbox dependencies missing" startup warning on Windows when sandbox was enabled in settings

## 2.1.172

- Sub-agents can now spawn their own sub-agents (up to 5 levels deep)
- Amazon Bedrock now reads the AWS region from `~/.aws` config files when `AWS_REGION` isn't set, matching AWS SDK precedence; `/status` shows where the region came from
- Added a search bar when browsing a marketplace's plugins in `/plugin`
- Added `model` attribute to the `claude_code.lines_of_code.count` OTEL metric
- Fixed sessions using 1M context without usage credits getting permanently stuck — the session now automatically compacts back under the standard context limit
- Fixed a repeating "an image in the conversation could not be processed and was removed" error when the conversation contained multiple images
- Fixed the agents view keeping a session under Working with a busy spinner for up to 30 seconds after the worker replied
- Fixed background agents potentially reading another directory's project settings (`.mcp.json` approvals, trust) when dispatched onto a pre-warmed worker
- Fixed background-session attach failing with EAUTH for sessions started on an older version after the daemon auto-updated
- Fixed a background sub-agent staying stuck as "active" in the agent panel after a nested agent it spawned was stopped
- Fixed `/model` suggestions in the `claude agents` dispatch input rendering with a misleading slash prefix and showing models disabled for your org
- Fixed `availableModels` restrictions not being applied to subagent model overrides, the agent dispatch model picker, and the advisor model
- Fixed `availableModels` allowlists hiding the `/model` picker's Opus and Sonnet 1M rows when entries use version-specific IDs like `claude-opus-4-8`
- Fixed the `/model` picker on Bedrock offering models the provider doesn't serve — selecting one silently switched the session model and lit the selection marker on multiple rows
- Fixed model IDs getting a doubled 1M-context suffix (e.g. `[1M][1m]`) when `ANTHROPIC_DEFAULT_OPUS_MODEL` already includes one
- Fixed `opusplan` model setting not shipping with 1M context in plan mode for entitled users; the `opusplan[1m]` workaround now also correctly switches to Opus in plan mode
- Fixed `WebFetch(domain:*.example.com)` wildcard domain rules never matching subdomains in allow, deny, and ask position, and file permission rules with mid-pattern wildcards (e.g. `Read(secrets-*/config.json)`) being rejected at startup
- Fixed up-arrow prompt history showing the main agent's prompts while a subagent's chat tab is open
- Fixed memory recall not finding mounted team memory stores (`CLAUDE_MEMORY_STORES`) in remote sessions
- Fixed workflow validation rejecting scripts whose prompt strings or comments merely mention `Date.now()`/`Math.random()`
- Disable mouse tracking on Windows consoles that don't fully support it
- Fixed the `/plugin` marketplace list losing its cursor after backing out of a long plugin list, and Esc from the plugin browser returning to the wrong tab
- Improved performance in long conversations by removing redundant message normalization and avoiding full message-history transforms when streaming tool-use state is unchanged
- Reduced idle CPU usage: `/goal` status chip no longer re-renders the terminal at 5 Hz while idle, and fewer UI re-renders while subagents run in parallel
- Improved Claude in Chrome tool loading: browser tools now load in a single batched call instead of one per tool
- Improved the non-interactive Usage Policy refusal message to suggest starting a new session or changing your model
- `/code-review` now keeps the `ultra` option visible when you're not signed in to claude.ai, with an explanation that the cloud review requires a claude.ai account
- Shortened the Remote Control footer indicator to "/rc active" and hid it on narrow terminals
- Stopped promoting `/loop` in remote sessions, where pending loops don't keep the container alive
- [VSCode] Fixed PowerShell tool calls rendering as raw JSON instead of a proper command display and permission dialog, and stripped ANSI escape codes from displayed shell output

## 2.1.170

- Introducing Claude Fable 5: a Mythos-class model that we’ve made safe for general use. Fable’s capabilities exceed those of any model we’ve ever made generally available. Update to version 2.1.170 for access. https://www.anthropic.com/news/claude-fable-5-mythos-5
- Fixed sessions not saving transcripts (and not appearing in --resume) when launched from the VS Code integrated terminal or any shell that inherited Claude Code environment variables.

## 2.1.169

- Added `--safe-mode` flag (and `CLAUDE_CODE_SAFE_MODE`) to start Claude Code with all customizations (CLAUDE.md, plugins, skills, hooks, MCP servers) disabled for troubleshooting
- Added `/cd` command to move a session to a new working directory without breaking the prompt cache mid-session
- Added a `disableBundledSkills` setting and `CLAUDE_CODE_DISABLE_BUNDLED_SKILLS` environment variable to hide bundled skills, workflows, and built-in slash commands from the model
- Fixed Up/Down arrows jumping to command history past the wrapped rows of a long input line — they now move through each visual row first, and history recall enters at the near edge
- Fixed enterprise managed MCP policies (`allowedMcpServers`/`deniedMcpServers`) not being enforced on reconnect, IDE-typed configs, `--mcp-config` servers during the first session after install, or before remote settings loaded; also fixed slow cold starts for orgs without remote settings
- Fixed a ~30-50ms UI stall at the start of each turn for macOS users logged in with claude.ai credentials
- Fixed `claude -p` being slow or appearing to hang on Windows while waiting for the slash-command/skill scan (regression in 2.1.161)
- Fixed Remote Control getting stuck on "reconnecting" after resuming a session when an OAuth token refresh happened at the same time
- Fixed Git Credential Manager's "Connect to GitHub" popup appearing on Windows at startup when background git commands ran without cached credentials
- Fixed footer hints (e.g. "esc to interrupt") not showing for users with a custom statusline
- Fixed stale permission and dialog prompts reappearing every time you reattached to a remote session whose worker had died while waiting on them
- Fixed `claude agents --json` omitting blocked and just-dispatched background sessions; added `--all` to include completed sessions, plus new `id` and `state` fields
- Fixed agents view leaving a stale/garbled frame after navigating back from an agent on WSL in Windows Terminal
- Fixed background agents ignoring project-level settings `env` values (e.g. `ANTHROPIC_MODEL`) when dispatched onto a pre-warmed worker
- Fixed MCPB plugin cache being spuriously invalidated on Windows, causing unnecessary re-extraction
- Fixed plugin `.in_use` PID lock files accumulating without bound; stale markers from crashed sessions are now swept once per day
- Fixed untrusted project settings being able to set OTEL client-certificate paths without trust confirmation
- `/workflows` now opens immediately even while a turn is in progress
- Improved `TaskCreate` reliability: malformed inputs are repaired automatically and validation errors for unloaded tools include the schema
- Improved the error message shown when your organization has disabled API key authentication, with guidance based on where the active API key comes from
- Reduced CPU usage while responses stream and during spinner animations
- Restored a default 5-minute idle timeout on Vertex/Foundry so a stalled stream aborts instead of hanging indefinitely; set `API_FORCE_IDLE_TIMEOUT=0` to opt out
- Remote-managed settings with an invalid entry now apply their remaining valid policies and surface the validation error, instead of silently dropping the whole payload
- Background sessions now preserve `--ide`, `--chrome`, `--bare`, `--remote-control`, and other flags across retire→wake, and respawn state validation was hardened
- Background sessions are now told that shared-checkout edits are blocked until they enter a worktree, avoiding a wasted rejected edit before `EnterWorktree`
- The "CLAUDE.md is too long" warning threshold now scales with the model's context window
- Auto-updater on Windows now stops retrying within a session once `claude.exe` is held by another process
- Improved color contrast for skill tags in the slash-command menu
- Promo credit claims for Apple/Google-billed subscribers without a payment method now explain where to add one
- Added a tip suggesting `claude agents` when running multiple concurrent sessions

## 2.1.168

- Bug fixes and reliability improvements

## 2.1.167

- Bug fixes and reliability improvements

## 2.1.166

- Added `fallbackModel` setting to configure up to three fallback models tried in order when the primary model is overloaded or unavailable; `--fallback-model` now also applies to interactive sessions
- Added glob pattern support in deny rule tool-name position (`"*"` denies all tools); allow rules reject non-MCP globs, and unknown tool names in deny rules warn at startup
- Hardened cross-session messaging: messages relayed via `SendMessage` from other Claude sessions no longer carry user authority — receivers refuse relayed permission requests, and auto mode blocks them
- `MAX_THINKING_TOKENS=0`, `--thinking disabled`, and the per-model thinking toggle now disable thinking on models that think by default via the Claude API (3P providers unchanged)
- Claude Code now retries a turn once on the fallback model when the API rejects an unexpected non-retryable error; auth, rate-limit, request-size, and transport errors still surface immediately
- `claude update` now announces the target version before downloading instead of going silent
- `claude agents`: typing a URL into the list now filters to the session whose first prompt contained it
- Fixed a recurring "image could not be processed" error and extra token usage when an unprocessable image was sent in a session
- Fixed remote sessions becoming permanently stuck when a brief backend disruption occurred during worker registration at startup
- Fixed flickering in JetBrains IDE terminals (IntelliJ, PyCharm, WebStorm, etc.) on 2026.1+ by enabling synchronized output
- Fixed Shift+non-ASCII characters (e.g. Shift+ä → Ä) being dropped in terminals using the Kitty keyboard protocol (WezTerm, Ghostty, kitty)
- Fixed PowerShell command validation occasionally hanging far past its time budget on Windows when a killed process's children held its output pipes
- Fixed orphaned `claude --bg-pty-host` processes spinning at 100% CPU after the daemon dies while connected on macOS
- Fixed voice mode requiring `/login` to clear a stale auth check after toggling `/voice`
- Fixed managed settings with an invalid entry silently disabling enforcement of their remaining valid policies
- Fixed managed-settings `allowedMcpServers`/`deniedMcpServers` predicates not matching when they use `${VAR}` references
- Fixed background agent sessions that entered a git worktree crash-looping with "No conversation found" when reopened from `claude agents`
- Fixed duplicated thinking text in the Ctrl+O transcript view while streaming
- Fixed `/doctor` showing a contradictory failed "Not inside a remote session" check when run inside a remote session
- Fixed the cursor sticking at the end of the first line when typing a multiline prompt in the `claude agents` dispatch and reply inputs
- Fixed blank lines appearing between background agent rows in the task list on terminals without Unicode support

## 2.1.165

- Bug fixes and reliability improvements

## 2.1.163

- Added `requiredMinimumVersion` and `requiredMaximumVersion` managed settings — Claude Code refuses to start if its version is outside the allowed range and directs the user to an approved version
- Added `/plugin list` command to list installed plugins, with `--enabled`/`--disabled` filters
- Added a "c to copy" shortcut to `/btw` that copies the raw markdown answer to the clipboard, preserving formatting when pasted elsewhere
- Hooks: Stop and SubagentStop hooks can now return `hookSpecificOutput.additionalContext` to give Claude feedback and keep the turn going without being labeled a hook error
- Skills: added `\$` escape syntax to include a literal `$` before a digit in command bodies
- stdio MCP servers now receive the same `CLAUDE_CODE_SESSION_ID` as hooks/Bash on `--resume`
- Fixed `claude -p` hanging forever after its final result when a backgrounded command never exits — background shells are now stopped ~5s after the result once stdin closes
- Fixed `claude -p` failing with "ANTHROPIC_API_KEY required" on Bedrock/Vertex/Foundry when `CI=true` and no Anthropic API key is set
- Fixed bash commands failing under bazel and EDR-protected Go workflows: `$TMPDIR` was overridden to `/tmp/claude-{uid}` for all commands instead of only sandboxed ones (regression in 2.1.154)
- Fixed Bash commands failing on Windows with "EEXIST: file already exists" on the session-env directory when it has the read-only attribute or is inside OneDrive
- Fixed org-managed permission rules not applying for the entire session when the managed settings fetch completed during startup on a fresh config directory
- Fixed background sessions in `claude agents` losing their running background tasks when reattached after a Claude Code update
- Fixed terminal misalignment and a multi-second hang when exiting the agent view by pressing Esc
- Fixed clicking Stop on a background-task chip in the desktop app not clearing the chip when the underlying process was already gone
- Fixed keyboard input becoming permanently unresponsive after a paste operation whose end marker is dropped by the terminal
- Fixed hook `if: "Bash(...)"` conditions firing on every Bash command containing `$()` or `$VAR`; the pattern now matches against commands inside subshells and backticks too
- Fixed deny rules on home-directory paths (e.g. `Read(~/Desktop/**)`) not blocking Bash commands that reference the path via `$HOME`
- Fixed a stray "(no content)" line left in the transcript after closing panel dialogs like /mcp and /plugins
- Background agent sessions now update to a new Claude Code version in the background, so opening a session after an update no longer waits on a cold restart
- Clearer descriptions for built-in commands and skills in the / menu
- The subscription-switch suggestion now shows in the startup announcement slot instead of a toast
- `claude agents` dispatching from the state-grouped view now starts the session in the directory the agent view was opened from

## 2.1.162

- `claude agents --json` now includes `waitingFor` showing what a waiting session is blocked on (e.g. permission prompt)
- `--tools`: explicitly listing Grep/Glob now provides the dedicated search tools on native builds with embedded search (previously these names were silently ignored)
- `/effort` now confirms when your chosen level will persist as the default for new sessions
- Clicking a slash command in the autocomplete menu now fills it into your prompt instead of running it immediately; press Enter to run
- Remote Control now shows as a persistent footer pill (with a link to the session) instead of a startup message
- Renamed Windsurf to Devin Desktop in the `/ide` menu, `/terminal-setup`, and `/scroll-speed`, following the editor's rebrand
- Fixed a silent startup hang when the config directory is read-only or unwritable — Claude Code now starts with in-memory config and surfaces startup errors instead of showing a blank screen
- Fixed WebFetch permission rules not being applied to built-in preapproved domains; explicit `WebFetch(domain:...)` deny/ask/allow rules now take precedence over the preapproved-host auto-allow
- Fixed Windows permission rules never matching when spelled with backslashes (`~\`, `\\server\share`) or case-variant paths, and Read deny rules not hiding files from Glob/Grep results
- Fixed an interrupt (Esc) sent at the very start of a turn being silently dropped in stream-json/SDK sessions, leaving the turn running with no "Interrupted" feedback
- Fixed API 400 `no low surrogate in string` errors for classifier side-queries and MCP server descriptions containing emoji near a truncation boundary
- Fixed MCP per-server `timeout` config values below 1000 ms being floored to a 1-second watchdog that aborted every tool call; sub-1000 ms values are now ignored (falling back to `MCP_TOOL_TIMEOUT` or default), and `claude mcp get` annotates them accordingly
- Fixed the LSP tool's `workspaceSymbol` operation returning no results; it now accepts a `query` parameter and passes it to the language server
- Fixed `claude agents` cutting live status text (tool args, replies, prompts, exec output) at 60–120 columns on wide terminals; the status detail now uses the full terminal width
- Fixed `claude agents` truncating long session names at 40 columns; the name column now grows with terminal width
- Fixed `claude agents` attach occasionally bouncing straight back to the session list on the first try after a background-service restart
- Fixed `claude agents` Ctrl+V image paste doing nothing in the dispatch input and the session reply box; pasting with no image now shows a hint
- Fixed backgrounding a session with ← silently losing the conversation when the background service cannot start; the session stays in the list as a failed row you can wake with Enter
- Fixed replies from the agents view that fail to send being lost; they are now queued for delivery on the next session start
- Fixed cross-session messaging (`SendMessage`) silently breaking when `CLAUDE_CODE_TMPDIR` or `$TMPDIR` points at a deep directory
- Fixed opening a running background session from `claude agents` stalling for 5 seconds before attaching
- Quieter startup: notices group by severity, and session info and announcements share a single line per launch
- Startup warnings rewritten to be shorter and clearer, each with a concrete fix
- Launch-prompt warnings (deep link/pre-filled prompt) now stay pinned below the input until you act instead of scrolling away
- Failed turns now show a compact warning line instead of a multi-line red error block
- Improved background service startup and `claude update` verification to wait out endpoint-security scanning of new binaries instead of failing after 5 seconds
- Background dispatch spawn failures now report the error class name when no errno is available
- Removed the "Claude in Chrome enabled" and "marketplace installed" startup messages; model auto-updates and the team-onboarding tip now show as quiet notices under the logo

## 2.1.161

- `OTEL_RESOURCE_ATTRIBUTES` values are now included as labels on metric datapoints, so you can slice usage metrics by custom dimensions like team or repo
- `claude agents` rows now show `done/total` before the detail when work is fanned out; peek shows the longest-running item
- `/mcp` now collapses claude.ai connectors you've never signed in to behind a "Show unused connectors" row
- Parallel tool calls: a failed Bash command no longer cancels other calls in the same batch — each tool returns its own result independently
- Fullscreen mode: clipboard now uses `wl-copy`/`xclip`/`xsel` on Linux when available, copies to both the clipboard and PRIMARY selection for middle-click paste, and the "hold {key} for native selection" hint now shows the correct key per terminal
- Fixed the `/effort` dialog, workflow animations, and prompt keyword shimmer not honoring the "Reduce motion" setting
- Fixed `forceLoginOrgUUID`/`forceLoginMethod` managed-settings policies blocking third-party provider sessions (Bedrock, Vertex, Foundry, Mantle) alongside the org pin (regression in 2.1.146)
- Fixed background subagent output corrupting `claude -p` stdout when using `--output-format text` or `json`
- Fixed `/usage-credits` starting a re-login for Team and Enterprise admins instead of pointing to the organization's usage settings page
- Fixed `/autofix-pr` reporting "cannot run on the default branch" when the session is inside a git worktree or another repository
- Fixed `--resume` picker not showing sessions from the current directory when it isn't a git worktree (e.g., jj workspaces)
- Fixed Windows hooks that invoke bash explicitly (e.g., `/usr/bin/bash script.sh`) failing with "command not found" or "cannot execute binary file"
- Fixed OpenTelemetry log events (`user_prompt`, `api_request`, `tool_result`, `tool_decision`) being silently dropped when emitted before telemetry initialization completed
- Fixed `claude mcp` list/get/add printing secrets to the terminal: `${VAR}` references are no longer expanded, and credential headers and URL secrets are redacted
- Fixed Workflow agents spawned with `isolation: "worktree"` in background sessions being blocked from editing files inside their own worktree
- Fixed background sessions dispatched from `claude agents` booting on a stale model from the daemon's environment instead of the model in `settings.json`
- Fixed a potential crash when rendering Write tool results after resuming a session
- Fixed completed subagents getting stuck showing as running when an error occurs while finalizing their result
- Fixed `EADDRINUSE` errors from tools that bind Unix sockets under `$TMPDIR` when `CLAUDE_CODE_TMPDIR` is set to a deep path
- Improved terminal rendering performance by stabilizing the layout engine's JIT compilation profile
- Improved rendering performance for large file writes
- [VSCode] Added a tip suggesting disabling terminal GPU acceleration (or running `/terminal-setup`) to fix garbled glyphs

## 2.1.160

- Added a prompt before writing to shell startup files (`.zshenv`, `.zlogin`, `.bash_login`) and `~/.config/git/`, which could otherwise lead to unintended command execution
- `acceptEdits` mode now prompts before writing build-tool config files that grant code execution (`.npmrc`, `.yarnrc*`, `bunfig.toml`, `.bazelrc`, `.pre-commit-config.yaml`, `.devcontainer/`, etc.)
- Edit no longer requires a separate Read after viewing a file with `grep`: single-file `grep`/`egrep`/`fgrep` commands now satisfy the read-before-edit check
- Fixed copy-on-select not writing to the Windows clipboard on WSL — now uses PowerShell interop instead of OSC 52, which terminals like MobaXterm don't support
- Fixed restoring a completed session from `claude agents` dropping chat history and re-running the original prompt
- Fixed background sessions re-attached after overnight retire losing their conversation and re-running the original prompt
- Fixed `claude --bg` occasionally failing with "socket missing" when the background daemon was cold-starting on a loaded machine
- Fixed an issue on Windows where the directory a background session was started in could not be deleted after `claude rm` until the background daemon exited
- Fixed background agents that resumed work being shown under Completed in the agents list
- Fixed `claude agents` freezing for several seconds when returning to the session list due to the auto-updater re-checking on every exit
- Fixed Esc, arrow keys, and typing becoming unresponsive on Windows when attached to a background session or in the agent view while the host is under heavy CPU load
- Fixed background agents emitting terminal sync-output markers to terminals that don't support them (Apple Terminal, tmux), causing render artifacts when entering a running agent
- Fixed mouse wheel scrolling prompt history instead of the transcript right after opening a session from the agents list
- Fixed CJK IME composition appearing at the bottom-left of the screen instead of at the input caret in the `claude agents` view
- Fixed valid `file:///C:/...` links being rewritten to a broken path on Windows terminals with hyperlink support
- Fixed voice mode failing to connect when the project directory or branch name contains non-ASCII or special characters
- Fixed the auto mode unavailability message on third-party providers (Bedrock/Vertex/Foundry) to point to the `CLAUDE_CODE_ENABLE_AUTO_MODE` opt-in instead of incorrectly blaming the model
- Fixed `/effort ultracode` incorrectly blaming the dynamic workflows setting when the model cannot run xhigh; ultracode is no longer offered on models that do not support it
- Fixed model-not-found errors suggesting `--model` when running via the SDK or other hosts where the CLI flag doesn't apply
- Fixed Claude's past replies disappearing from scrollback when resuming a brief mode session with brief mode turned off
- Fixed vim mode `p` pasting on the line below instead of at the cursor when the register was yanked with `v$`
- Improved performance of opening recently-inactive background agent sessions in `claude agents`
- Improved auto mode classifier latency by reducing reasoning on routine actions, lowering the chance of "could not evaluate this action" blocks
- Improved background-session teardown (`claude rm`/`stop`, idle reap) to send SIGTERM to running shell subprocesses before SIGKILL, so cleanup handlers run
- Removed `CLAUDE_CODE_OPUS_4_6_FAST_MODE_OVERRIDE`; the environment variable is now a no-op
- Removed the JetBrains plugin install suggestion from startup
- Renamed the dynamic-workflow trigger keyword from `workflow` to `ultracode`. The word "workflow" no longer triggers a run; asking for one in your own words still works. The trigger keyword is highlighted in violet in the prompt input

## 2.1.159

- Internal infrastructure improvements (no user-facing changes)

## 2.1.158

- Auto mode is now available on Bedrock, Vertex, and Foundry for Opus 4.7 and Opus 4.8. Opt in by setting `CLAUDE_CODE_ENABLE_AUTO_MODE=1`

## 2.1.157

- Plugins in `.claude/skills` directories are now automatically loaded, no marketplace required
- Added `claude plugin init <name>` to scaffold a new plugin in `.claude/skills`
- Added autocomplete for `/plugin` arguments: subcommands, installed plugin names, and plugins from known marketplaces
- `claude agents`: the `agent` field in `settings.json` is now honored for dispatched sessions, with `--agent <name>` to override it
- `EnterWorktree` can now switch between Claude-managed worktrees mid-session
- `tool_decision` telemetry events now include `tool_parameters` (bash commands, MCP/skill names) when `OTEL_LOG_TOOL_DETAILS=1`
- Worktrees managed by Claude are now left unlocked when the agent finishes, so `git worktree remove`/`prune` can clean them up
- Fixed unprocessable images (zero-byte, corrupt) attached via paste, MCP, or dialog crashing the request instead of becoming a text placeholder
- Fixed sandbox network permission prompts appearing in auto and bypass-permissions mode when using the desktop app, IDE extensions, or SDK
- Fixed `claude agents` completed sessions not retiring when an idle subagent was still parked or had leaked a backgrounded shell
- Fixed `claude agents` pressing Esc not cancelling a slow "opening…", leaving the list unresponsive
- Fixed background agent worktrees under `.claude/worktrees/` being orphaned after the 30-day job retention sweep
- Fixed background sessions re-attached after a sleep/wake not telling the model the correct date
- Fixed copy-on-select in `claude agents` not reaching the system clipboard inside tmux with `set-clipboard on` (regression in 2.1.153)
- Fixed `--resume` not reporting background subagents that were running when the previous Claude Code process exited
- Fixed the `--resume` session picker leaving its contents on the terminal after exiting in fullscreen mode
- Fixed `--worktree` and `--worktree --tmux` returning to the canonical repo root instead of the current linked worktree
- Fixed the `/model` picker showing an incorrect "Newer version available" hint when the selected model is already the newest in its family; the pinned-model row now shows the model's description instead of its raw ID
- Fixed literal markdown markers (backticks, asterisks) appearing in the in-progress message text in fullscreen mode
- Fixed the terminal freezing after approving the managed-settings security dialog at startup
- Fixed a rare duplicate line appearing in scrollback after the terminal UI redraws
- Fixed right-click paste duplicating the clipboard in the VS Code, Cursor, and Windsurf integrated terminals
- WSL: fixed image paste (`alt+v` keybinding), screenshot paste on Windows 11, and added support for dragging images from Windows Explorer
- Improved performance of long and resumed conversations by eliminating redundant message-rendering recomputations
- `/terminal-setup` now disables GPU acceleration in VS Code/Cursor/Windsurf integrated terminals to prevent garbled-text rendering
- The Feature of the Week credit-claim status now appears as a notification in the status area instead of a line above the prompt
- `claude agents`: slash-command autocomplete in the dispatch input now matches substrings
- Removed the "bash commands will be sandboxed" startup banner — sandbox status still shows in `/status` and when a command is blocked
- Removed the "/ide for …" startup hint toast
- [IDE] Fixed clicking Stop while a background subagent is running not actually stopping it
- [VSCode] Fixed the fast mode indicator not appearing on Opus 4.8
- Pressing backspace right after a workflow trigger keyword now dismisses the workflow request (same as alt+w) instead of deleting a character
- Added a "Workflow keyword trigger" setting in /config to stop the word "workflow" in a prompt from triggering a dynamic workflow

## 2.1.156

- Fixed an issue when using Opus 4.8 where thinking blocks were modified, leading to API errors.

## 2.1.154

- Opus 4.8 is here! Now defaults to high effort · /effort xhigh for your hardest tasks
- Introducing dynamic workflows: ask Claude to create a workflow and it orchestrates work across tens to hundreds of agents in the background, so you can take on larger, more complex tasks. Run `/workflows` to view your runs
- Fast mode on Opus 4.8 is now available at a fraction of its previous cost: 2x the standard rate for 2.5x the speed
- The lean system prompt is now the default for all models except Haiku, Sonnet, and Opus 4.7 and earlier
- Claude now reserves the multiple-choice question prompt for decisions it genuinely cannot make itself, instead of asking when it already has enough context to proceed
- `/simplify` now runs a cleanup-only review (reuse, simplification, efficiency, altitude) and applies the fixes, instead of running the full `/code-review --fix` bug-hunting review
- Renamed the `/effort` slider labels from "Speed"/"Intelligence" to "Faster"/"Smarter" for clarity
- `claude agents`: type `! <command>` to run a shell command as a background session you can attach to and detach from. Also available as `claude --bg --exec '<command>'`
- `claude agents`: `/logout` now signs you out instead of being sent to a background session
- `←←` to open the agents view now works on Bedrock, Vertex, Foundry, and with telemetry disabled
- Claude in Chrome: pick which connected browser to use via `/chrome` → "Select browser…", or in-chat when a browser action runs with multiple connected
- Plugins can now declare `defaultEnabled: false` in `plugin.json` or a marketplace entry; enable them with `/plugin` or `claude plugin enable`. Dependencies of enabled plugins are still enabled automatically
- The `/plugin` Discover tab now pins plugins whose relevance signals match the current directory with a "suggested for this directory" annotation
- Streaming tool execution is now always enabled, including when telemetry is disabled or on Bedrock/Vertex/Foundry (previously behind a feature flag)
- Stdio MCP server subprocesses now receive `CLAUDE_CODE_SESSION_ID` and `CLAUDECODE=1` in their environment
- `claude mcp list`/`get` now show unapproved `.mcp.json` servers as `⏸ Pending approval` instead of auto-approving and connecting when output is piped
- `/remote-control` autocomplete now shows "Disconnect Remote Control" when Remote Control is already active
- Added Claude Opus 4.8 support and 4.7 → 4.8 migration guidance to the `/claude-api` skill
- Deprecated `CLAUDE_CODE_OPUS_4_6_FAST_MODE_OVERRIDE` (will be removed on 06/01). To use fast mode on Opus 4.6, switch with `/model claude-opus-4-6[1m]` and then `/fast on`
- Improved the auto-mode classifier's detection of data exfiltration, particularly bulk transfers of repository contents
- Fixed `rm -rf $HOME` not being blocked as a dangerous path when `HOME` has a trailing slash
- Fixed `$TMPDIR` resolving to different directories in sandboxed vs unsandboxed Bash commands within the same session
- Fixed unreadable highlighted-row text in `claude agents` when the Claude Code theme doesn't match the terminal background
- Fixed background-agent completion notifications triggering premature "out of context" behavior on some 1M-context models
- Fixed background-session classifier losing the user's goal when a scheduled `/command` fires
- Fixed pinned background sessions respawning every minute after a Claude Code update, causing repeated agent-start notifications and process churn at idle
- Fixed background sessions stuck at "blocked", "running", or "working" not retiring after the idle grace period
- Fixed subagents in background sessions bypassing the worktree-isolation guard and writing to the shared checkout
- Fixed orphaned `claude --bg-pty-host` processes spinning at 100% CPU after the daemon exits on macOS
- Fixed number key shortcuts not working for options shown below the divider in option dialogs
- Fixed `worktree.baseRef: "head"` resolving to the main checkout's HEAD instead of the current worktree's HEAD when spawning subagents or calling `EnterWorktree` from inside a linked worktree
- Fixed a stray leading space on wrapped lines when the previous line ended exactly at the terminal width
- Fixed intermittent terminal rendering corruption in VS Code by capping the number of distinct colors the thinking spinner produces
- Fixed plan file names including `[Image #N]` / `[Pasted text #N]` placeholders when a plan-mode prompt starts with pasted images or text
- Fixed a phantom expand/click affordance on colored tool output: short ANSI-colored lines that fit on screen no longer show a "ctrl+o to expand" hint
- Fixed a single invalid `allowedMcpServers`/`deniedMcpServers` entry in managed settings discarding all managed-settings policy; the bad entry is now dropped with a `claude doctor` warning
- Fixed API 400 errors on models that don't support the effort parameter when `CLAUDE_CODE_ALWAYS_ENABLE_EFFORT` is set
- Windows: Fixed update failures caused by `claude.exe` being in use showing a generic error instead of telling you to close other sessions and retry
- Removed the stale "& for background" hint from the shortcuts help panel
- [VSCode] Auto mode no longer requires the bypass-permissions setting to appear in the mode picker, and a dismissable notice on the new-session screen explains auto mode the first time it's active
- Fixed the task panel below the prompt showing a stray unselectable "main" row when only a workflow is running
- Fixed /mcp tools list and tool detail rendering when MCP servers have long or multi-line tool names or long descriptions
- Fixed the /model picker not showing fast mode pricing on the Default option for API (pay-as-you-go) users when fast mode is on
- Fixed auto mode incorrectly blocking actions with "could not evaluate this action" when the safety classifier ran out of output tokens while reasoning

## 2.1.153

- Added `skipLfs` option to `github`/`git` plugin marketplace sources to skip Git LFS downloads during clone and update
- Claude Code now shows a one-time notice when your npm global install can't auto-update; `/doctor` lists the fixes
- Status line commands now receive `COLUMNS` and `LINES` environment variables so scripts can size output to the terminal width
- `claude agents`: autocomplete in the dispatch input now suggests native slash commands and bundled skills, not just project skills
- `claude agents`: PR column now shows `PR #N` for a single PR or `N PRs` for multiple
- `claude doctor` now shows the result of your last update attempt
- Combined the separate "needs authentication" startup notifications for MCP servers and connectors into a single message
- macOS: background agents now appear as "Claude Code" in Privacy & Security and keep their permission grants across upgrades
- Fixed stateful MCP servers without the optional GET SSE stream reconnect-looping on `tools/list` (regression in v2.1.147)
- Fixed a regression where a custom API gateway could receive the user's Anthropic OAuth credential instead of the gateway's own token
- Fixed subagent (Agent tool) frontmatter MCP servers ignoring `--strict-mcp-config`, `--bare`, remote mode, enterprise managed MCP config, and managed-settings MCP server allow/deny policies
- `--strict-mcp-config` no longer strips inline `mcpServers` from explicitly-passed agent definitions (`--agents` / SDK `agents`), and blocked subagent MCP servers now surface a visible warning
- Fixed the Windows PowerShell installer reporting "Installation complete!" when installation actually failed
- Fixed `claude update` installing the latest version instead of the configured release channel's version for npm installations
- Fixed excessive memory usage (multiple GB) when resuming a session by transcript file path on machines with many stored sessions
- Fixed `claude agents` and `claude --bg` running on a stale daemon started before binary-takeover support, even after upgrading
- Fixed a hang where the CLI could fail to exit when stdin was closed without EOF in stream-json mode, leaving a stale session marker behind
- Fixed malformed `file://` links in Claude's responses not being clickable in the terminal
- Fixed `claude --help` rendering unwrapped output on terminals narrower than 92 columns
- Fixed MCP tool progress notifications not rendering in the collapsed tool view
- Fixed `Agent` tool with `subagent_type: 'claude'` running in an undocumented temporary worktree, which could silently discard outputs written to gitignored paths
- `/bg` while Claude is responding now continues the response in the background session instead of dropping it
- Fixed `/btw` keyboard shortcuts becoming unresponsive in background sessions while a task is running
- Fixed background sessions writing temp files to `$CLAUDE_JOB_DIR` triggering a "sensitive file" permission prompt
- Fixed recovering a background agent whose working directory was deleted showing a truncated stack trace instead of a clear error message
- Fixed `EnterWorktree` not being available immediately in background sessions (previously required `ToolSearch` first)
- Fixed `cmd+k` in iTerm2/Terminal.app not repainting attached background sessions
- Fixed the IME candidate window appearing at the bottom of the screen instead of next to the input caret in attached background sessions on Windows
- Fixed background-color bleed when attaching to a background agent from 256-color-only terminals after the agent had rendered file diffs
- Fixed `/copy` and copy-on-select silently failing to update the system clipboard when attached to a background session inside tmux
- Fixed opening `claude agents` with Remote Control enabled leaving zombie session entries on the Code tab after exiting
- Fixed `/rename` in background sessions not updating the session banner immediately
- Fixed Windows update rollback: if a Windows update fails, Claude Code now restores the original executable by copy and tells you how to recover
- [VSCode] Fixed Claude Code processes not shutting down cleanly when VS Code closed on Windows, causing false "unclean exit" reports and orphaned MCP servers
- `/model` now saves your selection as the default for new sessions (matching the IDE). Press `s` in the picker to switch models for the current session only.
- If you customized the `modelPicker:setAsDefault` keybinding, rename it to `modelPicker:thisSessionOnly` in keybindings.json (the `d` action was replaced by `s`)

## 2.1.152

- `/code-review --fix` now applies review findings to your working tree after the review, surfacing reuse, simplification, and efficiency suggestions; `/simplify` now invokes `/code-review --fix`
- Skills and slash commands can now set `disallowed-tools` in frontmatter to remove tools from the model while the skill is active
- Added `/reload-skills` command to re-scan skill directories without restarting the session
- `SessionStart` hooks can now return `reloadSkills: true` to re-scan skill directories, making skills installed by the hook available in the same session
- `SessionStart` hooks can now set the session title via `hookSpecificOutput.sessionTitle` on startup and resume
- Added a `MessageDisplay` hook event that lets hooks transform or hide assistant message text as it is displayed
- Added `pluginSuggestionMarketplaces` managed setting: admins can allowlist org marketplaces whose plugins may be suggested via context-aware tips
- `claude plugin marketplace remove` now accepts `--scope user|project|local` for symmetry with `marketplace add`, `install`, and `uninstall`
- Claude Code now switches to your configured `--fallback-model` for the rest of the session when the primary model is not found, instead of failing every request
- Auto mode no longer requires opt-in consent
- Vim mode: `/` in NORMAL mode now opens reverse history search (like Ctrl+R), matching bash/zsh vi-mode
- The `/usage` breakdown now includes large session files; files are scanned with a streaming read so memory usage stays flat
- Thinking summaries in the collapsed group now stay readable for at least 3 seconds, render as markdown, and cap at 10 lines (`Ctrl+O` shows the full thinking)
- In fullscreen mode, the "Thinking for Ns" indicator now counts up live while the model is thinking, and keeps its value if you interrupt mid-thought
- Simplified the Workflow tool's inline progress display — live agent counts now show only in the persistent workflow status row below the prompt
- The post-response timer now shows "Waiting for N background agents/workflows to finish" when backgrounded agents or workflows are still running, and reports the cumulative time once their results are processed
- Added the session entrypoint as an OpenTelemetry metric attribute (`app.entrypoint`, opt-in via `OTEL_METRICS_INCLUDE_ENTRYPOINT=true`)
- Fixed terminal styling degrading in very long sessions by recycling the renderer's style pool
- Fixed the sandbox-enabled warning not appearing in condensed startup mode — it now shows in every layout
- Fixed the loading spinner showing "still thinking"/"almost done thinking" while a tool is running, and reset the thinking status to "thinking" after each tool
- Fixed focus mode showing a spurious "N messages hidden" count on turns with no hidden activity
- Fixed clicking a link inside an expanded tool result collapsing the section instead of opening the link
- Fixed markdown table cell borders inheriting the color of inline code, wrapped continuation lines losing their style, and empty header cells showing a label in the narrow-terminal stacked layout
- Fixed plugin MCP servers with the same command but different environment variables being incorrectly deduplicated
- Fixed `/doctor` reporting "marketplace not found" or "plugin not found" for stale `enabledPlugins` entries referencing removed marketplaces or dropped plugins
- Fixed plugins that track a git branch silently no longer receiving updates after the plugin registry was rebuilt
- Fixed remote MCP servers failing to connect in Claude Code Remote sessions when the egress proxy is enabled
- Fixed the effort-change confirmation dialog appearing when the conversation has no messages or when switching between effort levels that resolve to the same underlying value
- Fixed the Agent tool description referencing an agent list that is never delivered when running with `--bare` or with attachments disabled
- Fixed a background worker crash in `claude agents` when accepting a stale permission prompt after a subagent was cancelled
- Fixed `cache_creation_input_tokens` reporting as 0 in transcript and result usage when the API reports cache writes only via the nested `cache_creation` breakdown
- Fixed the PushNotification tool incorrectly reporting "Mobile push not sent (Remote Control inactive)" in SDK-hosted sessions when Remote Control is enabled
- Fixed sessions getting stuck after a model or login switch left stale thinking-block signatures in history; now stripped proactively with a retry safety-net

## 2.1.150

- Internal infrastructure improvements (no user-facing changes)

## 2.1.149

- `/usage` now shows a per-category breakdown of what's driving your limits usage — skills, subagents, plugins, and per-MCP-server cost
- `/diff` detail view can now be scrolled with the keyboard (arrows, `j`/`k`, `PgUp`/`PgDn`, `Space`, `Home`/`End`)
- Markdown output now renders GFM task list checkboxes (`- [ ] todo` / `- [x] done`) instead of plain bullets
- Enterprise: added the `allowAllClaudeAiMcps` managed setting to load claude.ai cloud MCP connectors alongside `managed-mcp.json`
- Fixed a PowerShell permission bypass: built-in `cd` functions (`cd..`, `cd\`, `cd~`, `X:`) changed the working directory undetected, letting a later command read outside the workspace
- Fixed the sandbox write allowlist in git worktrees covering the entire main repository root instead of only the shared `.git` directory (with `hooks/` and `config` denied)
- Fixed PowerShell prefix/wildcard allow rules (e.g. `PowerShell(dotnet.exe build *)`) not pre-approving native executables and scripts
- Fixed a permission-analysis gap where the parser trusted stale variable-tracking values for `PWD`/`OLDPWD`/`DIRSTACK` across `cd`/`pushd`/`popd`
- Fixed `find` in the Bash tool exhausting the macOS system file/vnode table and crashing the host on large directory trees
- Fixed the managed-settings approval dialog leaving the terminal frozen after accepting at startup
- Fixed `/ultraplan` and remote session creation failing with "Could not capture uncommitted changes" when the working tree has no real changes
- Fixed `otelHeadersHelper` failing silently when the script path contains spaces; helper failures are now reported in `/doctor` and the debug log
- Fixed the thinking spinner staying amber across tool calls and onto fresh thinking bursts
- Fixed collapsed Bash output reporting the wrong hidden-line count for outputs with many short lines
- Fixed slash-command argument-hint clipping trailing typed characters when the hint overflows the input box
- Fixed argument-hint and progressive arg suggestions not appearing after Tab-completing a skill whose frontmatter `name:` differs from its directory basename
- Fixed the status bar showing the user's baseline `/effort` setting instead of the effort level applied by skill/agent `effort:` frontmatter
- Fixed Ctrl+O transcript view freezing at the moment it was opened instead of tailing new messages
- Fixed editing a recalled prompt-history entry losing the edit when navigating further up/down with arrow keys
- Fixed `/config` exit summary reporting phantom changes to auto-compact and theme when toggling unrelated settings
- Fixed `/insights` crashing when cached session-meta files are missing optional fields
- Fixed malformed PowerShell and History tool calls with missing input being misclassified as reads in transcript collapsing
- Fixed renaming a Remote Control session from claude.ai or the Claude mobile app not updating the local session name for `claude --resume`
- Fixed a race where a just-submitted prompt could appear twice in the up-arrow history
- Fixed tapping the "Jump to bottom" pill in fullscreen mode not dismissing it immediately
- Improved `/feedback` reports to include the conversation that happened before context compaction, making issues from earlier in long sessions easier to triage

## 2.1.148

- Fixed the Bash tool returning exit code 127 on every command for some users (a regression introduced in 2.1.147)

## 2.1.147

- Pinned background sessions (`Ctrl+T` in `claude agents`) now stay alive when idle, are restarted in place to apply Claude Code updates, and are shed under memory pressure only after non-pinned sessions
- Renamed `/simplify` to `/code-review`. It now reports correctness bugs at a chosen effort level (e.g., `/code-review high`); pass `--comment` to post findings as inline GitHub PR comments. The old cleanup-and-fix behavior has been removed
- Improved auto-updater: retries transient network failures, reports specific error categories and OS error codes on failure, and shows the current version when an update fails
- Improved diff rendering performance for large file edits
- Prompt history no longer records consecutive duplicate entries — recalling a prompt with arrow-up and submitting it again won't add another copy
- Fixed enterprise login restrictions (`forceLoginOrgUUID` and `forceLoginMethod` managed-settings) not being enforced against third-party-provider and API-key sessions
- Fixed `&` in `!` command output displaying as `&amp;`, which broke copy-pasting URLs from commands like `gcloud auth login` on headless machines
- Fixed unknown slash commands silently doing nothing in headless/SDK mode — they now show an error message
- Fixed `/help` rendering a broken tab header and showing only one command per page on small terminals when not in fullscreen mode
- Fixed shell snapshot dropping user functions whose names start with a single underscore, which broke aliases referencing them
- Fixed plugin agents that declare multiple `Agent(...)` types in `tools:` frontmatter dropping all but the last entry
- Fixed hook `if` conditions like `PowerShell(git push*)` never matching — only `PowerShell(*)` worked
- Fixed PowerShell tool dropping output for commands that rely on the default formatter
- Fixed: on Windows, "Yes, and don't ask again" for a PowerShell script invocation now writes a rule that actually matches on subsequent runs
- Fixed PowerShell tool failing on Windows with exit code 1 when `pwsh` is installed via winget or the Microsoft Store
- Fixed `/effort` opening with the slider on the wrong level — it now starts at your current effort
- Fixed paginating MCP servers dropping resources, templates, and prompts past page 1
- Fixed full-screen strobing in attached background sessions on Windows Terminal while Claude is streaming
- Fixed: on Windows, removing a background-job worktree no longer follows NTFS junctions into the main repo
- Fixed `/background` refusing sessions whose only typed input was a skill or custom slash command
- Fixed auto mode suppressing `AskUserQuestion` when the user or a skill explicitly relies on it; the auto-mode classifier now sees the user's answers as intent signal
- Fixed `/theme` "New custom theme" and color editor dialogs not responding to Esc
- Fixed an uncaught exception at the end of streaming sessions when running via the Agent SDK
- Fixed a rare hang when waiting for scroll to settle on Windows
- Fixed stale and doubled rows in the agent view list on Windows when background session results contain wide (CJK) characters
- Fixed pasted text being delivered to agents as an unreadable `[Pasted text #N]` placeholder instead of the actual content
- Fixed plugin component counts in `claude plugin details` and `/plugin` being doubled when a plugin's manifest listed paths overlapping its default directories
- Fixed backgrounded sessions re-prompting for tool permissions you already granted with "don't ask again"
- Fixed GNOME Terminal right-click and middle-click paste not inserting text
- Fixed `CLAUDE_CODE_SUBAGENT_MODEL` not applying to teammate processes spawned by agent teams
- Fixed slash commands followed by a tab or newline being treated as an unknown command
- Fixed several spacing and layout glitches in the `/plugin`, `/status`, `/mobile`, `/sandbox`, and `/permissions` menus
- Fixed stripped images prompting the model to repeatedly re-read media that was no longer present

## 2.1.145

- Added `claude agents --json` to list live Claude sessions as JSON for scripting (tmux-resurrect, status bars, session pickers)
- Added `agent_id` and `parent_agent_id` attributes to `claude_code.tool` OTEL spans, and fixed trace parenting so background subagent spans nest under the dispatching Agent tool span
- Status line JSON input now includes GitHub repo and PR information when detected
- `/plugin` Discover and Browse screens now show a plugin's commands, agents, skills, hooks, and MCP/LSP servers before installation
- `claude agents` terminal tab title now shows the awaiting-input count so an alt-tabbed window tells you when an agent needs attention
- Slash command and @-mention suggestion list now supports mouse hover and click in fullscreen mode
- Stop and SubagentStop hook input now includes `background_tasks` and `session_crons` fields
- Fixed a permission-prompt bypass where bare variable assignments to non-allowlisted environment variables in Bash commands were auto-approved
- Fixed MCP prompt slash commands showing raw server validation errors when a required argument is omitted — the error now names the missing argument and shows expected usage
- Fixed the spinner and elapsed-time display freezing until a keypress after the terminal was resized or refocused
- Fixed the cross-project resume hint failing in default Windows PowerShell 5.1 — Windows now uses `;` as the command separator
- Fixed voice push-to-talk not working in the agent view's reply pane
- Fixed task lists rendering in random order when several tasks are created at once
- Fixed stale "Failed to install Anthropic marketplace" banner showing when the marketplace is already installed
- Fixed the PR badge in the footer not updating immediately after `gh pr create` and other PR-state-changing commands run in-session
- Fixed Agent Teams teammates with non-ASCII names failing every API call due to invalid header encoding
- Fixed `/review` using a deprecated `projectCards` GraphQL query that errored on repos with Classic Projects
- Fixed `claude plugin validate` not flagging `skills:` entries that point at a file instead of a directory — the error now suggests the parent directory
- Fixed an infinite loop where a skill using `context: fork` could repeatedly re-invoke itself instead of running
- Improved the Read tool to return a truncated first page with a "PARTIAL view" notice instead of a hard error when a whole-file read exceeds the token limit

## 2.1.144

- Added `/resume` support for background sessions — sessions started via `claude --bg` or agent view now appear alongside interactive ones, marked with `bg`
- Added elapsed duration to background subagent completion notifications (e.g. "Agent completed · 3h 2m 5s")
- The `/plugin` browse and discover panes now show when a plugin was last updated
- `/model` now changes the model for the current session only; press `d` in the model picker to set a default for new sessions
- Renamed "extra usage" to "usage credits" across CLI copy; `/extra-usage` is now `/usage-credits` (old name still works)
- Fixed startup hanging up to 75s when `api.anthropic.com` is unreachable (captive portal, firewall, VPN issues) — side-channel API calls now time out after 15s
- Fixed garbled terminal output after a missed window-resize event (e.g. dragging a VS Code split-pane divider) — now self-heals on the next frame instead of requiring Ctrl+L
- Fixed progressive terminal display corruption (stale/garbled glyphs) that could appear in very long sessions and only cleared on terminal resize or restart
- Reduced terminal rendering glitches in VS Code by reducing spinner animation color count
- Fixed macOS background sessions crashing with "exit 1 before init" when the project lives under a Full Disk Access-protected folder (regression in 2.1.143)
- Fixed an unrecoverable conversation when reading a file whose image extension doesn't match its contents (e.g. HTML saved as .png) — now falls back to text
- Fewer spurious tool errors during search: `head`/`tail` file views now satisfy the read-before-edit check, and a "no matches" result (exit code 1) from `egrep`, `fgrep`, `git grep`, or `git diff` is no longer reported as a command failure
- Fixed `/branch` failing with "No conversation to branch" after entering a worktree or in some background sessions
- Fixed pressing Escape in the AskUserQuestion notes field aborting the turn instead of returning to answer selection
- Fixed model selection not applying when changed via the IDE model picker or `applyFlagSettings` after startup
- Resumed sessions now keep the model they were using instead of picking up another session's `/model` choice
- Fixed Bedrock and Vertex users unable to select "Opus (1M context)" from the `/model` picker (regression in v2.1.129)
- Fixed remote-session login failing with "Can't access this organization" for users with `forceLoginMethod` and `forceLoginOrgUUID` set
- Fixed MCP servers with paginated `tools/list` responses only returning the first page, silently dropping tools
- Fixed MCP images with unsupported MIME types (e.g. SVG) breaking the conversation — now saved to disk and referenced in the tool result
- Fixed file descriptor exhaustion when a build runs inside a skill directory — non-`.md` files no longer trigger skill reloads
- Fixed session title being generated from plugin monitor output instead of the user's first prompt
- Fixed Skill tool failing with permission error in headless mode (regression in v2.1.141)
- Fixed plugins enabled in your own settings showing "not cached" errors after first load on a fresh machine; plugins enabled only by a project's `.claude/settings.json` now show an actionable `claude plugin install` hint
- Fixed `claude mcp list` silently reporting no servers when `.mcp.json` can't be parsed (e.g. using VS Code's `"servers"` key instead of `"mcpServers"`) — now shows configuration errors
- Fixed background side-queries on custom `ANTHROPIC_BASE_URL` setups and Bedrock Mantle not using Haiku — now falls back correctly when a first-party API key is configured or no Haiku model is set
- Fixed scrolling in attached background sessions on Windows — PgUp/PgDn, mouse wheel, and Ctrl+O transcript navigation now work
- Fixed a crash when closing the terminal while attached to a background session
- Fixed on Windows, pressing ← in `claude agents` leaving the list unresponsive to keyboard input
- Fixed ghost characters at the left edge when switching panes in Agent View on Windows Terminal with CJK content
- `/bg` and `←`-detach now preserve directories added via `/add-dir`
- Fixed Edit/Write refusing with "background session hasn't isolated its changes yet" right after detaching a session that was already editing in place
- Fixed `claude respawn <id>` on a stopped background session showing "stopped" instead of running
- Fixed `/resume` picker not showing sessions forked from a background session
- Fixed opening a session from `claude agents` or running `claude logs <id>` hanging when the background service is unresponsive — now times out after 10s with a recovery hint
- Fixed background Bash tasks spawned by subagents staying "Running" in SDK task panels after the process exits
- Fixed completed or stopped background sessions briefly failing to wake being permanently marked as a startup crash
- Fixed markdown links in `claude agents` attached sessions rendering as plain text instead of clickable hyperlinks
- Fixed custom `spinnerVerbs` applying to the post-turn duration message — past-tense built-ins like "Worked for 5s" are restored there
- `claude agents` / `--bg` rejection messages now name the specific gate (non-TTY, env var, or setting) instead of a generic message
- `claude --bg --name <label>` now echoes the name in the post-spawn confirmation
- `claude agents`: renaming a background session with Ctrl+R now updates the attached session's banner immediately
- Background session worktree isolation guard now applies for non-git VCS users with `WorktreeCreate` hooks configured
- Plugin marketplace add/update now respects `CLAUDE_CODE_PLUGIN_PREFER_HTTPS`
- `/plugin` now returns to the Installed list after enabling, disabling, or uninstalling a plugin
- `/doctor` now shows an exec-form example when a command hook is missing the `command` field
- Skill-listing truncation is no longer shown as a startup notification — run `/doctor` for the full breakdown
- Improved recovery from rare pre-response stream stalls — now retries streaming once instead of falling back to a slower non-streaming request
- Improved SDK/headless MCP startup: pre-wait now overlaps startup instead of blocking before the first turn (up to 2s faster with slow MCP servers)
- The post-survey follow-up hint now appears after every non-dismiss survey response with context-aware copy, making it easier to share more detail via /feedback.

## 2.1.143

- Added plugin dependency enforcement: `claude plugin disable` now refuses when another enabled plugin depends on the target (with a copy-pasteable disable-chain hint), and `claude plugin enable` force-enables transitive dependencies
- Added projected context cost (per-turn and per-invocation token estimates) to the `/plugin` marketplace browse pane
- Added `worktree.bgIsolation: "none"` setting to let background sessions edit the working copy directly without `EnterWorktree`, for repos where worktrees are impractical
- PowerShell tool now passes `-ExecutionPolicy Bypass`. Opt out with `CLAUDE_CODE_POWERSHELL_RESPECT_EXECUTION_POLICY=1`
- Background sessions now preserve the model and effort level you set after waking from idle
- Shift+Tab in attached agent sessions now includes auto mode in the cycle
- Fixed a corrupt `.credentials.json` with a non-array `scopes` value hanging the CLI on startup or silently aborting OAuth token refresh
- Fixed right-click paste in `claude agents` on Windows Terminal and WSL
- Fixed stop hooks that block repeatedly looping forever — the turn now ends with a warning after 8 consecutive blocks (override via `CLAUDE_CODE_STOP_HOOK_BLOCK_CAP`)
- Fixed Esc/Ctrl+C not cancelling a pending `/loop` wakeup while Claude is idle between iterations
- Fixed `/goal` evaluator firing while background shells or delegated subagents are still running
- Fixed `NO_COLOR`/`FORCE_COLOR` in settings.json `env` stripping Claude Code's own UI colors — they now apply to subprocesses only
- Fixed agent view spawning repeated PowerShell processes on Windows when listing sessions
- Fixed `/bg` without a prompt sending "continue" to the forked session — the fork now waits for input
- Fixed `--agent <name>` not finding plugin-contributed agents without the `plugin:` prefix
- Fixed deleting a session from agent view not removing its transcript file
- Fixed stale-fragment rendering when scrolling in attached background sessions on Windows Terminal
- Fixed background agents false-positive worker-stall detection storm after host sleep or macOS App Nap
- Fixed 5xx error messages pointing at status.claude.com instead of naming the configured gateway or cloud provider
- The PowerShell tool is now enabled by default on Windows for Bedrock, Vertex, and Foundry users. Opt out with `CLAUDE_CODE_USE_POWERSHELL_TOOL=0`.
- `claude agents` now accepts `--add-dir`, `--settings`, `--mcp-config`, and `--plugin-dir` and applies them to the dashboard and to background sessions dispatched from it
- `claude agents` accepts `--permission-mode`, `--model`, `--effort`, and `--dangerously-skip-permissions` to set defaults for sessions dispatched from the view
- `claude --bg --dangerously-skip-permissions` now persists across retire→wake
- Fixed background sessions silently capturing IDE file references into the warm spare's input, which caused the reference to be prepended to the next prompt dispatched from `claude agents`
- Worktree cleanup no longer falls back to `rm -rf` when `git worktree remove` fails, preventing loss of gitignored or in-progress files
- Fixed background-job sessions on macOS getting "Operation not permitted" errors when reading files under `~/Documents`, `~/Desktop`, or `~/Downloads`, even with Full Disk Access granted.
- `/bg` now preserves `--mcp-config`, `--settings`, `--add-dir`, `--plugin-dir`, and `--strict-mcp-config`, so backgrounded sessions keep their MCP servers and settings across respawn.
- Background sessions launched from `claude agents` now honor `permissions.defaultMode` from settings.json (was previously overridden to auto mode)
- Fixed: on Windows, pressing ← in `claude agents` while a response was streaming could leave the agents list unresponsive to all input
- `/bg` and `←`-detach now preserve `--fallback-model`, so backgrounded workers degrade to the fallback model on overload instead of hard-failing.
- `/bg` and `←`-detach now preserve `--allow-dangerously-skip-permissions`, so the forked worker keeps bypass-permissions available in its Shift+Tab cycle.
- Fixed: background daemon spawn now falls back to the running binary when the `~/.local/bin/claude` launcher is missing or non-executable
- Fixed `claude agents --allow-dangerously-skip-permissions` defaulting dispatched sessions to bypass mode instead of making it available in the permission cycle

## 2.1.142

- Added new `claude agents` flags: `--add-dir`, `--settings`, `--mcp-config`, `--plugin-dir`, `--permission-mode`, `--model`, `--effort`, and `--dangerously-skip-permissions` to configure dispatched background sessions
- Fast mode now uses Opus 4.7 by default (previously Opus 4.6). Set `CLAUDE_CODE_OPUS_4_6_FAST_MODE_OVERRIDE=1` to pin fast mode to Opus 4.6
- Plugins with a root-level `SKILL.md` and no `skills/` subdirectory are now surfaced as a skill
- The `/plugin` details pane and `claude plugin details` now show LSP servers a plugin provides
- `/web-setup` warns before replacing an existing GitHub App connection
- Fixed `MCP_TOOL_TIMEOUT` not raising the per-request fetch timeout for remote HTTP and SSE MCP servers, which capped tool calls at 60 seconds regardless of the configured value
- Fixed background sessions not recognizing pre-existing git worktrees, blocking Edit while EnterWorktree refused to create a duplicate
- Fixed background sessions disappearing and daemon reconnect failing after macOS sleep/wake — the daemon now detects clock jumps instead of treating them as elapsed idle time
- Fixed daemon not exiting cleanly after the binary is upgraded (e.g. `brew upgrade`), causing dispatched agents to crash-loop on the deleted path
- Fixed background agents crash-looping when the Claude-in-Chrome extension is connected without a shared tab
- Fixed clicking links in an attached `claude agents` session — the background worker's headless browser shim no longer applies while attached
- Fixed `claude agents` "v to open in editor" using the daemon's default editor instead of your shell's `$EDITOR`/`$VISUAL`
- Fixed `claude agents` deadlocking on Windows with network-drive working directories; Ctrl+C now works during startup
- Fixed background-color bleed when attaching to a `claude agents` session from Apple Terminal or other 256-color-only terminals
- Fixed `claude --bg --dangerously-skip-permissions` not persisting across retire/wake
- Fixed session titles being derived from the URL when the first message is a link
- Fixed redundant `set_model` requests from remote clients injecting duplicate `/model` breadcrumbs into the transcript
- Fixed plugins using `skills: ["./"]` showing a false "path escapes plugin directory" error
- Fixed plugin cache cleanup deleting the active plugin version directory when no installation metadata is present
- Fixed `/plugin` browse pane showing "0 installs" for newly published plugins
- Fixed plugin advisories not naming every `plugin.json` key that shadows a default folder
- Improved reactive compaction: the first summarize attempt now seeds from the original request's overflow size, avoiding a wasted near-full-context retry
- Improved hook configuration error: configuring a prompt- or agent-type hook for `SessionStart`/`Setup`/`SubagentStart` now shows a clear "use a command-type hook instead" error
- Removed stale `/model claude-sonnet-4-20250514` suggestion from Usage Policy refusal messages

## 2.1.141

- Added `terminalSequence` field to hook JSON output so hooks can emit desktop notifications, window titles, and bells without a controlling terminal
- Added `CLAUDE_CODE_PLUGIN_PREFER_HTTPS` to clone GitHub plugin sources over HTTPS instead of SSH, for environments without a GitHub SSH key
- Added `ANTHROPIC_WORKSPACE_ID` environment variable for workload identity federation — scopes the minted token to a specific workspace when the federation rule covers more than one
- Added `claude agents --cwd <path>` to scope the session list to a directory
- `/feedback` can now include recent sessions (last 24 hours or 7 days) for issues spanning more than the current session
- Rewind menu: added "Summarize up to here" to compress earlier context while keeping recent turns intact
- Auto mode permission dialog now explains when a `permissions.ask` rule caused the prompt
- Restored the "view diff in your IDE" option on file-edit permission prompts when an IDE is connected
- Background agents launched via `/bg` or `←←` now preserve the current permission mode instead of reverting to default
- `claude agents`: agents that finish work but leave a background shell running now move to Completed instead of staying under Working
- Improved spinner feedback during long thinking periods — the spinner now warms to amber after 10 seconds to signal Claude is still working
- Improved plugin menu navigation: `→`/Tab switch tabs, `↑` moves to the tab strip, and tab headers and search box are clickable in fullscreen mode
- Fixed background side-queries sending an unavailable Haiku model ID on Bedrock/Vertex/Foundry/gateway when no `ANTHROPIC_SMALL_FAST_MODEL` override is set — now falls back to the main-loop model
- Fixed `claude daemon status` and `/doctor` on Windows throwing when the daemon pipe key file is locked or unreadable — now shows the underlying error instead of an opaque failure
- Fixed `claude agents` showing the agent-type list instead of the dashboard when launched through a wrapper that adds flags
- Fixed `claude agents` opening a crashed session firing redundant dispatches when the working directory was deleted
- Fixed background jobs on a custom `ANTHROPIC_BASE_URL` gateway not getting auto-named — the namer now uses the main model when no Haiku model is configured
- Fixed `/model` in one session silently changing the autocompact threshold in other concurrent sessions
- Fixed switching permission mode while a tool-permission prompt is open not auto-dismissing the prompt when the new setting permits the tool
- Fixed pressing Enter while a permission/dialog prompt is open also submitting text in the input box
- Fixed hooks receiving a non-existent `transcript_path` after `EnterWorktree` switches the working directory
- Fixed markdown tables with cell wrapping falling back to the vertical key-value layout instead of rendering as a bordered grid (regression in 2.1.136)
- Fixed cancelled prompts being removed from Up-arrow history when auto-restored into the input box, avoiding duplicate entries
- Fixed prompts cancelled with Ctrl+C/Esc before any response being dropped from Up-arrow history
- Fixed Ctrl+C not interrupting a running turn while in vim INSERT/VISUAL mode
- Fixed alternative `chat:submit` keybindings (e.g. `meta+enter`, `ctrl+enter`) not working when `enter` is rebound to `chat:newline`
- Fixed prompt suggestions being silently disabled when an output style was configured
- Fixed `spinnerVerbs` setting not being honored in turn-completion messages
- Fixed AskUserQuestion popup hiding the last line of preceding chat content
- Fixed Web Search status showing "Did 0 searches" when searches returned errors
- Fixed multi-line statusline output dropping or corrupting rows when any line exceeds terminal width
- Fixed light-ansi theme using invisible white for diff context lines on light backgrounds — now uses black
- Fixed error overlay dumping minified bundle source that hid the original error message
- Fixed pressing Enter after typing a feedback survey rating digit submitting it as a chat message instead of the rating
- Fixed pressing `x` on a selected subagent in the agent panel typing into the prompt instead of stopping the agent
- Fixed session title being derived from plugin monitor notifications before the user's first prompt
- Fixed "Allowed by PermissionRequest hook" repeating once per tool call under a collapsed read/search group
- Fixed `/tui` silently dropping running background shells and subagents — now refuses and asks to wait for them to finish
- Fixed welcome banner showing "API Usage Billing" on Bedrock, Vertex, Foundry, and other third-party providers — now shows the provider name
- Fixed `/mcp` server list not keeping the focused server visible in short terminals in fullscreen mode
- Fixed redaction in `/feedback` bundles producing invalid JSON for quoted values like session IDs
- Fixed desktop and third-party provider sessions incorrectly inheriting `apiKeyHelper`/`ANTHROPIC_AUTH_TOKEN` from host managed-settings
- Fixed early analytics events being silently dropped when fired before logger initialization
- Fixed `claude plugin install` failing for plugins whose marketplace `ref` no longer exists upstream when a `sha` is also pinned
- Fixed plugin details pane showing 0 MCP servers for plugins that declare them via `.mcp.json`
- Fixed plugin MCP servers with unset config variables showing a generic connection failure instead of a "config issue" message with a fix-it hint; malformed `.mcp.json` entries no longer drop other MCP servers
- Fixed MCP server configs using POSIX shell parameter expansions (e.g. `${var%pattern}`) being incorrectly flagged as missing environment variables
- Fixed MCP HTTP/SSE servers returning 403 on connect showing as "failed" instead of "needs auth"
- Fixed remote MCP servers disconnecting unnecessarily when the optional server-events stream failed to reconnect — tool calls continue over POST
- Fixed Remote Control MCP connectors all failing with 401 when the worker session token rotated mid-session
- Fixed Remote Control automatically re-enrolling a trusted device when the server rejects a stale token, instead of looping through `/login`
- Fixed a race where early OTel spans could be silently dropped in SDK/headless mode with beta tracing enabled
- Fixed custom `voice:pushToTalk` keybindings and `"space": null` unbinds being silently ignored
- Fixed Windows Alt+V image paste reporting "no image found" when the clipboard contains a screenshot
- Fixed SDK "Claude Code native binary not found" on Linux when both glibc and musl platform packages are installed
- Bedrock: `awsCredentialExport` now always runs when configured instead of being skipped when ambient AWS credentials resolve, fixing auth for cross-account access
- [VSCode] Fixed in-chat mic showing no feedback when the microphone produced only silence — now shows "No audio detected"
- [VSCode] Voice mode: the WSL error now suggests installing `sox libsox-fmt-pulse` for WSLg users
- `claude agents`: launching a session no longer fails when the pre-warmed background worker is unhealthy — now falls back to a fresh launch
- `claude agents` no longer shows empty placeholder sessions left over from backgrounding a fresh REPL, and shows onboarding text when entered via ← with no other agents
- Empty idle background sessions left over from `←` are now automatically retired by the daemon after 5 minutes

## 2.1.140

- Improved Agent tool `subagent_type` matching to accept case- and separator-insensitive values (e.g. `"Code Reviewer"` resolves to `code-reviewer`)
- Updated agent color palette
- Fixed `/goal` silently hanging when `disableAllHooks` or `allowManagedHooksOnly` is set — now shows a clear message instead of an indicator that never resolves
- Fixed a regression in settings hot-reload where symlinked settings files caused misattributed change events and spurious `ConfigChange` hooks
- Fixed `claude --bg` failing with "connection dropped mid-request" when the background service was about to idle-exit
- Fixed background service startup failing on machines with enterprise endpoint security by allowing more time
- Fixed remote managed settings not retrying on 401 — now retries once with a force-refreshed token
- Fixed managed `extraKnownMarketplaces` auto-update policy not being persisted to `known_marketplaces.json`
- Fixed `/loop` scheduling redundant wakeups to poll for background tasks that already notify on completion
- Fixed a recurring event-loop stall on Windows when a missing executable (e.g. `gh`) triggered synchronous `where.exe` re-spawns on every check
- Fixed `Read` tool calls failing validation when `offset` is passed as a whitespace-padded or `+`-prefixed string
- Fixed native terminal cursor not staying at the input caret when the terminal loses focus
- Plugins now warn when a default component folder (e.g. `commands/`) is silently ignored because `plugin.json` sets the matching key. Shown in `/doctor`, `claude plugin list`, and `/plugin`.

## 2.1.139

- Added agent view (Research Preview): a single list of every Claude Code session — running, blocked on you, or done. Run `claude agents` to get started. See https://code.claude.com/docs/en/agent-view
- Added `/goal` command: set a completion condition and Claude keeps working across turns until it's met. Works in interactive, `-p`, and Remote Control. Shows live elapsed/turns/tokens as an overlay panel
- Added `/scroll-speed` command to tune mouse wheel scroll speed with a live preview
- Added `claude plugin details <name>` to show a plugin's component inventory and projected per-session token cost
- Added transcript view navigation: `?` for keyboard shortcuts, `{`/`}` to jump between user prompts, `v` to toggle shortcut panel
- Added hook `args: string[]` field (exec form) that spawns the command directly without a shell, so path placeholders never need quoting
- Added hook `continueOnBlock` config option for `PostToolUse` — set to `true` to feed the hook's rejection reason back to Claude and continue the turn
- MCP stdio servers now receive `CLAUDE_PROJECT_DIR` in their environment, matching hooks. Plugin configs can reference `${CLAUDE_PROJECT_DIR}` in commands
- Compaction prompt now asks the model to preserve sensitive user instructions
- `/mcp` Reconnect now picks up `.mcp.json` edits without a restart, and shows the HTTP status and URL when reconnecting fails
- `/context all` per-skill token estimates now account for the model's tokenizer and show rounded values
- `claude plugin install <name>@<marketplace>` now auto-refreshes the marketplace and retries before reporting a plugin as not found
- `/plugin` installed-plugin details now show hook event names and MCP server names cleanly
- `/context` now shows the providing plugin's name for plugin-sourced skills
- Remote MCP server reconnect retry on transient failures is now enabled for all users
- API requests from subagents now carry `x-claude-code-agent-id` / `x-claude-code-parent-agent-id` headers, and `claude_code.llm_request` OTEL spans include `agent_id` / `parent_agent_id` attributes
- Remote Control, `/schedule`, claude.ai MCP connectors, and notification preferences are now disabled when `ANTHROPIC_API_KEY` / `apiKeyHelper` / `ANTHROPIC_AUTH_TOKEN` is set, even if a Claude.ai login also exists. Unset the API key to use these features
- Fixed a deadlock where expired credentials and the `forceRemoteSettingsRefresh` policy setting blocked `claude auth login`/`logout`/`status` with no way to recover
- Fixed `autoAllowBashIfSandboxed` not auto-approving commands with shell expansions like `$VAR` and `$(cmd)`
- Fixed a bug where a hook writing to the terminal could corrupt an on-screen interactive prompt; hooks now run without terminal access
- Fixed unbounded memory growth when an HTTP/SSE MCP server streams non-protocol data — response bodies now capped at 16 MB per SSE frame
- Fixed `Skill(name *)` permission rules — the wildcard form now works as a prefix match, matching `Bash(ls *)` behavior
- Fixed settings hot-reload not detecting edits to symlinked `~/.claude/settings.json`
- Fixed plugin details failing to load when the marketplace key differs from the manifest name
- Fixed `/model` picker "Default" row not reflecting `ANTHROPIC_DEFAULT_OPUS_MODEL`/`ANTHROPIC_DEFAULT_SONNET_MODEL` overrides
- Fixed spurious "stream idle timeout" 5 minutes after a response completed, caused by the watchdog timer not being cleared on stream cancellation
- Fixed silent `exit 1` when 10+ MCP servers are configured and the cache directory is unwritable — the error message now includes the underlying cause
- Fixed a typing cursor blinking on tab names, list pointers, and select rows in dialogs
- Fixed transcript view letter shortcuts not working after mouse click
- Fixed Bash-mode up-arrow history repeating the first entry and clobbering the in-progress draft
- Fixed pasting or dropping multiple images only inserting the last one
- Fixed hyperlinks using unreadable dark navy on dark themes — they now adapt to the active theme
- Fixed model picker showing a redundant "Current model" row for third-party users whose model is set to the `opus` alias
- Fixed legacy Opus picker entry on PAYG 3P providers resolving to the same model as the default entry
- Fixed mouse wheel scrolling speed in Cursor and VS Code 1.92–1.104; the trackpad now scrolls at a steady rate and the mouse wheel keeps ~3 lines per notch
- Fixed scroll behavior in Windows Terminal and VS Code when attached to background sessions
- Fixed MCP resources from disconnected servers lingering in `@server:` autocomplete
- Fixed two-file diff snippets over-reporting the number of truncated lines by one
- Fixed Grep results not relativizing Windows drive-letter paths and count mode reporting wrong totals for single-file paths
- Fixed border-embedded text overflowing on CJK/emoji due to visual cell width miscalculation
- Fixed fuzzy-match highlighting splitting emoji and astral-plane characters mid-pair
- Fixed skill argument names containing regex metacharacters breaking argument substitution
- Fixed ProgressBar rendering a full block for an almost-full fractional cell
- Fixed task polling and `fs.watch` being resurrected when the last subscriber leaves while a fetch is in flight
- Fixed plugin dependency resolution leaving a stale count when the manifest name differs from the source identifier
- Fixed Insights Time-of-Day chart skewing when a session has an unparseable timestamp
- Fixed keybindings using only the cmd/super/win modifier being flagged as unparseable
- Fixed `claude_code.active_time.total` OpenTelemetry metric not being emitted in `--print` mode
- Fixed `claude plugin update` not preserving cross-plugin symlinks inside a marketplace
- [VSCode] Press Cmd/Ctrl+Shift+T to reopen the most recently closed session tab, configurable via `claudeCode.enableReopenClosedSessionShortcut`

## 2.1.138

- Internal fixes

## 2.1.137

- [VSCode] Fixed extension failing to activate on Windows

## 2.1.136

- Added `CLAUDE_CODE_ENABLE_FEEDBACK_SURVEY_FOR_OTEL` to re-enable the session quality survey for enterprises capturing responses through OpenTelemetry
- Added `settings.autoMode.hard_deny` for auto mode classifier rules that block unconditionally regardless of user intent or allow exceptions
- Fixed MCP servers configured in `.mcp.json`, plugins, and claude.ai connectors silently disappearing after `/clear` in the VS Code extension, JetBrains plugin, and Agent SDK
- Fixed a rare login loop where a concurrent credential write could overwrite a freshly-rotated OAuth token and force re-login
- Fixed MCP OAuth refresh tokens being lost when multiple servers refresh concurrently — users with several remote MCP servers should no longer need daily re-authentication
- Fixed an API error (400) when extended thinking emitted a redacted thinking block after a tool call
- Fixed `--resume` / `--continue` not finding sessions when the project path contains underscores
- Fixed plan mode not blocking file writes when a matching `Edit(...)` allow rule exists
- WSL2: image paste from Windows clipboard now works via a PowerShell fallback when xclip/wl-paste cannot read image data
- Fixed plugin `Stop`/`UserPromptSubmit` hooks failing when cache cleanup deletes a version still in use by a running session
- Improved visual consistency across slash command dialogs: standardized footer hints, dialog spacing, and arrow-key styling, and the dialog frame now appears immediately during loading instead of popping in after
- Fixed colors appearing at wrong positions in bash command output and markdown code blocks
- Fixed ReasonML diffs rendering corrupted "undefined" text artifacts at word-diff boundaries
- Fixed worktree exit dialog warning about uncommitted files in the wrong directory after worktree removal
- Fixed `@` file picker not matching files created mid-session in small non-git directories
- Fixed `@`-mention file picker not finding files in directories with more than 100 entries
- Fixed failed tool calls not being click-to-expand in fullscreen mode when their output was truncated
- Fixed Backspace and Ctrl+Backspace getting swapped after using Ctrl+G to open an external editor on terminals with persistent extended-key modes
- Fixed `/usage` weekly reset showing time of day instead of the calendar date
- Fixed welcome banner ellipsis causing column overflow on CJK terminals
- Fixed `/insights` crash when session history contains tool calls with malformed input fields
- Fixed a renderer crash when a tool's collapsibility classification changes mid-session
- Fixed a `skills` entry in `plugin.json` hiding the plugin's default `skills/` directory, and listing a file path now shows an error instead of failing silently
- Fixed IDE shell-integration lock files not respecting `CLAUDE_CONFIG_DIR`
- Fixed trailing whitespace in copied terminal output during streaming
- Fixed plugin uninstall and enable/disable not matching slugs case-insensitively
- Fixed tool error truncation marker showing a negative count for surrogate-pair strings
- Fixed env vars from `CLAUDE_ENV_FILE` SessionStart hooks going stale after `/resume` or `/clear`
- Fixed `/branch` saving a multi-line session title when given a pasted multi-line name
- Fixed a stray leading space on the second line of wrapped text at the column boundary
- Fixed Esc not dismissing dialogs in `/install-github-app`, `/desktop`, `/resume`, and `/web-setup`
- Fixed `/doctor` MCP schema errors not naming the missing field or showing the source file path
- Fixed Bash permission prompts showing an internal parser diagnostic instead of a user-readable explanation
- Fixed plugin slash commands with spaces (e.g. `/myplugin review`) not resolving to their namespaced form
- Fixed `AskUserQuestion` discarding multi-select answers when supplied as an array
- Fixed `/clear <name>` not labeling the cleared session for `/resume`
- Fixed `CronList` output missing qualifiers and the scheduled prompt
- Fixed "Jump to bottom" overlay leaving color artifacts on CJK characters in fullscreen mode
- Fixed wide markdown tables leaving a stale bordered render in terminal scrollback while streaming
- Fixed pasted text being silently dropped when a long prompt with a pasted-text placeholder was auto-truncated
- Fixed `/release-notes` getting stuck on an old version after a failed changelog refresh
- Fixed `/mcp` server list not scrolling when there are more servers than fit in the terminal
- Fixed mid-input slash command autocomplete not working after an initial slash command
- Fixed scrolling to bottom re-engaging auto-follow with `autoScrollEnabled: false`
- Fixed prompt suggestions being auto-submitted by Enter on an empty input instead of requiring Tab or arrow to accept
- Fixed keyboard shortcut hints not reflecting rebound keys from `keybindings.json`
- Fixed `/settings` language change being reverted on Escape after confirming
- Fixed `/terminal-setup` only appearing in autocomplete on exact name match instead of partial prefixes
- Fixed "Chat about this" on an `AskUserQuestion` dialog erasing the question text
- Fixed MCP tool results being invisible when the server returns content blocks
- Improved error message when `--worktree` collides with an existing or stale worktree
- Changed plugin marketplace removal key to `d` (matching delete elsewhere) instead of `r` which collided with retry

## 2.1.133

- Added `worktree.baseRef` setting (`fresh` | `head`) to choose whether `--worktree`, `EnterWorktree`, and agent-isolation worktrees branch from `origin/<default>` or local `HEAD`. **Note:** the default `fresh` changes `EnterWorktree`'s base back to `origin/<default>` (it has been local `HEAD` since 2.1.128) — set `worktree.baseRef: "head"` to keep unpushed commits in new worktrees
- Added `sandbox.bwrapPath` and `sandbox.socatPath` managed settings (Linux/WSL) to specify custom bubblewrap and socat binary locations
- Added `parentSettingsBehavior` admin-tier key (`'first-wins' | 'merge'`) to let admins opt SDK `managedSettings` (parent tier) into the policy merge
- Hooks now receive the active effort level via the `effort.level` JSON input field and the `$CLAUDE_EFFORT` environment variable, and Bash tool commands can read `$CLAUDE_EFFORT`
- Improved focus mode behavior
- Improved memory usage by releasing warm-spare background workers under memory pressure
- Fixed parallel sessions all dead-ending at 401 after a refresh-token race wiped shared credentials
- Fixed `Edit`/`Write` allow rules scoped to a drive root (`C:\`) or POSIX `/` matching incorrectly and always prompting
- Fixed an unhandled rejection (`ECOMPROMISED`) when a history or session-log file lock is compromised by clock skew or slow disk
- Fixed pressing Esc during conversation compaction showing a spurious "Error compacting conversation" notification
- Fixed `HTTP(S)_PROXY` / `NO_PROXY` / mTLS not being respected for the full MCP OAuth flow including discovery, dynamic client registration, token exchange, and token refresh
- Fixed Read/Write/Edit being denied on mapped network drives passed via `--add-dir` / SDK `additionalDirectories`
- Fixed Remote Control stop/interrupt from claude.ai not fully canceling the CLI session the same way local Esc does, causing queued messages to never advance after interrupting a stuck tool or prompt
- Fixed `/effort` in one session unexpectedly changing the effort level of other concurrent sessions, and a related issue where an IDE effort change could be silently dropped
- Fixed subagents not discovering project, user, or plugin skills via the Skill tool
- `claude --help` now lists `--remote-control` alongside `--remote-control-session-name-prefix`
- [VSCode] Fixed `claudeCode.claudeProcessWrapper` failing with "Unsupported platform" when the extension build doesn't bundle a Claude binary

## 2.1.132

- Added `CLAUDE_CODE_SESSION_ID` environment variable to the Bash tool subprocess environment, matching the `session_id` passed to hooks
- Added `CLAUDE_CODE_DISABLE_ALTERNATE_SCREEN=1` env var to opt out of the fullscreen alternate-screen renderer and keep the conversation in the terminal's native scrollback
- Added a "Pasting…" footer hint while a Ctrl+V image paste is being read from the clipboard
- Fixed external SIGINT (e.g. IDE stop button, `kill -INT`) not running graceful shutdown — terminal modes are now restored and the `--resume` hint is printed instead of an abrupt exit
- Fixed an uncaught exception when the terminal is closed or SSH disconnects mid-session under the native build
- Fixed `--resume` failing with `no low surrogate in string` when a tool error truncation split an emoji; pre-corrupted sessions are sanitized on load
- Fixed `--permission-mode` flag being ignored when resuming a plan-mode session with `-p --continue`/`--resume`, and plan mode not being re-applied after `ExitPlanMode` within the same session
- Fixed fullscreen mode showing a blank screen after laptop sleep/wake or Ctrl+Z/`fg` until the next keystroke or stream output
- Fixed cursor landing mid-grapheme on Ctrl+E/A/K/U/arrow keys when an Indic conjunct or ZWJ emoji wraps across lines
- Fixed vim operators corrupting text containing decomposed (NFD) accented characters
- Fixed pasting text starting with `/` silently swallowing the input or triggering an unknown-command reply
- Fixed pasting dumping stray escape sequences into the prompt when focus events or mouse-tracking reports interleave with the bracketed paste
- Fixed mouse wheel scrolling being too fast in Cursor and VS Code 1.92–1.104 due to an upstream xterm.js bug
- Fixed scroll-wheel handling in JetBrains IDE 2025.2 terminals (spurious arrow keys, wrong-direction events, runaway acceleration)
- Fixed `/usage` Ctrl+S hanging when copying the stats screenshot to the clipboard on Linux/X11
- Fixed `/terminal-setup` showing a contradictory error in Windows Terminal — Shift+Enter is natively supported there
- Fixed `/effort` picker not reflecting the `CLAUDE_CODE_EFFORT_LEVEL` env var override
- Fixed `/status` showing the wrong default model for some users
- Fixed slash command autocomplete popup being capped at ~3–5 visible commands instead of scaling with terminal height
- Fixed statusline `context_window` token counts reflecting cumulative session totals instead of current context usage
- Fixed Alt+T (thinking toggle) not working on macOS terminals without "Option as Meta" enabled (iTerm2, Terminal.app defaults)
- Fixed dead keyboard input on Windows after re-opening a background session from `claude agents`
- Fixed unbounded memory growth (10GB+ RSS) when a stdio MCP server writes non-protocol data to stdout
- Fixed MCP servers that connect but fail `tools/list` silently showing 0 tools — they now retry once and show "connected · tools fetch failed" in `/mcp`
- Fixed unauthorized claude.ai MCP connectors showing as "failed" instead of "needs auth", and headless `-p` mode retrying non-transient 4xx connection failures
- Improved visual consistency in slash command dialogs and `/login`, `/upgrade`, `/extra-usage` dialog spacing
- Updated the `/tui fullscreen` startup banner to describe additional renderer benefits (lower memory usage, mouse support, auto-copy on select)
- Fixed Bedrock and Vertex 400 errors when `ENABLE_PROMPT_CACHING_1H` is set

## 2.1.131

- Fixed VS Code extension failing to activate on Windows due to a hardcoded build path in the bundled SDK (`createRequire` polyfill bug)
- Fixed Mantle endpoint authentication failing with missing `x-api-key` header

## 2.1.129

- Added `--plugin-url <url>` flag to fetch a plugin `.zip` archive from a URL for the current session
- Added `CLAUDE_CODE_FORCE_SYNC_OUTPUT=1` env var to force-enable synchronized output on terminals that auto-detection misses (e.g. Emacs `eat`)
- Added `CLAUDE_CODE_PACKAGE_MANAGER_AUTO_UPDATE`: when set on Homebrew or WinGet installations, Claude Code runs the upgrade command in the background and prompts to restart
- Plugin manifests: `themes` and `monitors` should now be declared under `"experimental": { ... }`. Top-level declarations still work but `claude plugin validate` will warn
- Gateway `/v1/models` discovery for the `/model` picker is now opt-in via `CLAUDE_CODE_ENABLE_GATEWAY_MODEL_DISCOVERY=1` (was automatic in 2.1.126–2.1.128)
- Ctrl+R history picker now defaults to searching all prompts across all projects, matching pre-2.1.124 behavior. Press Ctrl+S to narrow to the current project or session
- Third-party deployments (Bedrock, Vertex, Foundry, or `ANTHROPIC_BASE_URL` gateway) no longer see spinner tips pointing at first-party Anthropic surfaces
- `skillOverrides` setting now works: `off` hides from model and `/`, `user-invocable-only` hides from model only, `name-only` collapses description
- The `claude_code.pull_request.count` OTel metric now counts PRs/MRs created via MCP tools, not just shell commands
- Policy refusal error messages now include the API Request ID for easier support debugging
- Fixed API errors with unrecognized 400 status codes showing raw JSON instead of the underlying error message
- Fixed `/clear` not resetting the terminal tab title after a conversation
- Fixed session title chip from `/rename` disappearing while a permission or other dialog is active
- Fixed agent panel below the prompt being hidden when subagents are running (regression in 2.1.122)
- Fixed external-editor handoff (Ctrl+G) blanking the conversation history above the prompt
- Fixed `/context` dumping its rendered ASCII visualization grid into the conversation, wasting ~1.6k tokens per call
- Fixed `/agents` Library list arrow-key navigation: the highlighted agent now stays visible when the list exceeds the viewport
- Fixed `/branch` success message not including the new branch's session id for `/resume`
- Fixed bold headers with keycap/ZWJ/skin-tone emoji losing trailing characters in fullscreen mode
- Fixed server-managed settings policy not applying for enterprise/team users whose stored OAuth credentials lacked the `user:inference` scope
- Fixed OAuth refresh race after wake-from-sleep that could log out all running sessions
- Fixed 1-hour prompt cache TTL being silently downgraded to 5 minutes
- Fixed cache-miss warning appearing spuriously after `/clear` or compaction when changing `/effort` or `/model`
- Fixed `Bash(mkdir *)`, `Bash(touch *)` and similar allow rules not being honored for in-project paths
- Fixed `deniedMcpServers` patterns with a `*://` scheme wildcard not matching mixed-case hostnames
- Fixed harmless WebSocket warning being logged as an error in `--debug` during voice mode
- [VSCode] Fixed `/clear` not clearing the conversation context and displayed transcript

## 2.1.128

- Bare `/color` (no args) now picks a random session color
- `/mcp` now shows the tool count for connected servers and flags servers that connected with 0 tools
- `--plugin-dir` now accepts `.zip` plugin archives in addition to directories
- `--channels` now works with console (API key) authentication — console orgs with managed settings must set `channelsEnabled: true` to enable
- Updated `/model` picker: collapsed duplicate Opus 4.7 entries, and current Opus now shows as "Opus" instead of "Opus 4.7"
- Subprocesses (Bash, hooks, MCP, LSP) no longer inherit `OTEL_*` environment variables, so OTEL-instrumented apps run via the Bash tool no longer pick up the CLI's own OTLP endpoint
- MCP: `workspace` is now a reserved server name — existing servers with that name will be skipped with a warning
- Reconnecting MCP servers no longer flood the conversation with full tool-name lists on every reconnect — re-announced tools are summarized by server prefix
- SDK hosts now receive a persistent `localSettings` suggestion for Bash permission prompts, so "Always allow" writes to `.claude/settings.local.json`
- `EnterWorktree` now creates the new branch from local HEAD as documented, instead of `origin/<default-branch>` — unpushed commits are no longer dropped
- Auto mode: when the classifier can't evaluate an action, the error now includes a hint (retry, `/compact`, or run with `--debug`)
- Fixed focus mode briefly dimming the previous response when submitting a new prompt
- Fixed stray "4;0;" desktop notification on every `/exit` in Kitty and other terminals that interpret OSC 9 as a notification
- Fixed Remote Control showing an empty "Opening your options…" message on rate limit instead of actionable upsell options
- Fixed drag-and-drop image upload hanging on "Pasting text…" when the image read fails
- Fixed crash loop when piping very large input (>10 MB) to `claude -p` via stdin
- Fixed long URLs not being individually clickable on every wrapped row in fullscreen mode
- Fixed `/plugin` Components panel showing "Marketplace 'inline' not found" for plugins loaded via `--plugin-dir`
- Fixed MCP tool results dropping images when the server returns both structured content and content blocks
- Fixed fenced code blocks inside list items carrying leading whitespace into the clipboard on copy-paste
- Fixed tab navigation in `/config` stranding focus — the tab header now stays focused so arrows and Esc keep working
- Fixed markdown link labels being lost on terminals without OSC 8 hyperlink support — links now render as `label (url)` instead of just the URL
- Fixed sessions on 1M-context models with a smaller autocompact window being falsely blocked with "Prompt is too long" before reaching the actual API limit
- Fixed parallel shell tool calls: a failing read-only command (grep, git diff, ls) no longer cancels sibling calls
- Fixed banner showing "with X effort" on models that don't support effort
- Fixed `/fast` on 3P providers fuzzy-matching to an unrelated skill instead of showing "not available"
- Fixed Bedrock default model resolving to `global.*` instead of the region-appropriate prefix
- Fixed vim mode: `Space` in NORMAL mode now moves the cursor right, matching standard vi/vim behavior
- Fixed terminal progress indicator (OSC 9;4) flickering off between tool calls — stays visible across the full turn
- Fixed `/rename` without args failing on resumed sessions whose last entry is a compact boundary
- Fixed stale "remote-control is active" status lines from prior sessions appearing after `--resume`/`--continue`
- Fixed stale `installed_plugins.json` entries pointing at deleted cache directories polluting PATH
- Fixed MCP stdio servers receiving corrupted arguments when `CLAUDE_CODE_SHELL_PREFIX` is set and an argument contains spaces or shell metacharacters
- Fixed sub-agent progress summaries missing the prompt cache (~3× `cache_creation` reduction)
- Fixed `/plugin update` never detecting new versions of npm-sourced plugins
- Fixed sub-agent summaries firing repeatedly while a sub-agent's transcript is static, capping worst-case token cost on idle sub-agents
- Headless `--output-format stream-json`: `init.plugin_errors` now includes `--plugin-dir` load failures in addition to dependency demotions

## 2.1.126

- The `/model` picker now lists models from your gateway's `/v1/models` endpoint when `ANTHROPIC_BASE_URL` points at an Anthropic-compatible gateway
- - Added `claude project purge [path]` to delete all Claude Code state for a project (transcripts, tasks, file history, config entry) — supports `--dry-run`, `-y/--yes`, `-i/--interactive`, and `--all`
- `--dangerously-skip-permissions` now bypasses prompts for writes to `.claude/`, `.git/`, `.vscode/`, shell config files, and other previously-protected paths (catastrophic removal commands still prompt as a safety net)
- `claude auth login` now accepts the OAuth code pasted into the terminal when the browser callback can't reach localhost (WSL2, SSH, containers)
- `claude_code.skill_activated` OpenTelemetry event now fires for user-typed slash commands and carries a new `invocation_trigger` attribute (`"user-slash"`, `"claude-proactive"`, or `"nested-skill"`)
- Auto mode: the spinner now turns red when a permission check stalls, instead of looking like the tool is running
- Host-managed deployments (`CLAUDE_CODE_PROVIDER_MANAGED_BY_HOST`) no longer auto-disable analytics on Bedrock/Vertex/Foundry
- Windows: PowerShell 7 installed via the Microsoft Store, MSI without PATH, or `.NET global tool` is now detected
- Windows: when the PowerShell tool is enabled, Claude now treats PowerShell as the primary shell instead of defaulting to Bash
- Read tool: removed the per-file malware-assessment reminder that could cause spurious refusals and "this is not malware" commentary on legacy models
- **Security:** Fixed `allowManagedDomainsOnly` / `allowManagedReadPathsOnly` being ignored when a higher-priority managed-settings source lacked a `sandbox` block
- Fixed pasting an image larger than 2000px breaking the session — images are now downscaled on paste, and oversized images in history are automatically removed and the request retried
- Fixed showing the login screen for "OAuth not allowed for organization" errors — now shows guidance to contact your admin
- Fixed OAuth login failing with timeout on slow or proxied connections, in IPv6-only devcontainers, and when the browser callback can't reach localhost
- Fixed a rare race where a concurrent credential write could clear a valid OAuth refresh token
- Fixed API retry countdown sticking at "0s" instead of counting down between attempts
- Fixed "Stream idle timeout" error after waking Mac from sleep mid-request
- Fixed background and remote sessions falsely aborting with "Stream idle timeout" during long model thinking pauses
- Fixed a hang where the assistant could finish thinking but show no output after a run of empty turns
- Fixed overly fast trackpad scrolling in Cursor and VS Code 1.92–1.104 integrated terminals
- Fixed claude.ai MCP connectors being suppressed by manual servers stuck in needs-auth state
- Fixed Japanese/Korean/Chinese text rendering as garbled characters on Windows in no-flicker mode
- Fixed `Ctrl+L` clearing the prompt input — it now only forces a screen redraw, matching readline behavior
- Fixed deferred tools (WebSearch, WebFetch, etc.) not being available to skills with `context: fork` and other subagents on their first turn
- Fixed plan-mode tools being unavailable in interactive sessions launched with `--channels`
- Fixed `/plugin` Uninstall reporting "Enabled" instead of "Uninstalled"
- Bounded total size of file-modified reminders when a linter touches many files at once
- Fixed `/remote-control` retries appearing stuck on "connecting…" — each retry now shows its result
- Fixed Remote Control failure notification not showing the error reason for initial connection failures
- Windows: clipboard writes no longer expose copied content in process command-line arguments visible to EDR/SIEM telemetry; also fixes >22KB selections not reaching the clipboard
- PowerShell tool: bare `--` (e.g. `git diff -- file`) is no longer mis-flagged as the `--%` stop-parsing token
- Fixed Agent SDK hang when the model emits a malformed tool name in a parallel tool call batch

## 2.1.123

- Fixed OAuth authentication failing with a 401 retry loop when `CLAUDE_CODE_DISABLE_EXPERIMENTAL_BETAS=1` is set

## 2.1.122

- Added `ANTHROPIC_BEDROCK_SERVICE_TIER` environment variable to select a Bedrock service tier (`default`, `flex`, or `priority`), sent as the `X-Amzn-Bedrock-Service-Tier` header
- Pasting a PR URL into the `/resume` search box now finds the session that created that PR (GitHub, GitHub Enterprise, GitLab, and Bitbucket)
- `/mcp` now shows claude.ai connectors hidden by a manually-added server with the same URL, with a hint to remove the duplicate
- Clarified the `/mcp` message shown when an MCP server is still unauthorized after the browser sign-in flow
- OpenTelemetry: numeric attributes on `api_request`/`api_error` log events are now emitted as numbers, not strings
- OpenTelemetry: added `claude_code.at_mention` log event for `@`-mention resolution
- Fixed `/branch` producing forks that fail with "tool_use ids were found without tool_result blocks" when the source session contained entries from rewound timelines
- Fixed `/model` not showing the Effort option for Bedrock application inference profile ARNs, and those ARNs not receiving `output_config.effort`
- Fixed Vertex AI / Bedrock returning `invalid_request_error: output_config: Extra inputs are not permitted` on session-title generation and other structured-output queries
- Fixed Vertex AI `count_tokens` endpoint returning 400 errors for users behind proxy gateways
- Fixed `spinnerTipsOverride.excludeDefault` not suppressing the time-based spinner tips
- Fixed ToolSearch missing MCP tools that connected after session start in nonblocking mode
- Fixed `!exit` / `!quit` in bash mode terminating the CLI instead of running as a shell command
- Fixed images sent to newer models being resized to 2576px per side instead of the correct 2000px maximum
- Fixed remote control session idle status redrawing twice per second, which could flood `tmux -CC` control pipes and pause the terminal
- Fixed assistant messages appearing blank in some sessions due to a stale view preference
- Fixed a malformed hooks entry in `settings.json` no longer invalidating the entire file
- Voice mode: keybindings bound to Caps Lock now show an error since terminals don't deliver Caps Lock as a key event

## 2.1.121

- Added `alwaysLoad` option to MCP server config — when `true`, all tools from that server skip tool-search deferral and are always available
- Added `claude plugin prune` to remove orphaned auto-installed plugin dependencies; `plugin uninstall --prune` cascades
- Added a type-to-filter search box to `/skills` so you can find a skill in long lists without scrolling
- PostToolUse hooks can now replace tool output for all tools via `hookSpecificOutput.updatedToolOutput` (previously MCP-only)
- Fullscreen mode: typing into the prompt no longer jumps scroll back to the bottom after you've scrolled up to read earlier output
- Dialogs that overflow the terminal are now scrollable with arrow keys, PgUp/PgDn, home/end, and mouse wheel in both fullscreen and non-fullscreen modes
- Clicking any line of a long URL that wraps across rows in fullscreen mode now opens the full URL
- SDK and `claude -p`: `CLAUDE_CODE_FORK_SUBAGENT=1` now works in non-interactive sessions
- `--dangerously-skip-permissions` no longer prompts for writes to `.claude/skills/`, `.claude/agents/`, and `.claude/commands/`
- `/terminal-setup` now enables iTerm2's "Applications in terminal may access clipboard" setting so `/copy` works, including from tmux
- MCP servers that hit a transient error during startup now auto-retry up to 3 times instead of staying disconnected
- The terminal tab session title is now generated in your configured `language` setting
- Claude.ai connectors with the same upstream URL are now deduplicated instead of appearing as duplicates
- Vertex AI: support X.509 certificate-based Workload Identity Federation (mTLS ADC)
- Faster startup after upgrading: removed the Recent Activity panel from the release-notes splash
- LSP diagnostic summaries now expand on click/ctrl+o and show the expand hint
- SDK: `mcp_authenticate` now supports `redirectUri` for custom scheme completion and claude.ai connectors
- OpenTelemetry: added `stop_reason`, `gen_ai.response.finish_reasons`, and `user_system_prompt` (gated behind `OTEL_LOG_USER_PROMPTS`) to LLM request spans
- [VSCode] Voice dictation now respects the `accessibility.voice.speechLanguage` setting when no Claude Code language is configured
- [VSCode] `/context` now opens a native token usage dialog
- Fixed unbounded memory growth (multi-GB RSS) when processing many images in a session
- Fixed `/usage` leaking up to ~2GB of memory on machines with large transcript histories
- Fixed memory leak when long-running tools fail to emit a clear progress event
- Fixed Bash tool becoming permanently unusable when the directory Claude was started in is deleted or moved mid-session
- Fixed `--resume` crashing on startup in external builds
- Fixed `--resume` failing on large sessions when a transcript line was corrupted by an unclean shutdown — the corrupt line is now skipped
- Fixed `thinking.type.enabled is not supported` error when using Bedrock application inference profile ARNs
- Fixed Microsoft 365 MCP OAuth failing with duplicate or unsupported `prompt` parameter
- Fixed scrollback duplication when pressing Ctrl+L or triggering a redraw in non-fullscreen mode on tmux, GNOME Terminal, Windows Terminal, and Konsole
- Fixed claude.ai MCP connectors silently disappearing when the connector-list fetch hits a transient auth error at startup
- Fixed "Always allow" rules for built-in tools in remote sessions not surviving worker restarts
- Fixed `NO_PROXY` not being respected for all HTTP clients when set via `managed-settings.json` under the native build
- Fixed managed settings approval prompt exiting the session even when accepted — now applies settings and continues
- Fixed `/usage` returning "rate limited" after a stale OAuth token — now refreshes automatically
- Fixed invalid legacy enum values in `settings.json` invalidating the entire settings file
- Fixed `/usage` dialog content being clipped when no-flicker mode is off
- Fixed `/focus` showing "Unknown command" when the fullscreen renderer is off — now explains how to enable it
- Fixed embedded grep/find/rg shell wrappers failing when the running binary is deleted mid-session — now falls back to installed tools
- Reduced peak file descriptor usage during `find` in the Bash tool on large directory trees

## 2.1.120

- Windows: Git for Windows (Git Bash) is no longer required — when absent, Claude Code uses PowerShell as the shell tool
- Added `claude ultrareview [target]` subcommand to run `/ultrareview` non-interactively from CI or scripts — prints findings to stdout (`--json` for raw output) and exits 0 on completion or 1 on failure
- Skills can now reference the current effort level with `${CLAUDE_EFFORT}` in their content
- Set `AI_AGENT` environment variable for subprocesses so `gh` can attribute traffic to Claude Code
- Spinner tips that recommend installing the desktop app or creating skills/agents are now hidden when you already have them
- Show a "use PgUp/PgDn to scroll" hint when the terminal sends arrow keys instead of scroll events
- Faster session start when you have many claude.ai connectors configured but not authorized
- The auto mode denial message now links to the configuration docs
- `claude plugin validate` now accepts `$schema`, `version`, and `description` at the top level of `marketplace.json` and `$schema` in `plugin.json`
- Auto-compact in auto mode now displays `auto` (lowercase, no token count) instead of a misleading token value
- Fixed pressing Esc during a stdio MCP tool call closing the entire server connection (regression in 2.1.105)
- Fixed `/rewind` and other interactive overlays not responding to keyboard input after launching with `claude --resume`
- Fixed terminal scrollback duplication in non-fullscreen mode (resize, dialog dismiss, long sessions)
- Fixed `DISABLE_TELEMETRY` / `CLAUDE_CODE_DISABLE_NONESSENTIAL_TRAFFIC` not suppressing usage metrics telemetry for API and enterprise users
- Fixed false-positive "Dangerous rm operation" permission prompts in auto mode for multi-line bash commands containing both a pipe and a redirect
- Fixed long selection menus clipping below the terminal in fullscreen mode — the focused option now stays on screen as you scroll
- Fixed Write tool output collapsing instead of expanding when clicking "+N lines" in fullscreen
- Fixed slash command picker jumping while typing, and improved highlight to only match contiguous substrings in blue
- Fixed `/plugin` marketplace failing to load when one entry uses an unrecognized source format — that entry is shown but installing it prompts you to update
- [VSCode] `/usage` now opens the native Account & Usage dialog instead of returning plain-text session cost
- [VSCode] Voice dictation now respects the `language` setting in `~/.claude/settings.json`
- Fixed `find` in the Bash tool exhausting open file descriptors on large directory trees, causing host-wide crashes (macOS/Linux native builds)

## 2.1.119

- `/config` settings (theme, editor mode, verbose, etc.) now persist to `~/.claude/settings.json` and participate in project/local/policy override precedence
- Added `prUrlTemplate` setting to point the footer PR badge at a custom code-review URL instead of github.com
- Added `CLAUDE_CODE_HIDE_CWD` environment variable to hide the working directory in the startup logo
- `--from-pr` now accepts GitLab merge-request, Bitbucket pull-request, and GitHub Enterprise PR URLs
- `--print` mode now honors the agent's `tools:` and `disallowedTools:` frontmatter, matching interactive-mode behavior
- `--agent <name>` now honors the agent definition's `permissionMode` for built-in agents
- PowerShell tool commands can now be auto-approved in permission mode, matching Bash behavior
- Hooks: `PostToolUse` and `PostToolUseFailure` hook inputs now include `duration_ms` (tool execution time, excluding permission prompts and PreToolUse hooks)
- Subagent and SDK MCP server reconfiguration now connects servers in parallel instead of serially
- Plugins pinned by another plugin's version constraint now auto-update to the highest satisfying git tag
- Vim mode: Esc in INSERT no longer pulls a queued message back into the input; press Esc again to interrupt
- Slash command suggestions now highlight the characters that matched your query
- Slash command picker now wraps long descriptions onto a second line instead of truncating
- `owner/repo#N` shorthand links in output now use your git remote's host instead of always pointing at github.com
- Security: `blockedMarketplaces` now correctly enforces `hostPattern` and `pathPattern` entries
- OpenTelemetry: `tool_result` and `tool_decision` events now include `tool_use_id`; `tool_result` also includes `tool_input_size_bytes`
- Status line: stdin JSON now includes `effort.level` and `thinking.enabled`
- Fixed pasting CRLF content (Windows clipboards, Xcode console) inserting an extra blank line between every line
- Fixed multi-line paste losing newlines in terminals using kitty keyboard protocol sequences inside bracketed paste
- Fixed Glob and Grep tools disappearing on native macOS/Linux builds when the Bash tool is denied via permissions
- Fixed scrolling up in fullscreen mode snapping back to the bottom every time a tool finishes
- Fixed MCP HTTP connections failing with "Invalid OAuth error response" when servers returned non-JSON bodies for OAuth discovery requests
- Fixed Rewind overlay showing "(no prompt)" for messages with image attachments
- Fixed auto mode overriding plan mode with conflicting "Execute immediately" instructions
- Fixed async `PostToolUse` hooks that emit no response payload writing empty entries to the session transcript
- Fixed spinner staying on when a subagent task notification is orphaned in the queue
- Tool search is now disabled by default on Vertex AI to avoid an unsupported beta header error (opt in with `ENABLE_TOOL_SEARCH`)
- Fixed `@`-file Tab completion replacing the entire prompt when used inside a slash command with an absolute path
- Fixed a stray `p` character appearing at the prompt on startup in macOS Terminal.app via Docker or SSH
- Fixed `${ENV_VAR}` placeholders in `headers` for HTTP/SSE/WebSocket MCP servers not being substituted before requests
- Fixed MCP OAuth client secret stored via `--client-secret` not being sent during token exchange for servers requiring `client_secret_post`
- Fixed `/skills` Enter key closing the dialog instead of pre-filling `/<skill-name>` in the prompt
- Fixed `/agents` detail view mislabeling built-in tools unavailable to subagents as "Unrecognized"
- Fixed MCP servers from plugins not spawning on Windows when the plugin cache was incomplete
- Fixed `/export` showing the current default model instead of the model the conversation actually used
- Fixed verbose output setting not persisting after restart
- Fixed `/usage` progress bars overlapping with their "Resets …" labels
- Fixed plugin MCP servers failing when `${user_config.*}` references an optional field left blank
- Fixed list items containing a sentence-final number wrapping the number onto its own line
- Fixed `/plan` and `/plan open` not acting on the existing plan when entering plan mode
- Fixed skills invoked before auto-compaction being re-executed against the next user message
- Fixed `/reload-plugins` and `/doctor` reporting load errors for disabled plugins
- Fixed Agent tool with `isolation: "worktree"` reusing stale worktrees from prior sessions
- Fixed disabled MCP servers appearing as "failed" in `/status`
- Fixed `TaskList` returning tasks in arbitrary filesystem order instead of sorted by ID
- Fixed spurious "GitHub API rate limit exceeded" hints when `gh` output contained PR titles mentioning "rate limit"
- Fixed SDK/bridge `read_file` not correctly enforcing size cap on growing files
- Fixed PR not linked to session when working in a git worktree
- Fixed `/doctor` warning about MCP server entries overridden by a higher-precedence scope
- Windows: removed false-positive "Windows requires 'cmd /c' wrapper" MCP config warning
- [VSCode] Fixed voice dictation's first recording producing nothing on macOS while the microphone permission prompt is showing

## 2.1.118

- Added vim visual mode (`v`) and visual-line mode (`V`) with selection, operators, and visual feedback
- Merged `/cost` and `/stats` into `/usage` — both remain as typing shortcuts that open the relevant tab
- Create and switch between named custom themes from `/theme`, or hand-edit JSON files in `~/.claude/themes/`; plugins can also ship themes via a `themes/` directory
- Hooks can now invoke MCP tools directly via `type: "mcp_tool"`
- Added `DISABLE_UPDATES` env var to completely block all update paths including manual `claude update` — stricter than `DISABLE_AUTOUPDATER`
- WSL on Windows can now inherit Windows-side managed settings via the `wslInheritsWindowsSettings` policy key
- Auto mode: include `"$defaults"` in `autoMode.allow`, `autoMode.soft_deny`, or `autoMode.environment` to add custom rules alongside the built-in list instead of replacing it
- Added a "Don't ask again" option to the auto mode opt-in prompt
- Added `claude plugin tag` to create release git tags for plugins with version validation
- `--continue`/`--resume` now find sessions that added the current directory via `/add-dir`
- `/color` now syncs the session accent color to claude.ai/code when Remote Control is connected
- The `/model` picker now honors `ANTHROPIC_DEFAULT_*_MODEL_NAME`/`_DESCRIPTION` overrides when using a custom `ANTHROPIC_BASE_URL` gateway
- When auto-update skips a plugin due to another plugin's version constraint, the skip now appears in `/doctor` and the `/plugin` Errors tab
- Fixed `/mcp` menu hiding OAuth Authenticate/Re-authenticate actions for servers configured with `headersHelper`, and HTTP/SSE MCP servers with custom headers being stuck in "needs authentication" after a transient 401
- Fixed MCP servers whose OAuth token response omits `expires_in` requiring re-authentication every hour
- Fixed MCP step-up authorization silently refreshing instead of prompting for re-consent when the server's `insufficient_scope` 403 names a scope the current token already has
- Fixed an unhandled promise rejection when an MCP server's OAuth flow times out or is cancelled
- Fixed MCP OAuth refresh proceeding without its cross-process lock under contention
- Fixed macOS keychain race where a concurrent MCP token refresh could overwrite a freshly-refreshed OAuth token, causing unexpected "Please run /login" prompts
- Fixed OAuth token refresh failing when the server revokes a token before its local expiry time
- Fixed credential save crash on Linux/Windows corrupting `~/.claude/.credentials.json`
- Fixed `/login` having no effect in a session launched with `CLAUDE_CODE_OAUTH_TOKEN` — the env token is now cleared so disk credentials take effect
- Fixed unreadable text in the "new messages" scroll pill and `/plugin` badges
- Fixed plan acceptance dialog offering "auto mode" instead of "bypass permissions" when running with `--dangerously-skip-permissions`
- Fixed agent-type hooks failing with "Messages are required for agent hooks" when configured for events other than `Stop` or `SubagentStop`
- Fixed `prompt` hooks re-firing on tool calls made by an agent-hook verifier subagent
- Fixed `/fork` writing the full parent conversation to disk per fork — now writes a pointer and hydrates on read
- Fixed Alt+K / Alt+X / Alt+^ / Alt+_ freezing keyboard input
- Fixed connecting to a remote session overwriting your local `model` setting in `~/.claude/settings.json`
- Fixed typeahead showing "No commands match" error when pasting file paths that start with `/`
- Fixed `plugin install` on an already-installed plugin not re-resolving a dependency installed at the wrong version
- Fixed unhandled errors from file watcher on invalid paths or fd exhaustion
- Fixed Remote Control sessions getting archived on transient CCR initialization blips during JWT refresh
- Fixed subagents resumed via `SendMessage` not restoring the explicit `cwd` they were spawned with

## 2.1.117

- Forked subagents can now be enabled on external builds by setting `CLAUDE_CODE_FORK_SUBAGENT=1`
- Agent frontmatter `mcpServers` are now loaded for main-thread agent sessions via `--agent`
- Improved `/model`: selections now persist across restarts even when the project pins a different model, and the startup header shows when the active model comes from a project or managed-settings pin
- The `/resume` command now offers to summarize stale, large sessions before re-reading them, matching the existing `--resume` behavior
- Faster startup when both local and claude.ai MCP servers are configured (concurrent connect now default)
- `plugin install` on an already-installed plugin now installs any missing dependencies instead of stopping at "already installed"
- Plugin dependency errors now say "not installed" with an install hint, and `claude plugin marketplace add` now auto-resolves missing dependencies from configured marketplaces
- Managed-settings `blockedMarketplaces` and `strictKnownMarketplaces` are now enforced on plugin install, update, refresh, and autoupdate
- Advisor Tool (experimental): dialog now carries an "experimental" label, learn-more link, and startup notification when enabled; sessions no longer get stuck with "Advisor tool result content could not be processed" errors on every prompt and `/compact`
- The `cleanupPeriodDays` retention sweep now also covers `~/.claude/tasks/`, `~/.claude/shell-snapshots/`, and `~/.claude/backups/`
- OpenTelemetry: `user_prompt` events now include `command_name` and `command_source` for slash commands; `cost.usage`, `token.usage`, `api_request`, and `api_error` now include an `effort` attribute when the model supports effort levels. Custom/MCP command names are redacted unless `OTEL_LOG_TOOL_DETAILS=1` is set
- Native builds on macOS and Linux: the `Glob` and `Grep` tools are replaced by embedded `bfs` and `ugrep` available through the Bash tool — faster searches without a separate tool round-trip (Windows and npm-installed builds unchanged)
- Windows: cached `where.exe` executable lookups per process for faster subprocess launches
- Default effort for Pro/Max subscribers on Opus 4.6 and Sonnet 4.6 is now `high` (was `medium`)
- Fixed Plain-CLI OAuth sessions dying with "Please run /login" when the access token expires mid-session — the token is now refreshed reactively on 401
- Fixed `WebFetch` hanging on very large HTML pages by truncating input before HTML-to-markdown conversion
- Fixed a crash when a proxy returns HTTP 204 No Content — now surfaces a clear error instead of a `TypeError`
- Fixed `/login` having no effect when launched with `CLAUDE_CODE_OAUTH_TOKEN` env var and that token expires
- Fixed prompt-input undo (`Ctrl+_`) doing nothing immediately after typing, and skipping a state on each undo step
- Fixed `NO_PROXY` not being respected for remote API requests when running under Bun
- Fixed rare spurious escape/return triggers when key names arrive as coalesced text over slow connections
- Fixed SDK `reload_plugins` reconnecting all user MCP servers serially
- Fixed Bedrock application-inference-profile requests failing with 400 when backed by Opus 4.7 with thinking disabled
- Fixed MCP `elicitation/create` requests auto-cancelling in print/SDK mode when the server finishes connecting mid-turn
- Fixed subagents running a different model than the main agent incorrectly flagging file reads with a malware warning
- Fixed idle re-render loop when background tasks are present, reducing memory growth on Linux
- [VSCode] Fixed "Manage Plugins" panel breaking when multiple large marketplaces are configured
- Fixed Opus 4.7 sessions showing inflated `/context` percentages and autocompacting too early — Claude Code was computing against a 200K context window instead of Opus 4.7's native 1M

## 2.1.116

- `/resume` on large sessions is significantly faster (up to 67% on 40MB+ sessions) and handles sessions with many dead-fork entries more efficiently
- Faster MCP startup when multiple stdio servers are configured; `resources/templates/list` is now deferred to first `@`-mention
- Smoother fullscreen scrolling in VS Code, Cursor, and Windsurf terminals — `/terminal-setup` now configures the editor's scroll sensitivity
- Thinking spinner now shows progress inline ("still thinking", "thinking more", "almost done thinking"), replacing the separate hint row
- `/config` search now matches option values (e.g. searching "vim" finds the Editor mode setting)
- `/doctor` can now be opened while Claude is responding, without waiting for the current turn to finish
- `/reload-plugins` and background plugin auto-update now auto-install missing plugin dependencies from marketplaces you've already added
- Bash tool now surfaces a hint when `gh` commands hit GitHub's API rate limit, so agents can back off instead of retrying
- The Usage tab in Settings now shows your 5-hour and weekly usage immediately and no longer fails when the usage endpoint is rate-limited
- Agent frontmatter `hooks:` now fire when running as a main-thread agent via `--agent`
- Slash command menu now shows "No commands match" when your filter has zero results, instead of disappearing
- Security: sandbox auto-allow no longer bypasses the dangerous-path safety check for `rm`/`rmdir` targeting `/`, `$HOME`, or other critical system directories
- Claude Code and installer now use `https://downloads.claude.ai/claude-code-releases` instead of `https://storage.googleapis.com/claude-code-dist-86c565f3-f756-42ad-8dfa-d59b1c096819/claude-code-releases`
- Fixed Devanagari and other Indic scripts rendering with broken column alignment in the terminal UI
- Fixed Ctrl+- not triggering undo in terminals using the Kitty keyboard protocol (iTerm2, Ghostty, kitty, WezTerm, Windows Terminal)
- Fixed Cmd+Left/Right not jumping to line start/end in terminals that use the Kitty keyboard protocol (Warp fullscreen, kitty, Ghostty, WezTerm)
- Fixed Ctrl+Z hanging the terminal when Claude Code is launched via a wrapper process (e.g. `npx`, `bun run`)
- Fixed scrollback duplication in inline mode where resizing the terminal or large output bursts would repeat earlier conversation history
- Fixed modal search dialogs overflowing the screen at short terminal heights, hiding the search box and keyboard hints
- Fixed scattered blank cells and disappearing composer chrome in the VS Code integrated terminal during scrolling
- Fixed an intermittent API 400 error related to cache control TTL ordering that could occur when a parallel request completed during request setup
- Fixed `/branch` rejecting conversations with transcripts larger than 50MB
- Fixed `/resume` silently showing an empty conversation on large session files instead of reporting the load error
- Fixed `/plugin` Installed tab showing the same item twice when it appears under Needs attention or Favorites
- Fixed `/update` and `/tui` not working after entering a worktree mid-session

## 2.1.114

- Fixed a crash in the permission dialog when an agent teams teammate requested tool permission

## 2.1.113

- Changed the CLI to spawn a native Claude Code binary (via a per-platform optional dependency) instead of bundled JavaScript
- Added `sandbox.network.deniedDomains` setting to block specific domains even when a broader `allowedDomains` wildcard would otherwise permit them
- Fullscreen mode: Shift+↑/↓ now scrolls the viewport when extending a selection past the visible edge
- `Ctrl+A` and `Ctrl+E` now move to the start/end of the current logical line in multiline input, matching readline behavior
- Windows: `Ctrl+Backspace` now deletes the previous word
- Long URLs in responses and bash output stay clickable when they wrap across lines (in terminals with OSC 8 hyperlinks)
- Improved `/loop`: pressing Esc now cancels pending wakeups, and wakeups display as "Claude resuming /loop wakeup" for clarity
- `/extra-usage` now works from Remote Control (mobile/web) clients
- Remote Control clients can now query `@`-file autocomplete suggestions
- Improved `/ultrareview`: faster launch with parallelized checks, diffstat in the launch dialog, and animated launching state
- Subagents that stall mid-stream now fail with a clear error after 10 minutes instead of hanging silently
- Bash tool: multi-line commands whose first line is a comment now show the full command in the transcript, closing a UI-spoofing vector
- Running `cd <current-directory> && git …` no longer triggers a permission prompt when the `cd` is a no-op
- Security: on macOS, `/private/{etc,var,tmp,home}` paths are now treated as dangerous removal targets under `Bash(rm:*)` allow rules
- Security: Bash deny rules now match commands wrapped in `env`/`sudo`/`watch`/`ionice`/`setsid` and similar exec wrappers
- Security: `Bash(find:*)` allow rules no longer auto-approve `find -exec`/`-delete`
- Fixed MCP concurrent-call timeout handling where a message for one tool call could silently disarm another call's watchdog
- Fixed Cmd-backspace / `Ctrl+U` to once again delete from the cursor to the start of the line
- Fixed markdown tables breaking when a cell contains an inline code span with a pipe character
- Fixed session recap auto-firing while composing unsent text in the prompt
- Fixed `/copy` "Full response" not aligning markdown table columns for pasting into GitHub, Notion, or Slack
- Fixed messages typed while viewing a running subagent being hidden from its transcript and misattributed to the parent AI
- Fixed Bash `dangerouslyDisableSandbox` running commands outside the sandbox without a permission prompt
- Fixed `/effort auto` confirmation — now says "Effort level set to max" to match the status bar label
- Fixed the "copied N chars" toast overcounting emoji and other multi-code-unit characters
- Fixed `/insights` crashing with `EBUSY` on Windows
- Fixed exit confirmation dialog mislabeling one-shot scheduled tasks as recurring — now shows a countdown
- Fixed slash/@ completion menu not sitting flush against the prompt border in fullscreen mode
- Fixed `CLAUDE_CODE_EXTRA_BODY` `output_config.effort` causing 400 errors on subagent calls to models that don't support effort and on Vertex AI
- Fixed prompt cursor disappearing when `NO_COLOR` is set
- Fixed `ToolSearch` ranking so pasted MCP tool names surface the actual tool instead of description-matching siblings
- Fixed compacting a resumed long-context session failing with "Extra usage is required for long context requests"
- Fixed `plugin install` succeeding when a dependency version conflicts with an already-installed plugin — now reports `range-conflict`
- Fixed "Refine with Ultraplan" not showing the remote session URL in the transcript
- Fixed SDK image content blocks that fail to process crashing the session — now degrade to a text placeholder
- Fixed Remote Control sessions not streaming subagent transcripts
- Fixed Remote Control sessions not being archived when Claude Code exits
- Fixed `thinking.type.enabled is not supported` 400 error when using Opus 4.7 via a Bedrock Application Inference Profile ARN

## 2.1.112

- Fixed "claude-opus-4-7 is temporarily unavailable" for auto mode

## 2.1.111

- Claude Opus 4.7 xhigh is now available! Use /effort to tune speed vs. intelligence
- Auto mode is now available for Max subscribers when using Opus 4.7
- Added `xhigh` effort level for Opus 4.7, sitting between `high` and `max`. Available via `/effort`, `--effort`, and the model picker; other models fall back to `high`
- `/effort` now opens an interactive slider when called without arguments, with arrow-key navigation between levels and Enter to confirm
- Added "Auto (match terminal)" theme option that matches your terminal's dark/light mode — select it from `/theme`
- Added `/less-permission-prompts` skill — scans transcripts for common read-only Bash and MCP tool calls and proposes a prioritized allowlist for `.claude/settings.json`
- Added `/ultrareview` for running comprehensive code review in the cloud using parallel multi-agent analysis and critique — invoke with no arguments to review your current branch, or `/ultrareview <PR#>` to fetch and review a specific GitHub PR
- Auto mode no longer requires `--enable-auto-mode`
- Windows: PowerShell tool is progressively rolling out. Opt in or out with `CLAUDE_CODE_USE_POWERSHELL_TOOL`. On Linux and macOS, enable with `CLAUDE_CODE_USE_POWERSHELL_TOOL=1` (requires `pwsh` on PATH)
- Read-only bash commands with glob patterns (e.g. `ls *.ts`) and commands starting with `cd <project-dir> &&` no longer trigger a permission prompt
- Suggest the closest matching subcommand when `claude <word>` is invoked with a near-miss typo (e.g. `claude udpate` → "Did you mean `claude update`?")
- Plan files are now named after your prompt (e.g. `fix-auth-race-snug-otter.md`) instead of purely random words
- Improved `/setup-vertex` and `/setup-bedrock` to show the actual `settings.json` path when `CLAUDE_CONFIG_DIR` is set, seed model candidates from existing pins on re-run, and offer a "with 1M context" option for supported models
- `/skills` menu now supports sorting by estimated token count — press `t` to toggle
- `Ctrl+U` now clears the entire input buffer (previously: delete to start of line); press `Ctrl+Y` to restore
- `Ctrl+L` now forces a full screen redraw in addition to clearing the prompt input
- Transcript view footer now shows `[` (dump to scrollback) and `v` (open in editor) shortcuts
- The "+N lines" marker for truncated long pastes is now a full-width rule for easier scanning
- Headless `--output-format stream-json` now includes `plugin_errors` on the init event when plugins are demoted for unsatisfied dependencies
- Added `OTEL_LOG_RAW_API_BODIES` environment variable to emit full API request and response bodies as OpenTelemetry log events for debugging
- Suppressed spurious decompression, network, and transient error messages that could appear in the TUI during normal operation
- Reverted the v2.1.110 cap on non-streaming fallback retries — it traded long waits for more outright failures during API overload
- Fixed terminal display tearing (random characters, drifting input) in iTerm2 + tmux setups when terminal notifications are sent
- Fixed `@` file suggestions re-scanning the entire project on every turn in non-git working directories, and showing only config files in freshly-initialized git repos with no tracked files
- Fixed LSP diagnostics from before an edit appearing after it, causing the model to re-read files it just edited
- Fixed tab-completing `/resume` immediately resuming an arbitrary titled session instead of showing the session picker
- Fixed `/context` grid rendering with extra blank lines between rows
- Fixed `/clear` dropping the session name set by `/rename`, causing statusline output to lose `session_name`
- Improved plugin error handling: dependency errors now distinguish conflicting, invalid, and overly complex version requirements; fixed stale resolved versions after `plugin update`; `plugin install` now recovers from interrupted prior installs
- Fixed Claude calling a non-existent `commit` skill and showing "Unknown skill: commit" for users without a custom `/commit` command
- Fixed 429 rate-limit errors on Bedrock/Vertex/Foundry referencing status.claude.com (it only covers Anthropic-operated providers)
- Fixed feedback surveys appearing back-to-back after dismissing one
- Fixed bare URLs in bash/PowerShell/MCP tool output being unclickable when the terminal wraps them across lines
- Windows: `CLAUDE_ENV_FILE` and SessionStart hook environment files now apply (previously a no-op)
- Windows: permission rules with drive-letter paths are now correctly root-anchored, and paths differing only by drive-letter case are recognized as the same path

## 2.1.110

- Added `/tui` command and `tui` setting — run `/tui fullscreen` to switch to flicker-free rendering in the same conversation
- Added push notification tool — Claude can send mobile push notifications when Remote Control and "Push when Claude decides" config are enabled
- Changed `Ctrl+O` to toggle between normal and verbose transcript only; focus view is now toggled separately with the new `/focus` command
- Added `autoScrollEnabled` config to disable conversation auto-scroll in fullscreen mode
- Added option to show Claude's last response as commented context in the `Ctrl+G` external editor (enable via `/config`)
- Improved `/plugin` Installed tab — items needing attention and favorites appear at the top, disabled items are hidden behind a fold, and `f` favorites the selected item
- Improved `/doctor` to warn when an MCP server is defined in multiple config scopes with different endpoints
- `--resume`/`--continue` now resurrects unexpired scheduled tasks
- `/context`, `/exit`, and `/reload-plugins` now work from Remote Control (mobile/web) clients
- Write tool now informs the model when you edit the proposed content in the IDE diff before accepting
- Bash tool now enforces the documented maximum timeout instead of accepting arbitrarily large values
- SDK/headless sessions now read `TRACEPARENT`/`TRACESTATE` from the environment for distributed trace linking
- Session recap is now enabled for users with telemetry disabled (Bedrock, Vertex, Foundry, `DISABLE_TELEMETRY`). Opt out via `/config` or `CLAUDE_CODE_ENABLE_AWAY_SUMMARY=0`.
- Fixed MCP tool calls hanging indefinitely when the server connection drops mid-response on SSE/HTTP transports
- Fixed non-streaming fallback retries causing multi-minute hangs when the API is unreachable
- Fixed session recap, local slash-command output, and other system status lines not appearing in focus mode
- Fixed high CPU usage in fullscreen when text is selected while a tool is running
- Fixed plugin install not honoring dependencies declared in `plugin.json` when the marketplace entry omits them; `/plugin` install now lists auto-installed dependencies
- Fixed skills with `disable-model-invocation: true` failing when invoked via `/<skill>` mid-message
- Fixed `--resume` sometimes showing the first prompt instead of the `/rename` name for sessions still running or exited uncleanly
- Fixed queued messages briefly appearing twice during multi-tool-call turns
- Fixed session cleanup not removing the full session directory including subagent transcripts
- Fixed dropped keystrokes after the CLI relaunches (e.g. `/tui`, provider setup wizards)
- Fixed garbled startup rendering in macOS Terminal.app and other terminals that don't support synchronized output
- Hardened "Open in editor" actions against command injection from untrusted filenames
- Fixed `PermissionRequest` hooks returning `updatedInput` not being re-checked against `permissions.deny` rules; `setMode:'bypassPermissions'` updates now respect `disableBypassPermissionsMode`
- Fixed `PreToolUse` hook `additionalContext` being dropped when the tool call fails
- Fixed stdio MCP servers that print stray non-JSON lines to stdout being disconnected on the first stray line (regression in 2.1.105)
- Fixed headless/SDK session auto-title firing an extra Haiku request when `CLAUDE_CODE_DISABLE_NONESSENTIAL_TRAFFIC` or `CLAUDE_CODE_DISABLE_TERMINAL_TITLE` is set
- Fixed potential excessive memory allocation when piped (non-TTY) Ink output contains a single very wide line
- Fixed `/skills` menu not scrolling when the list overflows the modal in fullscreen mode
- Fixed Remote Control sessions showing a generic error instead of prompting for re-login when the session is too old
- Fixed Remote Control session renames from claude.ai not persisting the title to the local CLI session

## 2.1.109

- Improved the extended-thinking indicator with a rotating progress hint

## 2.1.108

- Added `ENABLE_PROMPT_CACHING_1H` env var to opt into 1-hour prompt cache TTL on API key, Bedrock, Vertex, and Foundry (`ENABLE_PROMPT_CACHING_1H_BEDROCK` is deprecated but still honored), and `FORCE_PROMPT_CACHING_5M` to force 5-minute TTL
- Added recap feature to provide context when returning to a session, configurable in `/config` and manually invocable with `/recap`; force with `CLAUDE_CODE_ENABLE_AWAY_SUMMARY` if telemetry disabled.
- The model can now discover and invoke built-in slash commands like `/init`, `/review`, and `/security-review` via the Skill tool
- `/undo` is now an alias for `/rewind`
- Improved `/model` to warn before switching models mid-conversation, since the next response re-reads the full history uncached
- Improved `/resume` picker to default to sessions from the current directory; press `Ctrl+A` to show all projects
- Improved error messages: server rate limits are now distinguished from plan usage limits; 5xx/529 errors show a link to status.claude.com; unknown slash commands suggest the closest match
- Reduced memory footprint for file reads, edits, and syntax highlighting by loading language grammars on demand
- Added "verbose" indicator when viewing the detailed transcript (`Ctrl+O`)
- Added a warning at startup when prompt caching is disabled via `DISABLE_PROMPT_CACHING*` environment variables
- Fixed paste not working in the `/login` code prompt (regression in 2.1.105)
- Fixed subscribers who set `DISABLE_TELEMETRY` falling back to 5-minute prompt cache TTL instead of 1 hour
- Fixed Agent tool prompting for permission in auto mode when the safety classifier's transcript exceeded its context window
- Fixed Bash tool producing no output when `CLAUDE_ENV_FILE` (e.g. `~/.zprofile`) ends with a `#` comment line
- Fixed `claude --resume <session-id>` losing the session's custom name and color set via `/rename`
- Fixed session titles showing placeholder example text when the first message is a short greeting
- Fixed terminal escape codes appearing as garbage text in the prompt input after `--teleport`
- Fixed `/feedback` retry: pressing Enter to resubmit after a failure now works without first editing the description
- Fixed `--teleport` and `--resume <id>` precondition errors (e.g. dirty git tree, session not found) exiting silently instead of showing the error message
- Fixed Remote Control session titles set in the web UI being overwritten by auto-generated titles after the third message
- Fixed `--resume` truncating sessions when the transcript contained a self-referencing message
- Fixed transcript write failures (e.g., disk full) being silently dropped instead of being logged
- Fixed diacritical marks (accents, umlauts, cedillas) being dropped from responses when the `language` setting is configured
- Fixed policy-managed plugins never auto-updating when running from a different project than where they were first installed

## 2.1.107

- Show thinking hints sooner during long operations

## 2.1.105

- Added `path` parameter to the `EnterWorktree` tool to switch into an existing worktree of the current repository
- Added PreCompact hook support: hooks can now block compaction by exiting with code 2 or returning `{"decision":"block"}`
- Added background monitor support for plugins via a top-level `monitors` manifest key that auto-arms at session start or on skill invoke
- `/proactive` is now an alias for `/loop`
- Improved stalled API stream handling: streams now abort after 5 minutes of no data and retry non-streaming instead of hanging indefinitely
- Improved network error messages: connection errors now show a retry message immediately instead of a silent spinner
- Improved file write display: long single-line writes (e.g. minified JSON) are now truncated in the UI instead of paginating across many screens
- Improved `/doctor` layout with status icons; press `f` to have Claude fix reported issues
- Improved `/config` labels and descriptions for clarity
- Improved skill description handling: raised the listing cap from 250 to 1,536 characters and added a startup warning when descriptions are truncated
- Improved `WebFetch` to strip `<style>` and `<script>` contents from fetched pages so CSS-heavy pages no longer exhaust the content budget before reaching actual text
- Improved stale agent worktree cleanup to remove worktrees whose PR was squash-merged instead of keeping them indefinitely
- Improved MCP large-output truncation prompt to give format-specific recipes (e.g. `jq` for JSON, computed Read chunk sizes for text)
- Fixed images attached to queued messages (sent while Claude is working) being dropped
- Fixed screen going blank when the prompt input wraps to a second line in long conversations
- Fixed leading whitespace getting copied when selecting multi-line assistant responses in fullscreen mode
- Fixed leading whitespace being trimmed from assistant messages, breaking ASCII art and indented diagrams
- Fixed garbled bash output when commands print clickable file links (e.g. Python `rich`/`loguru` logging)
- Fixed alt+enter not inserting a newline in terminals using ESC-prefix alt encoding, and Ctrl+J not inserting a newline (regression in 2.1.100)
- Fixed duplicate "Creating worktree" text in EnterWorktree/ExitWorktree tool display
- Fixed queued user prompts disappearing from focus mode
- Fixed one-shot scheduled tasks re-firing repeatedly when the file watcher missed the post-fire cleanup
- Fixed inbound channel notifications being silently dropped after the first message for Team/Enterprise users
- Fixed marketplace plugins with `package.json` and lockfile not having dependencies installed automatically after install/update
- Fixed marketplace auto-update leaving the official marketplace in a broken state when a plugin process holds files open during the update
- Fixed "Resume this session with..." hint not printing on exit after `/resume`, `--worktree`, or `/branch`
- Fixed feedback survey shortcut keys firing when typed at the end of a longer prompt
- Fixed stdio MCP server emitting malformed (non-JSON) output hanging the session instead of failing fast with "Connection closed"
- Fixed MCP tools missing on the first turn of headless/remote-trigger sessions when MCP servers connect asynchronously
- Fixed `/model` picker on AWS Bedrock in non-US regions persisting invalid `us.*` model IDs to `settings.json` when inference profile discovery is still in-flight
- Fixed 429 rate-limit errors showing a raw JSON dump instead of a clean message for API-key, Bedrock, and Vertex users
- Fixed crash on resume when session contains malformed text blocks
- Fixed `/help` dropping the tab bar, Shortcuts heading, and footer at short terminal heights
- Fixed malformed keybinding entry values in `keybindings.json` being silently loaded instead of rejected with a clear error
- Fixed `CLAUDE_CODE_DISABLE_NONESSENTIAL_TRAFFIC` in one project's settings permanently disabling usage metrics for all projects on the machine
- Fixed washed-out 16-color palette when using Ghostty, Kitty, Alacritty, WezTerm, foot, rio, or Contour over SSH/mosh
- Fixed Bash tool suggesting `acceptEdits` permission mode when exiting plan mode would downgrade from a higher permission level

## 2.1.101

- Added `/team-onboarding` command to generate a teammate ramp-up guide from your local Claude Code usage
- Added OS CA certificate store trust by default, so enterprise TLS proxies work without extra setup (set `CLAUDE_CODE_CERT_STORE=bundled` to use only bundled CAs)
- `/ultraplan` and other remote-session features now auto-create a default cloud environment instead of requiring web setup first
- Improved brief mode to retry once when Claude responds with plain text instead of a structured message
- Improved focus mode: Claude now writes more self-contained summaries since it knows you only see its final message
- Improved tool-not-available errors to explain why and how to proceed when the model calls a tool that exists but isn't available in the current context
- Improved rate-limit retry messages to show which limit was hit and when it resets instead of an opaque seconds countdown
- Improved refusal error messages to include the API-provided explanation when available
- Improved `claude -p --resume <name>` to accept session titles set via `/rename` or `--name`
- Improved settings resilience: an unrecognized hook event name in `settings.json` no longer causes the entire file to be ignored
- Improved plugin hooks from plugins force-enabled by managed settings to run when `allowManagedHooksOnly` is set
- Improved `/plugin` and `claude plugin update` to show a warning when the marketplace could not be refreshed, instead of silently reporting a stale version
- Improved plan mode to hide the "Refine with Ultraplan" option when the user's org or auth setup can't reach Claude Code on the web
- Improved beta tracing to honor `OTEL_LOG_USER_PROMPTS`, `OTEL_LOG_TOOL_DETAILS`, and `OTEL_LOG_TOOL_CONTENT`; sensitive span attributes are no longer emitted unless opted in
- Improved SDK `query()` to clean up subprocess and temp files when consumers `break` from `for await` or use `await using`
- Fixed a command injection vulnerability in the POSIX `which` fallback used by LSP binary detection
- Fixed a memory leak where long sessions retained dozens of historical copies of the message list in the virtual scroller
- Fixed `--resume`/`--continue` losing conversation context on large sessions when the loader anchored on a dead-end branch instead of the live conversation
- Fixed `--resume` chain recovery bridging into an unrelated subagent conversation when a subagent message landed near a main-chain write gap
- Fixed a crash on `--resume` when a persisted Edit/Write tool result was missing its `file_path`
- Fixed a hardcoded 5-minute request timeout that aborted slow backends (local LLMs, extended thinking, slow gateways) regardless of `API_TIMEOUT_MS`
- Fixed `permissions.deny` rules not overriding a PreToolUse hook's `permissionDecision: "ask"` — previously the hook could downgrade a deny into a prompt
- Fixed `--setting-sources` without `user` causing background cleanup to ignore `cleanupPeriodDays` and delete conversation history older than 30 days
- Fixed Bedrock SigV4 authentication failing with 403 when `ANTHROPIC_AUTH_TOKEN`, `apiKeyHelper`, or `ANTHROPIC_CUSTOM_HEADERS` set an Authorization header
- Fixed `claude -w <name>` failing with "already exists" after a previous session's worktree cleanup left a stale directory
- Fixed subagents not inheriting MCP tools from dynamically-injected servers
- Fixed sub-agents running in isolated worktrees being denied Read/Edit access to files inside their own worktree
- Fixed sandboxed Bash commands failing with `mktemp: No such file or directory` after a fresh boot
- Fixed `claude mcp serve` tool calls failing with "Tool execution failed" in MCP clients that validate `outputSchema`
- Fixed `RemoteTrigger` tool's `run` action sending an empty body and being rejected by the server
- Fixed several `/resume` picker issues: narrow default view hiding sessions from other projects, unreachable preview on Windows Terminal, incorrect cwd in worktrees, session-not-found errors not surfacing in stderr, terminal title not being set, and resume hint overlapping the prompt input
- Fixed Grep tool ENOENT when the embedded ripgrep binary path becomes stale (VS Code extension auto-update, macOS App Translocation); now falls back to system `rg` and self-heals mid-session
- Fixed `/btw` writing a copy of the entire conversation to disk on every use
- Fixed `/context` Free space and Messages breakdown disagreeing with the header percentage
- Fixed several plugin issues: slash commands resolving to the wrong plugin with duplicate `name:` frontmatter, `/plugin update` failing with `ENAMETOOLONG`, Discover showing already-installed plugins, directory-source plugins loading from a stale version cache, and skills not honoring `context: fork` and `agent` frontmatter fields
- Fixed the `/mcp` menu offering OAuth-specific actions for MCP servers configured with `headersHelper`; Reconnect is now offered instead to re-invoke the helper script
- Fixed `ctrl+]`, `ctrl+\`, and `ctrl+^` keybindings not firing in terminals that send raw C0 control bytes (Terminal.app, default iTerm2, xterm)
- Fixed `/login` OAuth URL rendering with padding that prevented clean mouse selection
- Fixed rendering issues: flicker in non-fullscreen mode when content above the visible area changed, terminal scrollback being wiped during long sessions in non-fullscreen mode, and mouse-scroll escape sequences occasionally leaking into the prompt as text
- Fixed crash when `settings.json` env values are numbers instead of strings
- Fixed in-app settings writes (e.g. `/add-dir --remember`, `/config`) not refreshing the in-memory snapshot, preventing removed directories from being revoked mid-session
- Fixed custom keybindings (`~/.claude/keybindings.json`) not loading on Bedrock, Vertex, and other third-party providers
- Fixed `claude --continue -p` not correctly continuing sessions created by `-p` or the SDK
- Fixed several Remote Control issues: worktrees removed on session crash, connection failures not persisting in the transcript, spurious "Disconnected" indicator in brief mode for local sessions, and `/remote-control` failing over SSH when only `CLAUDE_CODE_ORGANIZATION_UUID` is set
- Fixed `/insights` sometimes omitting the report file link from its response
- [VSCode] Fixed the file attachment below the chat input not clearing when the last editor tab is closed

## 2.1.98

- Added interactive Google Vertex AI setup wizard accessible from the login screen when selecting "3rd-party platform", guiding you through GCP authentication, project and region configuration, credential verification, and model pinning
- Added `CLAUDE_CODE_PERFORCE_MODE` env var: when set, Edit/Write/NotebookEdit fail on read-only files with a `p4 edit` hint instead of silently overwriting them
- Added Monitor tool for streaming events from background scripts
- Added subprocess sandboxing with PID namespace isolation on Linux when `CLAUDE_CODE_SUBPROCESS_ENV_SCRUB` is set, and `CLAUDE_CODE_SCRIPT_CAPS` env var to limit per-session script invocations
- Added `--exclude-dynamic-system-prompt-sections` flag to print mode for improved cross-user prompt caching
- Added `workspace.git_worktree` to the status line JSON input, set whenever the current directory is inside a linked git worktree
- Added W3C `TRACEPARENT` env var to Bash tool subprocesses when OTEL tracing is enabled, so child-process spans correctly parent to Claude Code's trace tree
- LSP: Claude Code now identifies itself to language servers via `clientInfo` in the initialize request
- Fixed a Bash tool permission bypass where a backslash-escaped flag could be auto-allowed as read-only and lead to arbitrary code execution
- Fixed compound Bash commands bypassing forced permission prompts for safety checks and explicit ask rules in auto and bypass-permissions modes
- Fixed read-only commands with env-var prefixes not prompting unless the var is known-safe (`LANG`, `TZ`, `NO_COLOR`, etc.)
- Fixed redirects to `/dev/tcp/...` or `/dev/udp/...` not prompting instead of auto-allowing
- Fixed stalled streaming responses timing out instead of falling back to non-streaming mode
- Fixed 429 retries burning all attempts in ~13s when the server returns a small `Retry-After` — exponential backoff now applies as a minimum
- Fixed MCP OAuth `oauth.authServerMetadataUrl` config override not being honored on token refresh after restart, affecting ADFS and similar IdPs
- Fixed capital letters being dropped to lowercase on xterm and VS Code integrated terminal when the kitty keyboard protocol is active
- Fixed macOS text replacements deleting the trigger word instead of inserting the substitution
- Fixed `--dangerously-skip-permissions` being silently downgraded to accept-edits mode after approving a write to a protected path via Bash
- Fixed managed-settings allow rules remaining active after an admin removed them, until process restart
- Fixed `permissions.additionalDirectories` changes not applying mid-session — removed directories lose access immediately and added ones work without restart
- Fixed removing a directory from `additionalDirectories` revoking access to the same directory passed via `--add-dir`
- Fixed `Bash(cmd:*)` and `Bash(git commit *)` wildcard permission rules failing to match commands with extra spaces or tabs
- Fixed `Bash(...)` deny rules being downgraded to a prompt for piped commands that mix `cd` with other segments
- Fixed false Bash permission prompts for `cut -d /`, `paste -d /`, `column -s /`, `awk '{print $1}' file`, and filenames containing `%`
- Fixed permission rules with names matching JavaScript prototype properties (e.g. `toString`) causing `settings.json` to be silently ignored
- Fixed agent team members not inheriting the leader's permission mode when using `--dangerously-skip-permissions`
- Fixed a crash in fullscreen mode when hovering over MCP tool results
- Fixed copying wrapped URLs in fullscreen mode inserting spaces at line breaks
- Fixed file-edit diffs disappearing from the UI on `--resume` when the edited file was larger than 10KB
- Fixed several `/resume` picker issues: `--resume <name>` opening uneditable, filter reload wiping search state, empty list swallowing arrow keys, cross-project staleness, and transient task-status text replacing conversation summaries
- Fixed `/export` not honoring absolute paths and `~`, and silently rewriting user-supplied extensions to `.txt`
- Fixed `/effort max` being denied for unknown or future model IDs
- Fixed slash command picker breaking when a plugin's frontmatter `name` is a YAML boolean keyword
- Fixed rate-limit upsell text being hidden after message remounts
- Fixed MCP tools with `_meta["anthropic/maxResultSizeChars"]` not bypassing the token-based persist layer
- Fixed voice mode leaking dozens of space characters into the input when re-holding the push-to-talk key while the previous transcript is still processing
- Fixed `DISABLE_AUTOUPDATER` not fully suppressing the npm registry version check and symlink modification on npm-based installs
- Fixed a memory leak where Remote Control permission handler entries were retained for the lifetime of the session
- Fixed background subagents that fail with an error not reporting partial progress to the parent agent
- Fixed prompt-type Stop/SubagentStop hooks failing on long sessions, and hook evaluator API errors showing "JSON validation failed" instead of the real message
- Fixed feedback survey rendering when dismissed
- Fixed Bash `grep -f FILE` / `rg -f FILE` not prompting when reading a pattern file outside the working directory
- Fixed stale subagent worktree cleanup removing worktrees that contain untracked files
- Fixed `sandbox.network.allowMachLookup` not taking effect on macOS
- Improved `/resume` filter hint labels and added project/worktree/branch names in the filter indicator
- Improved footer indicators (Focus, notifications) to stay on the mode-indicator row instead of wrapping at narrow terminal widths
- Improved `/agents` with a tabbed layout: a Running tab shows live subagents, and the Library tab adds Run agent and View running instance actions
- Improved `/reload-plugins` to pick up plugin-provided skills without requiring a restart
- Improved Accept Edits mode to auto-approve filesystem commands prefixed with safe env vars or process wrappers
- Improved Vim mode: `j`/`k` in NORMAL mode now navigate history and select the footer pill at the input boundary
- Improved hook errors in the transcript to include the first line of stderr for self-diagnosis without `--debug`
- Improved OTEL tracing: interaction spans now correctly wrap full turns under concurrent SDK calls, and headless turns end spans per-turn
- Improved transcript entries to carry final token usage instead of streaming placeholders
- Updated the `/claude-api` skill to cover Managed Agents alongside Claude API
- [VSCode] Fixed false-positive "requires git-bash" error on Windows when `CLAUDE_CODE_GIT_BASH_PATH` is set or Git is installed at a default location
- Fixed `CLAUDE_CODE_MAX_CONTEXT_TOKENS` to honor `DISABLE_COMPACT` when it is set.
- Dropped `/compact` hints when `DISABLE_COMPACT` is set.

## 2.1.97

- Added focus view toggle (`Ctrl+O`) in `NO_FLICKER` mode showing prompt, one-line tool summary with edit diffstats, and final response
- Added `refreshInterval` status line setting to re-run the status line command every N seconds
- Added `workspace.git_worktree` to the status line JSON input, set when the current directory is inside a linked git worktree
- Added `● N running` indicator in `/agents` next to agent types with live subagent instances
- Added syntax highlighting for Cedar policy files (`.cedar`, `.cedarpolicy`)
- Fixed `--dangerously-skip-permissions` being silently downgraded to accept-edits mode after approving a write to a protected path
- Fixed and hardened Bash tool permissions, tightening checks around env-var prefixes and network redirects, and reducing false prompts on common commands
- Fixed permission rules with names matching JavaScript prototype properties (e.g. `toString`) causing `settings.json` to be silently ignored
- Fixed managed-settings allow rules remaining active after an admin removed them until process restart
- Fixed `permissions.additionalDirectories` changes in settings not applying mid-session
- Fixed removing a directory from `settings.permissions.additionalDirectories` revoking access to the same directory passed via `--add-dir`
- Fixed MCP HTTP/SSE connections accumulating ~50 MB/hr of unreleased buffers when servers reconnect
- Fixed MCP OAuth `oauth.authServerMetadataUrl` not being honored on token refresh after restart, fixing ADFS and similar IdPs
- Fixed 429 retries burning all attempts in ~13 seconds when the server returns a small `Retry-After` — exponential backoff now applies as a minimum
- Fixed rate-limit upgrade options disappearing after context compaction
- Fixed several `/resume` picker issues: `--resume <name>` opening uneditable, Ctrl+A reload wiping search, empty list swallowing navigation, task-status text replacing conversation summary, and cross-project staleness
- Fixed file-edit diffs disappearing on `--resume` when the edited file was larger than 10KB
- Fixed `--resume` cache misses and lost mid-turn input from attachment messages not being saved to the transcript
- Fixed messages typed while Claude is working not being persisted to the transcript
- Fixed prompt-type `Stop`/`SubagentStop` hooks failing on long sessions, and hook evaluator API errors displaying "JSON validation failed" instead of the actual message
- Fixed subagents with worktree isolation or `cwd:` override leaking their working directory back to the parent session's Bash tool
- Fixed compaction writing duplicate multi-MB subagent transcript files on prompt-too-long retries
- Fixed `claude plugin update` reporting "already at the latest version" for git-based marketplace plugins when the remote had newer commits
- Fixed slash command picker breaking when a plugin's frontmatter `name` is a YAML boolean keyword
- Fixed copying wrapped URLs in `NO_FLICKER` mode inserting spaces at line breaks
- Fixed scroll rendering artifacts in `NO_FLICKER` mode when running inside zellij
- Fixed a crash in `NO_FLICKER` mode when hovering over MCP tool results
- Fixed a `NO_FLICKER` mode memory leak where API retries left stale streaming state
- Fixed slow mouse-wheel scrolling in `NO_FLICKER` mode on Windows Terminal
- Fixed custom status line not displaying in `NO_FLICKER` mode on terminals shorter than 24 rows
- Fixed Shift+Enter and Alt/Cmd+arrow shortcuts not working in Warp with `NO_FLICKER` mode
- Fixed Korean/Japanese/Unicode text becoming garbled when copied in no-flicker mode on Windows
- Fixed Bedrock SigV4 authentication failing when `AWS_BEARER_TOKEN_BEDROCK` or `ANTHROPIC_BEDROCK_BASE_URL` are set to empty strings (as GitHub Actions does for unset inputs)
- Improved Accept Edits mode to auto-approve filesystem commands prefixed with safe env vars or process wrappers (e.g. `LANG=C rm foo`, `timeout 5 mkdir out`)
- Improved auto mode and bypass-permissions mode to auto-approve sandbox network access prompts
- Improved sandbox: `sandbox.network.allowMachLookup` now takes effect on macOS
- Improved image handling: pasted and attached images are now compressed to the same token budget as images read via the Read tool
- Improved slash command and `@`-mention completion to trigger after CJK sentence punctuation, so Japanese/Chinese input no longer requires a space before `/` or `@`
- Improved Bridge sessions to show the local git repo, branch, and working directory on the claude.ai session card
- Improved footer layout: indicators (Focus, notifications) now stay on the mode-indicator row instead of wrapping below
- Improved context-low warning to show as a transient footer notification instead of a persistent row
- Improved markdown blockquotes to show a continuous left bar across wrapped lines
- Improved session transcript size by skipping empty hook entries and capping stored pre-edit file copies
- Improved transcript accuracy: per-block entries now carry the final token usage instead of the streaming placeholder
- Improved Bash tool OTEL tracing: subprocesses now inherit a W3C `TRACEPARENT` env var when tracing is enabled
- Updated `/claude-api` skill to cover Managed Agents alongside the Claude API

## 2.1.96

- Fixed Bedrock requests failing with `403 "Authorization header is missing"` when using `AWS_BEARER_TOKEN_BEDROCK` or `CLAUDE_CODE_SKIP_BEDROCK_AUTH` (regression in 2.1.94)

## 2.1.94

- Added support for Amazon Bedrock powered by Mantle, set `CLAUDE_CODE_USE_MANTLE=1`
- Changed default effort level from medium to high for API-key, Bedrock/Vertex/Foundry, Team, and Enterprise users (control this with `/effort`)
- Added compact `Slacked #channel` header with a clickable channel link for Slack MCP send-message tool calls
- Added `keep-coding-instructions` frontmatter field support for plugin output styles
- Added `hookSpecificOutput.sessionTitle` to `UserPromptSubmit` hooks for setting the session title
- Plugin skills declared via `"skills": ["./"]` now use the skill's frontmatter `name` for the invocation name instead of the directory basename, giving a stable name across install methods
- Fixed agents appearing stuck after a 429 rate-limit response with a long Retry-After header — the error now surfaces immediately instead of silently waiting
- Fixed Console login on macOS silently failing with "Not logged in" when the login keychain is locked or its password is out of sync — the error is now surfaced and `claude doctor` diagnoses the fix
- Fixed plugin skill hooks defined in YAML frontmatter being silently ignored
- Fixed plugin hooks failing with "No such file or directory" when `CLAUDE_PLUGIN_ROOT` was not set
- Fixed `${CLAUDE_PLUGIN_ROOT}` resolving to the marketplace source directory instead of the installed cache for local-marketplace plugins on startup
- Fixed scrollback showing the same diff repeated and blank pages in long-running sessions
- Fixed multiline user prompts in the transcript indenting wrapped lines under the `❯` caret instead of under the text
- Fixed Shift+Space inserting the literal word "space" instead of a space character in search inputs
- Fixed hyperlinks opening two browser tabs when clicked inside tmux running in an xterm.js-based terminal (VS Code, Hyper, Tabby)
- Fixed an alt-screen rendering bug where content height changes mid-scroll could leave compounding ghost lines
- Fixed `FORCE_HYPERLINK` environment variable being ignored when set via `settings.json` `env`
- Fixed native terminal cursor not tracking the selected tab in dialogs, so screen readers and magnifiers can follow tab navigation
- Fixed Bedrock invocation of Sonnet 3.5 v2 by using the `us.` inference profile ID
- Fixed SDK/print mode not preserving the partial assistant response in conversation history when interrupted mid-stream
- Improved `--resume` to resume sessions from other worktrees of the same repo directly instead of printing a `cd` command
- Fixed CJK and other multibyte text being corrupted with U+FFFD in stream-json input/output when chunk boundaries split a UTF-8 sequence
- [VSCode] Reduced cold-open subprocess work on starting a session
- [VSCode] Fixed dropdown menus selecting the wrong item when the mouse was over the list while typing or using arrow keys
- [VSCode] Added a warning banner when `settings.json` files fail to parse, so users know their permission rules are not being applied

## 2.1.92

- Added `forceRemoteSettingsRefresh` policy setting: when set, the CLI blocks startup until remote managed settings are freshly fetched, and exits if the fetch fails (fail-closed)
- Added interactive Bedrock setup wizard accessible from the login screen when selecting "3rd-party platform" — guides you through AWS authentication, region configuration, credential verification, and model pinning
- Added per-model and cache-hit breakdown to `/cost` for subscription users
- `/release-notes` is now an interactive version picker
- Remote Control session names now use your hostname as the default prefix (e.g. `myhost-graceful-unicorn`), overridable with `--remote-control-session-name-prefix`
- Pro users now see a footer hint when returning to a session after the prompt cache has expired, showing roughly how many tokens the next turn will send uncached
- Fixed subagent spawning permanently failing with "Could not determine pane count" after tmux windows are killed or renumbered during a long-running session
- Fixed prompt-type Stop hooks incorrectly failing when the small fast model returns `ok:false`, and restored `preventContinuation:true` semantics for non-Stop prompt-type hooks
- Fixed tool input validation failures when streaming emits array/object fields as JSON-encoded strings
- Fixed an API 400 error that could occur when extended thinking produced a whitespace-only text block alongside real content
- Fixed accidental feedback survey submissions from auto-pilot keypresses and consecutive-prompt digit collisions
- Fixed misleading "esc to interrupt" hint appearing alongside "esc to clear" when a text selection exists in fullscreen mode during processing
- Fixed Homebrew install update prompts to use the cask's release channel (`claude-code` → stable, `claude-code@latest` → latest)
- Fixed `ctrl+e` jumping to the end of the next line when already at end of line in multiline prompts
- Fixed an issue where the same message could appear at two positions when scrolling up in fullscreen mode (iTerm2, Ghostty, and other terminals with DEC 2026 support)
- Fixed idle-return "/clear to save X tokens" hint showing cumulative session tokens instead of current context size
- Fixed plugin MCP servers stuck "connecting" on session start when they duplicate a claude.ai connector that is unauthenticated
- Improved Write tool diff computation speed for large files (60% faster on files with tabs/`&`/`$`)
- Removed `/tag` command
- Removed `/vim` command (toggle vim mode via `/config` → Editor mode)
- Linux sandbox now ships the `apply-seccomp` helper in both npm and native builds, restoring unix-socket blocking for sandboxed commands

## 2.1.91

- Added MCP tool result persistence override via `_meta["anthropic/maxResultSizeChars"]` annotation (up to 500K), allowing larger results like DB schemas to pass through without truncation
- Added `disableSkillShellExecution` setting to disable inline shell execution in skills, custom slash commands, and plugin commands
- Added support for multi-line prompts in `claude-cli://open?q=` deep links (encoded newlines `%0A` no longer rejected)
- Plugins can now ship executables under `bin/` and invoke them as bare commands from the Bash tool
- Fixed transcript chain breaks on `--resume` that could lose conversation history when async transcript writes fail silently
- Fixed `cmd+delete` not deleting to start of line on iTerm2, kitty, WezTerm, Ghostty, and Windows Terminal
- Fixed plan mode in remote sessions losing track of the plan file after a container restart, which caused permission prompts on plan edits and an empty plan-approval modal
- Fixed JSON schema validation for `permissions.defaultMode: "auto"` in settings.json
- Fixed Windows version cleanup not protecting the active version's rollback copy
- `/feedback` now explains why it's unavailable instead of disappearing from the slash menu
- Improved `/claude-api` skill guidance for agent design patterns including tool surface decisions, context management, and caching strategy
- Improved performance: faster `stripAnsi` on Bun by routing through `Bun.stripANSI`
- Edit tool now uses shorter `old_string` anchors, reducing output tokens

## 2.1.90

- Added `/powerup` — interactive lessons teaching Claude Code features with animated demos
- Added `CLAUDE_CODE_PLUGIN_KEEP_MARKETPLACE_ON_FAILURE` env var to keep the existing marketplace cache when `git pull` fails, useful in offline environments
- Added `.husky` to protected directories (acceptEdits mode)
- Fixed an infinite loop where the rate-limit options dialog would repeatedly auto-open after hitting your usage limit, eventually crashing the session
- Fixed `--resume` causing a full prompt-cache miss on the first request for users with deferred tools, MCP servers, or custom agents (regression since v2.1.69)
- Fixed `Edit`/`Write` failing with "File content has changed" when a PostToolUse format-on-save hook rewrites the file between consecutive edits
- Fixed `PreToolUse` hooks that emit JSON to stdout and exit with code 2 not correctly blocking the tool call
- Fixed collapsed search/read summary badge appearing multiple times in fullscreen scrollback when a CLAUDE.md file auto-loads during a tool call
- Fixed auto mode not respecting explicit user boundaries ("don't push", "wait for X before Y") even when the action would otherwise be allowed
- Fixed click-to-expand hover text being nearly invisible on light terminal themes
- Fixed UI crash when malformed tool input reached the permission dialog
- Fixed headers disappearing when scrolling `/model`, `/config`, and other selection screens
- Hardened PowerShell tool permission checks: fixed trailing `&` background job bypass, `-ErrorAction Break` debugger hang, archive-extraction TOCTOU, and parse-fail fallback deny-rule degradation
- Improved performance: eliminated per-turn JSON.stringify of MCP tool schemas on cache-key lookup
- Improved performance: SSE transport now handles large streamed frames in linear time (was quadratic)
- Improved performance: SDK sessions with long conversations no longer slow down quadratically on transcript writes
- Improved `/resume` all-projects view to load project sessions in parallel, improving load times for users with many projects
- Changed `--resume` picker to no longer show sessions created by `claude -p` or SDK invocations
- Removed `Get-DnsClientCache` and `ipconfig /displaydns` from auto-allow (DNS cache privacy)

## 2.1.89

- Added `"defer"` permission decision to `PreToolUse` hooks — headless sessions can pause at a tool call and resume with `-p --resume` to have the hook re-evaluate
- Added `CLAUDE_CODE_NO_FLICKER=1` environment variable to opt into flicker-free alt-screen rendering with virtualized scrollback
- Added `PermissionDenied` hook that fires after auto mode classifier denials — return `{retry: true}` to tell the model it can retry
- Added named subagents to `@` mention typeahead suggestions
- Added `MCP_CONNECTION_NONBLOCKING=true` for `-p` mode to skip the MCP connection wait entirely, and bounded `--mcp-config` server connections at 5s instead of blocking on the slowest server
- Auto mode: denied commands now show a notification and appear in `/permissions` → Recent tab where you can retry with `r`
- Fixed `Edit(//path/**)` and `Read(//path/**)` allow rules to check the resolved symlink target, not just the requested path
- Fixed voice push-to-talk not activating for some modifier-combo bindings, and voice mode on Windows failing with "WebSocket upgrade rejected with HTTP 101"
- Fixed Edit/Write tools doubling CRLF on Windows and stripping Markdown hard line breaks (two trailing spaces)
- Fixed `StructuredOutput` schema cache bug causing ~50% failure rate when using multiple schemas
- Fixed memory leak where large JSON inputs were retained as LRU cache keys in long-running sessions
- Fixed a crash when removing a message from very large session files (over 50MB)
- Fixed LSP server zombie state after crash — server now restarts on next request instead of failing until session restart
- Fixed prompt history entries containing CJK or emoji being silently dropped when they fall on a 4KB boundary in `~/.claude/history.jsonl`
- Fixed `/stats` undercounting tokens by excluding subagent usage, and losing historical data beyond 30 days when the stats cache format changes
- Fixed `-p --resume` hangs when the deferred tool input exceeds 64KB or no deferred marker exists, and `-p --continue` not resuming deferred tools
- Fixed `claude-cli://` deep links not opening on macOS
- Fixed MCP tool errors truncating to only the first content block when the server returns multi-element error content
- Fixed skill reminders and other system context being dropped when sending messages with images via the SDK
- Fixed PreToolUse/PostToolUse hooks to receive `file_path` as an absolute path for Write/Edit/Read tools, matching the documented behavior
- Fixed autocompact thrash loop — now detects when context refills to the limit immediately after compacting three times in a row and stops with an actionable error instead of burning API calls
- Fixed prompt cache misses in long sessions caused by tool schema bytes changing mid-session
- Fixed nested CLAUDE.md files being re-injected dozens of times in long sessions that read many files
- Fixed `--resume` crash when transcript contains a tool result from an older CLI version or interrupted write
- Fixed misleading "Rate limit reached" message when the API returned an entitlement error — now shows the actual error with actionable hints
- Fixed hooks `if` condition filtering not matching compound commands (`ls && git push`) or commands with env-var prefixes (`FOO=bar git push`)
- Fixed collapsed search/read group badges duplicating in terminal scrollback during heavy parallel tool use
- Fixed notification `invalidates` not clearing the currently-displayed notification immediately
- Fixed prompt briefly disappearing after submit when background messages arrived during processing
- Fixed Devanagari and other combining-mark text being truncated in assistant output
- Fixed rendering artifacts on main-screen terminals after layout shifts
- Fixed voice mode failing to request microphone permission on macOS Apple Silicon
- Fixed Shift+Enter submitting instead of inserting a newline on Windows Terminal Preview 1.25
- Fixed periodic UI jitter during streaming in iTerm2 when running inside tmux
- Fixed PowerShell tool incorrectly reporting failures when commands like `git push` wrote progress to stderr on Windows PowerShell 5.1
- Fixed a potential out-of-memory crash when the Edit tool was used on very large files (>1 GiB)
- Improved collapsed tool summary to show "Listed N directories" for `ls`/`tree`/`du` instead of "Read N files"
- Improved Bash tool to warn when a formatter/linter command modifies files you have previously read, preventing stale-edit errors
- Improved `@`-mention typeahead to rank source files above MCP resources with similar names
- Improved PowerShell tool prompt with version-appropriate syntax guidance (5.1 vs 7+)
- Changed `Edit` to work on files viewed via `Bash` with `sed -n` or `cat`, without requiring a separate `Read` call first
- Changed hook output over 10,000 characters to be saved to disk with a file path + a 2,000-character preview instead of being injected directly into context
- Changed `cleanupPeriodDays: 0` in settings.json to be rejected with a validation error — it previously silently disabled transcript persistence
- Changed thinking summaries to no longer be generated by default in interactive sessions — set `showThinkingSummaries: true` in settings.json to restore
- Documented `TaskCreated` hook event and its blocking behavior
- Preserved task notifications when backgrounding a running command with Ctrl+B
- PowerShell tool on Windows: external-command arguments containing both a double-quote and whitespace now prompt instead of auto-allowing (PS 5.1 argument-splitting hardening)
- `/env` now applies to PowerShell tool commands (previously only affected Bash)
- `/usage` now hides redundant "Current week (Sonnet only)" bar for Pro and Enterprise plans
- Image paste no longer inserts a trailing space
- Pasting `!command` into an empty prompt now enters bash mode, matching typed `!` behavior
- `/buddy` is here for April 1st — hatch a small creature that watches you code

## 2.1.87

- Fixed messages in Cowork Dispatch not getting delivered

## 2.1.86

- Added `X-Claude-Code-Session-Id` header to API requests so proxies can aggregate requests by session without parsing the body
- Added `.jj` and `.sl` to VCS directory exclusion lists so Grep and file autocomplete don't descend into Jujutsu or Sapling metadata
- Fixed `--resume` failing with "tool_use ids were found without tool_result blocks" on sessions created before v2.1.85
- Fixed Write/Edit/Read failing on files outside the project root (e.g., `~/.claude/CLAUDE.md`) when conditional skills or rules are configured
- Fixed unnecessary config disk writes on every skill invocation that could cause performance issues and config corruption on Windows
- Fixed potential out-of-memory crash when using `/feedback` on very long sessions with large transcript files
- Fixed `--bare` mode dropping MCP tools in interactive sessions and silently discarding messages enqueued mid-turn
- Fixed the `c` shortcut copying only ~20 characters of the OAuth login URL instead of the full URL
- Fixed masked input (e.g., OAuth code paste) leaking the start of the token when wrapping across multiple lines on narrow terminals
- Fixed official marketplace plugin scripts failing with "Permission denied" on macOS/Linux since v2.1.83
- Fixed statusline showing another session's model when running multiple Claude Code instances and using `/model` in one of them
- Fixed scroll not following new messages after wheel scroll or click-to-select at the bottom of a long conversation
- Fixed `/plugin` uninstall dialog: pressing `n` now correctly uninstalls the plugin while preserving its data directory
- Fixed a regression where pressing Enter after clicking could leave the transcript blank until the response arrived
- Fixed `ultrathink` hint lingering after deleting the keyword
- Fixed memory growth in long sessions from markdown/highlight render caches retaining full content strings
- Reduced startup event-loop stalls when many claude.ai MCP connectors are configured (macOS keychain cache extended from 5s to 30s)
- Reduced token overhead when mentioning files with `@` — raw string content no longer JSON-escaped
- Improved prompt cache hit rate for Bedrock, Vertex, and Foundry users by removing dynamic content from tool descriptions
- Memory filenames in the "Saved N memories" notice now highlight on hover and open on click
- Skill descriptions in the `/skills` listing are now capped at 250 characters to reduce context usage
- Changed `/skills` menu to sort alphabetically for easier scanning
- Auto mode now shows "unavailable for your plan" when disabled by plan restrictions (was "temporarily unavailable")
- [VSCode] Fixed extension incorrectly showing "Not responding" during long-running operations
- [VSCode] Fixed extension defaulting Max plan users to Sonnet after the OAuth token refreshes (8 hours after login)
- Read tool now uses compact line-number format and deduplicates unchanged re-reads, reducing token usage

## 2.1.85

- Added `CLAUDE_CODE_MCP_SERVER_NAME` and `CLAUDE_CODE_MCP_SERVER_URL` environment variables to MCP `headersHelper` scripts, allowing one helper to serve multiple servers
- Added conditional `if` field for hooks using permission rule syntax (e.g., `Bash(git *)`) to filter when they run, reducing process spawning overhead
- Added timestamp markers in transcripts when scheduled tasks (`/loop`, `CronCreate`) fire
- Added trailing space after `[Image #N]` placeholder when pasting images
- Deep link queries (`claude-cli://open?q=…`) now support up to 5,000 characters, with a "scroll to review" warning for long pre-filled prompts
- MCP OAuth now follows RFC 9728 Protected Resource Metadata discovery to find the authorization server
- Plugins blocked by organization policy (`managed-settings.json`) can no longer be installed or enabled, and are hidden from marketplace views
- PreToolUse hooks can now satisfy `AskUserQuestion` by returning `updatedInput` alongside `permissionDecision: "allow"`, enabling headless integrations that collect answers via their own UI
- `tool_parameters` in OpenTelemetry tool_result events are now gated behind `OTEL_LOG_TOOL_DETAILS=1`
- Fixed `/compact` failing with "context exceeded" when the conversation has grown too large for the compact request itself to fit
- Fixed `/plugin enable` and `/plugin disable` failing when a plugin's install location differs from where it's declared in settings
- Fixed `--worktree` exiting with an error in non-git repositories before the `WorktreeCreate` hook could run
- Fixed `deniedMcpServers` setting not blocking claude.ai MCP servers
- Fixed `switch_display` in the computer-use tool returning "not available in this session" on multi-monitor setups
- Fixed crash when `OTEL_LOGS_EXPORTER`, `OTEL_METRICS_EXPORTER`, or `OTEL_TRACES_EXPORTER` is set to `none`
- Fixed diff syntax highlighting not working in non-native builds
- Fixed MCP step-up authorization failing when a refresh token exists — servers requesting elevated scopes via `403 insufficient_scope` now correctly trigger the re-authorization flow
- Fixed memory leak in remote sessions when a streaming response is interrupted
- Fixed persistent ECONNRESET errors during edge connection churn by using a fresh TCP connection on retry
- Fixed prompts getting stuck in the queue after running certain slash commands, with up-arrow unable to retrieve them
- Fixed Python Agent SDK: `type:'sdk'` MCP servers passed via `--mcp-config` are no longer dropped during startup
- Fixed raw key sequences appearing in the prompt when running over SSH or in the VS Code integrated terminal
- Fixed Remote Control session status staying stuck on "Requires Action" after a permission is resolved
- Fixed shift+enter and meta+enter being intercepted by typeahead suggestions instead of inserting newlines
- Fixed stale content bleeding through when scrolling up during streaming
- Fixed terminal left in enhanced keyboard mode after exit in Ghostty, Kitty, WezTerm, and other terminals supporting the Kitty keyboard protocol — Ctrl+C and Ctrl+D now work correctly after quitting
- Improved @-mention file autocomplete performance on large repositories
- Improved PowerShell dangerous command detection
- Improved scroll performance with large transcripts by replacing WASM yoga-layout with a pure TypeScript implementation
- Reduced UI stutter when compaction triggers on large sessions

## 2.1.84

- Added PowerShell tool for Windows as an opt-in preview. Learn more at https://code.claude.com/docs/en/tools-reference#powershell-tool
- Added `ANTHROPIC_DEFAULT_{OPUS,SONNET,HAIKU}_MODEL_SUPPORTS` env vars to override effort/thinking capability detection for pinned default models for 3p (Bedrock, Vertex, Foundry), and `_MODEL_NAME`/`_DESCRIPTION` to customize the `/model` picker label
- Added `CLAUDE_STREAM_IDLE_TIMEOUT_MS` env var to configure the streaming idle watchdog threshold (default 90s)
- Added `TaskCreated` hook that fires when a task is created via `TaskCreate`
- Added `WorktreeCreate` hook support for `type: "http"` — return the created worktree path via `hookSpecificOutput.worktreePath` in the response JSON
- Added `allowedChannelPlugins` managed setting for team/enterprise admins to define a channel plugin allowlist
- Added `x-client-request-id` header to API requests for debugging timeouts
- Added idle-return prompt that nudges users returning after 75+ minutes to `/clear`, reducing unnecessary token re-caching on stale sessions
- Deep links (`claude-cli://`) now open in your preferred terminal instead of whichever terminal happens to be first in the detection list
- Rules and skills `paths:` frontmatter now accepts a YAML list of globs
- MCP tool descriptions and server instructions are now capped at 2KB to prevent OpenAPI-generated servers from bloating context
- MCP servers configured both locally and via claude.ai connectors are now deduplicated — the local config wins
- Background bash tasks that appear stuck on an interactive prompt now surface a notification after ~45 seconds
- Token counts ≥1M now display as "1.5m" instead of "1512.6k"
- Global system-prompt caching now works when `ToolSearch` is enabled, including for users with MCP tools configured
- Fixed voice push-to-talk: holding the voice key no longer leaks characters into the text input, and transcripts now insert at the correct position
- Fixed up/down arrow keys being unresponsive when a footer item is focused
- Fixed `Ctrl+U` (kill-to-line-start) being a no-op at line boundaries in multiline input, so repeated `Ctrl+U` now clears across lines
- Fixed null-unbinding a default chord binding (e.g. `"ctrl+x ctrl+k": null`) still entering chord-wait mode instead of freeing the prefix key
- Fixed mouse events inserting literal "mouse" text into transcript search input
- Fixed workflow subagents failing with API 400 when the outer session uses `--json-schema` and the subagent also specifies a schema
- Fixed missing background color behind certain emoji in user message bubbles on some terminals
- Fixed the "allow Claude to edit its own settings for this session" permission option not sticking for users with `Edit(.claude)` allow rules
- Fixed a hang when generating attachment snippets for large edited files
- Fixed MCP tool/resource cache leak on server reconnect
- Fixed a startup performance issue where partial clone repositories (Scalar/GVFS) triggered mass blob downloads
- Fixed native terminal cursor not tracking the text input caret, so IME composition (CJK input) now renders inline and screen readers can follow the input position
- Fixed spurious "Not logged in" errors on macOS caused by transient keychain read failures
- Fixed cold-start race where core tools could be deferred without their bypass active, causing Edit/Write to fail with InputValidationError on typed parameters
- Improved detection for dangerous removals of Windows drive roots (`C:\`, `C:\Windows`, etc.)
- Improved interactive startup by ~30ms by running `setup()` in parallel with slash command and agent loading
- Improved startup for `claude "prompt"` with MCP servers — the REPL now renders immediately instead of blocking until all servers connect
- Improved Remote Control to show a specific reason when blocked instead of a generic "not yet enabled" message
- Improved p90 prompt cache rate
- Reduced scroll-to-top resets in long sessions by making the message window immune to compaction and grouping changes
- Reduced terminal flickering when animated tool progress scrolls above the viewport
- Changed issue/PR references to only become clickable links when written as `owner/repo#123` — bare `#123` is no longer auto-linked
- Slash commands unavailable for the current auth setup (`/voice`, `/mobile`, `/chrome`, `/upgrade`, etc.) are now hidden instead of shown
- [VSCode] Added rate limit warning banner with usage percentage and reset time
- Stats screenshot (Ctrl+S in /stats) now works in all builds and is 16× faster

## 2.1.83

- Added `managed-settings.d/` drop-in directory alongside `managed-settings.json`, letting separate teams deploy independent policy fragments that merge alphabetically
- Added `CwdChanged` and `FileChanged` hook events for reactive environment management (e.g., direnv)
- Added `sandbox.failIfUnavailable` setting to exit with an error when sandbox is enabled but cannot start, instead of running unsandboxed
- Added `disableDeepLinkRegistration` setting to prevent `claude-cli://` protocol handler registration
- Added `CLAUDE_CODE_SUBPROCESS_ENV_SCRUB=1` to strip Anthropic and cloud provider credentials from subprocess environments (Bash tool, hooks, MCP stdio servers)
- Added transcript search — press `/` in transcript mode (`Ctrl+O`) to search, `n`/`N` to step through matches
- Added `Ctrl+X Ctrl+E` as an alias for opening the external editor (readline-native binding; `Ctrl+G` still works)
- Pasted images now insert an `[Image #N]` chip at the cursor so you can reference them positionally in your prompt
- Agents can now declare `initialPrompt` in frontmatter to auto-submit a first turn
- `chat:killAgents` and `chat:fastMode` are now rebindable via `~/.claude/keybindings.json`
- Fixed mouse tracking escape sequences leaking to shell prompt after exit
- Fixed Claude Code hanging on exit on macOS
- Fixed screen flashing blank after being idle for a few seconds
- Fixed a hang when diffing very large files with few common lines — diffs now time out after 5 seconds and fall back gracefully
- Fixed a 1–8 second UI freeze on startup when voice input was enabled, caused by eagerly loading the native audio module
- Fixed a startup regression where Claude Code would wait ~3s for claude.ai MCP config fetch before proceeding
- Fixed `--mcp-config` CLI flag bypassing `allowedMcpServers`/`deniedMcpServers` managed policy enforcement
- Fixed claude.ai MCP connectors (Slack, Gmail, etc.) not being available in single-turn `--print` mode
- Fixed `caffeinate` process not properly terminating when Claude Code exits, preventing Mac from sleeping
- Fixed bash mode not activating when tab-accepting `!`-prefixed command suggestions
- Fixed stale slash command selection showing wrong highlighted command after navigating suggestions
- Fixed `/config` menu showing both the search cursor and list selection at the same time
- Fixed background subagents becoming invisible after context compaction, which could cause duplicate agents to be spawned
- Fixed background agent tasks staying stuck in "running" state when git or API calls hang during cleanup
- Fixed `--channels` showing "Channels are not currently available" on first launch after upgrade
- Fixed uninstalled plugin hooks continuing to fire until the next session
- Fixed queued commands flickering during streaming responses
- Fixed slash commands being sent to the model as text when submitted while a message is processing
- Fixed scrollback jumping when collapsed read/search groups finish after scrolling offscreen
- Fixed scrollback jumping to top when the model starts or stops thinking
- Fixed SDK session history loss on resume caused by hook progress/attachment messages forking the parentUuid chain
- Fixed copy-on-select not firing when you release the mouse outside the terminal window
- Fixed ghost characters appearing in height-constrained lists when items overflow
- Fixed `Ctrl+B` interfering with readline backward-char at an idle prompt — it now only fires when a foreground task can be backgrounded
- Fixed tool result files never being cleaned up, ignoring the `cleanupPeriodDays` setting
- Fixed space key being swallowed for up to 3 seconds after releasing voice hold-to-talk
- Fixed ALSA library errors corrupting the terminal UI when using voice mode on Linux without audio hardware (Docker, headless, WSL1)
- Fixed voice mode SoX detection on Termux/Android where spawning `which` is kernel-restricted
- Fixed Remote Control sessions showing as Idle in the web session list while actively running
- Fixed footer navigation selecting an invisible Remote Control pill in config-driven mode
- Fixed memory leak in remote sessions where tool use IDs accumulate indefinitely
- Improved Bedrock SDK cold-start latency by overlapping profile fetch with other boot work
- Improved `--resume` memory usage and startup latency on large sessions
- Improved plugin startup — commands, skills, and agents now load from disk cache without re-fetching
- Improved Remote Control session titles: AI-generated titles now appear within seconds of the first message
- Improved `WebFetch` to identify as `Claude-User` so site operators can recognize and allowlist Claude Code traffic via `robots.txt`
- Reduced `WebFetch` peak memory usage for large pages
- Reduced scrollback resets in long sessions from once per turn to once per ~50 messages
- Faster `claude -p` startup with unauthenticated HTTP/SSE MCP servers (~600ms saved)
- Bash ghost-text suggestions now include just-submitted commands immediately
- Increased non-streaming fallback token cap (21k → 64k) and timeout (120s → 300s local) so fallback requests are less likely to be truncated
- Interrupting a prompt before any response now automatically restores your input so you can edit and resubmit
- `/status` now works while Claude is responding, instead of being queued until the turn finishes
- Plugin MCP servers that duplicate an org-managed connector are now suppressed instead of running a second connection
- Linux: respect `XDG_DATA_HOME` when registering the `claude-cli://` protocol handler
- Changed "stop all background agents" keybinding from `Ctrl+F` to `Ctrl+X Ctrl+K` to stop shadowing readline forward-char
- Deprecated `TaskOutput` tool in favor of using `Read` on the background task's output file path
- Added `CLAUDE_CODE_DISABLE_NONSTREAMING_FALLBACK` env var to disable the non-streaming fallback when streaming fails
- Plugin options (`manifest.userConfig`) now available externally — plugins can prompt for configuration at enable time, with `sensitive: true` values stored in keychain (macOS) or protected credentials file (other platforms)
- Claude can now reference the on-disk path of clipboard-pasted images for file operations
- `Ctrl+L` now clears the screen and forces a full redraw — use this to recover when Cmd+K leaves the UI partially blank. Use `Ctrl+U` or double-Esc to clear prompt input.
- `--bare -p` (SDK pattern) is ~14% faster to the API request
- Memory: `MEMORY.md` index now truncates at 25KB as well as 200 lines
- Disabled `AskUserQuestion` and plan-mode tools when `--channels` is active
- Fixed API 400 error when a pasted image was queued during a failing tool call
- Fixed MCP tool calls hanging indefinitely when an SSE connection drops mid-call and exhausts its reconnection attempts
- Fixed Remote Control session titles showing raw XML when a background agent completed before the first user message
- Fixed remote sessions forgetting conversation history after a container restart due to progress-message gaps in the resumed transcript chain
- Fixed remote sessions requiring re-login on transient auth errors instead of retrying automatically
- Fixed `rg ... | wc -l` and similar piped commands hanging and returning `0` in sandbox mode on Linux
- Fixed voice input hold-to-talk not activating when a CJK IME inserts a full-width space
- Fixed `--worktree` hanging silently when the worktree name contained a forward slash
- [VSCode] Spinner now turns red with "Not responding" when the backend hasn't responded for 60 seconds
- [VSCode] Fixed session history not loading correctly when reopening a session via URL or after restart
- [VSCode] Added Esc-twice (or `/rewind`) to open a keyboard-navigable rewind picker
- [VSCode] Fixed "Fork conversation from here" and rewind actions failing silently after the session cache goes stale

## 2.1.81

- Added `--bare` flag for scripted `-p` calls — skips hooks, LSP, plugin sync, and skill directory walks; requires `ANTHROPIC_API_KEY` or an `apiKeyHelper` via `--settings` (OAuth and keychain auth disabled); auto-memory fully disabled
- Added `--channels` permission relay — channel servers that declare the permission capability can forward tool approval prompts to your phone
- Fixed multiple concurrent Claude Code sessions requiring repeated re-authentication when one session refreshes its OAuth token
- Fixed voice mode silently swallowing retry failures and showing a misleading "check your network" message instead of the actual error
- Fixed voice mode audio not recovering when the server silently drops the WebSocket connection
- Fixed `CLAUDE_CODE_DISABLE_EXPERIMENTAL_BETAS` not suppressing the structured-outputs beta header, causing 400 errors on proxy gateways forwarding to Vertex/Bedrock
- Fixed `--channels` bypass for Team/Enterprise orgs with no other managed settings configured
- Fixed a crash on Node.js 18
- Fixed unnecessary permission prompts for Bash commands containing dashes in strings
- Fixed plugin hooks blocking prompt submission when the plugin directory is deleted mid-session
- Fixed a race condition where background agent task output could hang indefinitely when the task completed between polling intervals
- Resuming a session that was in a worktree now switches back to that worktree
- Fixed `/btw` not including pasted text when used during an active response
- Fixed a race where fast Cmd+Tab followed by paste could beat the clipboard copy under tmux
- Fixed terminal tab title not updating with an auto-generated session description
- Fixed invisible hook attachments inflating the message count in transcript mode
- Fixed Remote Control sessions showing a generic title instead of deriving from the first prompt
- Fixed `/rename` not syncing the title for Remote Control sessions
- Fixed Remote Control `/exit` not reliably archiving the session
- Improved MCP read/search tool calls to collapse into a single "Queried {server}" line (expand with Ctrl+O)
- Improved `!` bash mode discoverability — Claude now suggests it when you need to run an interactive command
- Improved plugin freshness — ref-tracked plugins now re-clone on every load to pick up upstream changes
- Improved Remote Control session titles to refresh after your third message
- Updated MCP OAuth to support Client ID Metadata Document (CIMD / SEP-991) for servers without Dynamic Client Registration
- Changed plan mode to hide the "clear context" option by default (restore with `"showClearContextOnPlanAccept": true`)
- Disabled line-by-line response streaming on Windows (including WSL in Windows Terminal) due to rendering issues
- [VSCode] Fixed Windows PATH inheritance for Bash tool when using Git Bash (regression in v2.1.78)

## 2.1.80

- Added `rate_limits` field to statusline scripts for displaying Claude.ai rate limit usage (5-hour and 7-day windows with `used_percentage` and `resets_at`)
- Added `source: 'settings'` plugin marketplace source — declare plugin entries inline in settings.json
- Added CLI tool usage detection to plugin tips, in addition to file pattern matching
- Added `effort` frontmatter support for skills and slash commands to override the model effort level when invoked
- Added `--channels` (research preview) — allow MCP servers to push messages into your session
- Fixed `--resume` dropping parallel tool results — sessions with parallel tool calls now restore all tool_use/tool_result pairs instead of showing `[Tool result missing]` placeholders
- Fixed voice mode WebSocket failures caused by Cloudflare bot detection on non-browser TLS fingerprints
- Fixed 400 errors when using fine-grained tool streaming through API proxies, Bedrock, or Vertex
- Fixed `/remote-control` appearing for gateway and third-party provider deployments where it cannot function
- Fixed `/sandbox` tab switching not responding to Tab or arrow keys
- Improved responsiveness of `@` file autocomplete in large git repositories
- Improved `/effort` to show what auto currently resolves to, matching the status bar indicator
- Improved `/permissions` — Tab and arrow keys now switch tabs from within a list
- Improved background tasks panel — left arrow now closes from the list view
- Simplified plugin install tips to use a single `/plugin install` command instead of a two-step flow
- Reduced memory usage on startup in large repositories (~80 MB saved on 250k-file repos)
- Fixed managed settings (`enabledPlugins`, `permissions.defaultMode`, policy-set env vars) not being applied at startup when `remote-settings.json` was cached from a prior session

## 2.1.79

- Added `--console` flag to `claude auth login` for Anthropic Console (API billing) authentication
- Added "Show turn duration" toggle to the `/config` menu
- Fixed `claude -p` hanging when spawned as a subprocess without explicit stdin (e.g. Python `subprocess.run`)
- Fixed Ctrl+C not working in `-p` (print) mode
- Fixed `/btw` returning the main agent's output instead of answering the side question when triggered during streaming
- Fixed voice mode not activating correctly on startup when `voiceEnabled: true` is set
- Fixed left/right arrow tab navigation in `/permissions`
- Fixed `CLAUDE_CODE_DISABLE_TERMINAL_TITLE` not preventing terminal title from being set on startup
- Fixed custom status line showing nothing when workspace trust is blocking it
- Fixed enterprise users being unable to retry on rate limit (429) errors
- Fixed `SessionEnd` hooks not firing when using interactive `/resume` to switch sessions
- Improved startup memory usage by ~18MB across all scenarios
- Improved non-streaming API fallback with a 2-minute per-attempt timeout, preventing sessions from hanging indefinitely
- `CLAUDE_CODE_PLUGIN_SEED_DIR` now supports multiple seed directories separated by the platform path delimiter (`:` on Unix, `;` on Windows)
- [VSCode] Added `/remote-control` — bridge your session to claude.ai/code to continue from a browser or phone
- [VSCode] Session tabs now get AI-generated titles based on your first message
- [VSCode] Fixed the thinking pill showing "Thinking" instead of "Thought for Ns" after a response completes
- [VSCode] Fixed missing session diff button when opening sessions from the left sidebar

## 2.1.78

- Added `StopFailure` hook event that fires when the turn ends due to an API error (rate limit, auth failure, etc.)
- Added `${CLAUDE_PLUGIN_DATA}` variable for plugin persistent state that survives plugin updates; `/plugin uninstall` prompts before deleting it
- Added `effort`, `maxTurns`, and `disallowedTools` frontmatter support for plugin-shipped agents
- Terminal notifications (iTerm2/Kitty/Ghostty popups, progress bar) now reach the outer terminal when running inside tmux with `set -g allow-passthrough on`
- Response text now streams line-by-line as it's generated
- Fixed `git log HEAD` failing with "ambiguous argument" inside sandboxed Bash on Linux, and stub files polluting `git status` in the working directory
- Fixed `cc log` and `--resume` silently truncating conversation history on large sessions (>5 MB) that used subagents
- Fixed infinite loop when API errors triggered stop hooks that re-fed blocking errors to the model
- Fixed `deny: ["mcp__servername"]` permission rules not removing MCP server tools before sending to the model, allowing it to see and attempt blocked tools
- Fixed `sandbox.filesystem.allowWrite` not working with absolute paths (previously required `//` prefix)
- Fixed `/sandbox` Dependencies tab showing Linux prerequisites on macOS instead of macOS-specific info
- **Security:** Fixed silent sandbox disable when `sandbox.enabled: true` is set but dependencies are missing — now shows a visible startup warning
- Fixed `.git`, `.claude`, and other protected directories being writable without a prompt in `bypassPermissions` mode
- Fixed ctrl+u in normal mode scrolling instead of readline kill-line (ctrl+u/ctrl+d half-page scroll moved to transcript mode only)
- Fixed voice mode modifier-combo push-to-talk keybindings (e.g. ctrl+k) requiring a hold instead of activating immediately
- Fixed voice mode not working on WSL2 with WSLg (Windows 11); WSL1/Win10 users now get a clear error
- Fixed `--worktree` flag not loading skills and hooks from the worktree directory
- Fixed `CLAUDE_CODE_DISABLE_GIT_INSTRUCTIONS` and `includeGitInstructions` setting not suppressing the git status section in the system prompt
- Fixed Bash tool not finding Homebrew and other PATH-dependent binaries when VS Code is launched from Dock/Spotlight
- Fixed washed-out Claude orange color in VS Code/Cursor/code-server terminals that don't advertise truecolor support
- Added `ANTHROPIC_CUSTOM_MODEL_OPTION` env var to add a custom entry to the `/model` picker, with optional `_NAME` and `_DESCRIPTION` suffixed vars for display
- Fixed `ANTHROPIC_BETAS` environment variable being silently ignored when using Haiku models
- Fixed queued prompts being concatenated without a newline separator
- Improved memory usage and startup time when resuming large sessions
- [VSCode] Fixed a brief flash of the login screen when opening the sidebar while already authenticated
- [VSCode] Fixed "API Error: Rate limit reached" when selecting Opus — model dropdown no longer offers 1M context variant to subscribers whose plan tier is unknown

## 2.1.77

- Increased default maximum output token limits for Claude Opus 4.6 to 64k tokens, and the upper bound for Opus 4.6 and Sonnet 4.6 models to 128k tokens
- Added `allowRead` sandbox filesystem setting to re-allow read access within `denyRead` regions
- `/copy` now accepts an optional index: `/copy N` copies the Nth-latest assistant response
- Fixed "Always Allow" on compound bash commands (e.g. `cd src && npm test`) saving a single rule for the full string instead of per-subcommand, leading to dead rules and repeated permission prompts
- Fixed auto-updater starting overlapping binary downloads when the slash-command overlay repeatedly opened and closed, accumulating tens of gigabytes of memory
- Fixed `--resume` silently truncating recent conversation history due to a race between memory-extraction writes and the main transcript
- Fixed PreToolUse hooks returning `"allow"` bypassing `deny` permission rules, including enterprise managed settings
- Fixed Write tool silently converting line endings when overwriting CRLF files or creating files in CRLF directories
- Fixed memory growth in long-running sessions from progress messages surviving compaction
- Fixed cost and token usage not being tracked when the API falls back to non-streaming mode
- Fixed `CLAUDE_CODE_DISABLE_EXPERIMENTAL_BETAS` not stripping beta tool-schema fields, causing proxy gateways to reject requests
- Fixed Bash tool reporting errors for successful commands when the system temp directory path contains spaces
- Fixed paste being lost when typing immediately after pasting
- Fixed Ctrl+D in `/feedback` text input deleting forward instead of the second press exiting the session
- Fixed API error when dragging a 0-byte image file into the prompt
- Fixed Claude Desktop sessions incorrectly using the terminal CLI's configured API key instead of OAuth
- Fixed `git-subdir` plugins at different subdirectories of the same monorepo commit colliding in the plugin cache
- Fixed ordered list numbers not rendering in terminal UI
- Fixed a race condition where stale-worktree cleanup could delete an agent worktree just resumed from a previous crash
- Fixed input deadlock when opening `/mcp` or similar dialogs while the agent is running
- Fixed Backspace and Delete keys not working in vim NORMAL mode
- Fixed status line not updating when vim mode is toggled on or off
- Fixed hyperlinks opening twice on Cmd+click in VS Code, Cursor, and other xterm.js-based terminals
- Fixed background colors rendering as terminal-default inside tmux with default configuration
- Fixed iTerm2 session crash when selecting text inside tmux over SSH
- Fixed clipboard copy silently failing in tmux sessions; copy toast now indicates whether to paste with `⌘V` or tmux `prefix+]`
- Fixed `←`/`→` accidentally switching tabs in settings, permissions, and sandbox dialogs while navigating lists
- Fixed IDE integration not auto-connecting when Claude Code is launched inside tmux or screen
- Fixed CJK characters visually bleeding into adjacent UI elements when clipped at the right edge
- Fixed teammate panes not closing when the leader exits
- Fixed iTerm2 auto mode not detecting iTerm2 for native split-pane teammates
- Faster startup on macOS (~60ms) by reading keychain credentials in parallel with module loading
- Faster `--resume` on fork-heavy and very large sessions — up to 45% faster loading and ~100-150MB less peak memory
- Improved Esc to abort in-flight non-streaming API requests
- Improved `claude plugin validate` to check skill, agent, and command frontmatter plus `hooks/hooks.json`, catching YAML parse errors and schema violations
- Background bash tasks are now killed if output exceeds 5GB, preventing runaway processes from filling disk
- Sessions are now auto-named from plan content when you accept a plan
- Improved headless mode plugin installation to compose correctly with `CLAUDE_CODE_PLUGIN_SEED_DIR`
- Show a notice when `apiKeyHelper` takes longer than 10s, preventing it from blocking the main loop
- The Agent tool no longer accepts a `resume` parameter — use `SendMessage({to: agentId})` to continue a previously spawned agent
- `SendMessage` now auto-resumes stopped agents in the background instead of returning an error
- Renamed `/fork` to `/branch` (`/fork` still works as an alias)
- [VSCode] Improved plan preview tab titles to use the plan's heading instead of "Claude's Plan"
- [VSCode] When option+click doesn't trigger native selection on macOS, the footer now points to the `macOptionClickForcesSelection` setting

## 2.1.76

- Added MCP elicitation support — MCP servers can now request structured input mid-task via an interactive dialog (form fields or browser URL)
- Added new `Elicitation` and `ElicitationResult` hooks to intercept and override responses before they're sent back
- Added `-n` / `--name <name>` CLI flag to set a display name for the session at startup
- Added `worktree.sparsePaths` setting for `claude --worktree` in large monorepos to check out only the directories you need via git sparse-checkout
- Added `PostCompact` hook that fires after compaction completes
- Added `/effort` slash command to set model effort level
- Added session quality survey — enterprise admins can configure the sample rate via the `feedbackSurveyRate` setting
- Fixed deferred tools (loaded via `ToolSearch`) losing their input schemas after conversation compaction, causing array and number parameters to be rejected with type errors
- Fixed slash commands showing "Unknown skill"
- Fixed plan mode asking for re-approval after the plan was already accepted
- Fixed voice mode swallowing keypresses while a permission dialog or plan editor was open
- Fixed `/voice` not working on Windows when installed via npm
- Fixed spurious "Context limit reached" when invoking a skill with `model:` frontmatter on a 1M-context session
- Fixed "adaptive thinking is not supported on this model" error when using non-standard model strings
- Fixed `Bash(cmd:*)` permission rules not matching when a quoted argument contains `#`
- Fixed "don't ask again" in the Bash permission dialog showing the full raw command for pipes and compound commands
- Fixed auto-compaction retrying indefinitely after consecutive failures — a circuit breaker now stops after 3 attempts
- Fixed MCP reconnect spinner persisting after successful reconnection
- Fixed LSP plugins not registering servers when the LSP Manager initialized before marketplaces were reconciled
- Fixed clipboard copying in tmux over SSH — now attempts both direct terminal write and tmux clipboard integration
- Fixed `/export` showing only the filename instead of the full file path in the success message
- Fixed transcript not auto-scrolling to new messages after selecting text
- Fixed Escape key not working to exit the login method selection screen
- Fixed several Remote Control issues: sessions silently dying when the server reaps an idle environment, rapid messages being queued one-at-a-time instead of batched, and stale work items causing redelivery after JWT refresh
- Fixed bridge sessions failing to recover after extended WebSocket disconnects
- Fixed slash commands not found when typing the exact name of a soft-hidden command
- Improved `--worktree` startup performance by reading git refs directly and skipping redundant `git fetch` when the remote branch is already available locally
- Improved background agent behavior — killing a background agent now preserves its partial results in the conversation context
- Improved model fallback notifications — now always visible instead of hidden behind verbose mode, with human-friendly model names
- Improved blockquote readability on dark terminal themes — text is now italic with a left bar instead of dim
- Improved stale worktree cleanup — worktrees left behind after an interrupted parallel run are now automatically cleaned up
- Improved Remote Control session titles — now derived from your first prompt instead of showing "Interactive session"
- Improved `/voice` to show your dictation language on enable and warn when your `language` setting isn't supported for voice input
- Updated `--plugin-dir` to only accept one path to support subcommands — use repeated `--plugin-dir` for multiple directories
- [VSCode] Fixed gitignore patterns containing commas silently excluding entire filetypes from the @-mention file picker

## 2.1.75

- Added 1M context window for Opus 4.6 by default for Max, Team, and Enterprise plans (previously required extra usage)
- Added `/color` command for all users to set a prompt-bar color for your session
- Added session name display on the prompt bar when using `/rename`
- Added last-modified timestamps to memory files, helping Claude reason about which memories are fresh vs. stale
- Added hook source display (settings/plugin/skill) in permission prompts when a hook requires confirmation
- Fixed voice mode not activating correctly on fresh installs without toggling `/voice` twice
- Fixed the Claude Code header not updating the displayed model name after switching models with `/model` or Option+P
- Fixed session crash when an attachment message computation returns undefined values
- Fixed Bash tool mangling `!` in piped commands (e.g., `jq 'select(.x != .y)'` now works correctly)
- Fixed managed-disabled plugins showing up in the `/plugin` Installed tab — plugins force-disabled by your organization are now hidden
- Fixed token estimation over-counting for thinking and `tool_use` blocks, preventing premature context compaction
- Fixed corrupted marketplace config path handling
- Fixed `/resume` losing session names after resuming a forked or continued session
- Fixed Esc not closing the `/status` dialog after visiting the Config tab
- Fixed input handling when accepting or rejecting a plan
- Fixed footer hint in agent teams showing "↓ to expand" instead of the correct "shift + ↓ to expand"
- Improved startup performance on macOS non-MDM machines by skipping unnecessary subprocess spawns
- Suppressed async hook completion messages by default (visible with `--verbose` or transcript mode)
- Breaking change: Removed deprecated Windows managed settings fallback at `C:\ProgramData\ClaudeCode\managed-settings.json` — use `C:\Program Files\ClaudeCode\managed-settings.json`

## 2.1.74

- Added actionable suggestions to `/context` command — identifies context-heavy tools, memory bloat, and capacity warnings with specific optimization tips
- Added `autoMemoryDirectory` setting to configure a custom directory for auto-memory storage
- Fixed memory leak where streaming API response buffers were not released when the generator was terminated early, causing unbounded RSS growth on the Node.js/npm code path
- Fixed managed policy `ask` rules being bypassed by user `allow` rules or skill `allowed-tools`
- Fixed full model IDs (e.g., `claude-opus-4-5`) being silently ignored in agent frontmatter `model:` field and `--agents` JSON config — agents now accept the same model values as `--model`
- Fixed MCP OAuth authentication hanging when the callback port is already in use
- Fixed MCP OAuth refresh never prompting for re-auth after the refresh token expires, for OAuth servers that return errors with HTTP 200 (e.g. Slack)
- Fixed voice mode silently failing on the macOS native binary for users whose terminal had never been granted microphone permission — the binary now includes the `audio-input` entitlement so macOS prompts correctly
- Fixed `SessionEnd` hooks being killed after 1.5 s on exit regardless of `hook.timeout` — now configurable via `CLAUDE_CODE_SESSIONEND_HOOKS_TIMEOUT_MS`
- Fixed `/plugin install` failing inside the REPL for marketplace plugins with local sources
- Fixed marketplace update not syncing git submodules — plugin sources in submodules no longer break after update
- Fixed unknown slash commands with arguments silently dropping input — now shows your input as a warning
- Fixed Hebrew, Arabic, and other RTL text not rendering correctly in Windows Terminal, conhost, and VS Code integrated terminal
- Fixed LSP servers not working on Windows due to malformed file URIs
- Changed `--plugin-dir` so local dev copies now override installed marketplace plugins with the same name (unless that plugin is force-enabled by managed settings)
- [VSCode] Fixed delete button not working for Untitled sessions
- [VSCode] Improved scroll wheel responsiveness in the integrated terminal with terminal-aware acceleration

## 2.1.73

- Added `modelOverrides` setting to map model picker entries to custom provider model IDs (e.g. Bedrock inference profile ARNs)
- Added actionable guidance when OAuth login or connectivity checks fail due to SSL certificate errors (corporate proxies, `NODE_EXTRA_CA_CERTS`)
- Fixed freezes and 100% CPU loops triggered by permission prompts for complex bash commands
- Fixed a deadlock that could freeze Claude Code when many skill files changed at once (e.g. during `git pull` in a repo with a large `.claude/skills/` directory)
- Fixed Bash tool output being lost when running multiple Claude Code sessions in the same project directory
- Fixed subagents with `model: opus`/`sonnet`/`haiku` being silently downgraded to older model versions on Bedrock, Vertex, and Microsoft Foundry
- Fixed background bash processes spawned by subagents not being cleaned up when the agent exits
- Fixed `/resume` showing the current session in the picker
- Fixed `/ide` crashing with `onInstall is not defined` when auto-installing the extension
- Fixed `/loop` not being available on Bedrock/Vertex/Foundry and when telemetry was disabled
- Fixed SessionStart hooks firing twice when resuming a session via `--resume` or `--continue`
- Fixed JSON-output hooks injecting no-op system-reminder messages into the model's context on every turn
- Fixed voice mode session corruption when a slow connection overlaps a new recording
- Fixed Linux sandbox failing to start with "ripgrep (rg) not found" on native builds
- Fixed Linux native modules not loading on Amazon Linux 2 and other glibc 2.26 systems
- Fixed "media_type: Field required" API error when receiving images via Remote Control
- Fixed `/heapdump` failing on Windows with `EEXIST` error when the Desktop folder already exists
- Improved Up arrow after interrupting Claude — now restores the interrupted prompt and rewinds the conversation in one step
- Improved IDE detection speed at startup
- Improved clipboard image pasting performance on macOS
- Improved `/effort` to work while Claude is responding, matching `/model` behavior
- Improved voice mode to automatically retry transient connection failures during rapid push-to-talk re-press
- Improved the Remote Control spawn mode selection prompt with better context
- Changed default Opus model on Bedrock, Vertex, and Microsoft Foundry to Opus 4.6 (was Opus 4.1)
- Deprecated `/output-style` command — use `/config` instead. Output style is now fixed at session start for better prompt caching
- VSCode: Fixed HTTP 400 errors for users behind proxies or on Bedrock/Vertex with Claude 4.5 models

## 2.1.72

- Fixed tool search to activate even with `ANTHROPIC_BASE_URL` as long as `ENABLE_TOOL_SEARCH` is set.
- Added `w` key in `/copy` to write the focused selection directly to a file, bypassing the clipboard (useful over SSH)
- Added optional description argument to `/plan` (e.g., `/plan fix the auth bug`) that enters plan mode and immediately starts
- Added `ExitWorktree` tool to leave an `EnterWorktree` session
- Added `CLAUDE_CODE_DISABLE_CRON` environment variable to immediately stop scheduled cron jobs mid-session
- Added `lsof`, `pgrep`, `tput`, `ss`, `fd`, and `fdfind` to the bash auto-approval allowlist, reducing permission prompts for common read-only operations
- Restored the `model` parameter on the Agent tool for per-invocation model overrides
- Simplified effort levels to low/medium/high (removed max) with new symbols (○ ◐ ●) and a brief notification instead of a persistent icon. Use `/effort auto` to reset to default
- Improved `/config` — Escape now cancels changes, Enter saves and closes, Space toggles settings
- Improved up-arrow history to show current session's messages first when running multiple concurrent sessions
- Improved voice input transcription accuracy for repo names and common dev terms (regex, OAuth, JSON)
- Improved bash command parsing by switching to a native module — faster initialization and no memory leak
- Reduced bundle size by ~510 KB
- Changed CLAUDE.md HTML comments (`<!-- ... -->`) to be hidden from Claude when auto-injected. Comments remain visible when read with the Read tool
- Fixed slow exits when background tasks or hooks were slow to respond
- Fixed agent task progress stuck on "Initializing…"
- Fixed skill hooks firing twice per event when a hooks-enabled skill is invoked by the model
- Fixed several voice mode issues: occasional input lag, false "No speech detected" errors after releasing push-to-talk, and stale transcripts re-filling the prompt after submission
- Fixed `--continue` not resuming from the most recent point after `--compact`
- Fixed bash security parsing edge cases
- Added support for marketplace git URLs without `.git` suffix (Azure DevOps, AWS CodeCommit)
- Improved marketplace clone failure messages to show diagnostic info even when git produces no stderr
- Fixed several plugin issues: installation failing on Windows with `EEXIST` error in OneDrive folders, marketplace blocking user-scope installs when a project-scope install exists, `CLAUDE_CODE_PLUGIN_CACHE_DIR` creating literal `~` directories, and `plugin.json` with marketplace-only fields failing to load
- Fixed feedback survey appearing too frequently in long sessions
- Fixed `--effort` CLI flag being reset by unrelated settings writes on startup
- Fixed backgrounded Ctrl+B queries losing their transcript or corrupting the new conversation after `/clear`
- Fixed `/clear` killing background agent/bash tasks — only foreground tasks are now cleared
- Fixed worktree isolation issues: Task tool resume not restoring cwd, and background task notifications missing `worktreePath` and `worktreeBranch`
- Fixed `/model` not displaying results when run while Claude is working
- Fixed digit keys selecting menu options instead of typing in plan mode permission prompt's text input
- Fixed sandbox permission issues: certain file write operations incorrectly allowed without prompting, and output redirections to allowlisted directories (like `/tmp/claude/`) prompting unnecessarily
- Improved CPU utilization in long sessions
- Fixed prompt cache invalidation in SDK `query()` calls, reducing input token costs up to 12x
- Fixed Escape key becoming unresponsive after cancelling a query
- Fixed double Ctrl+C not exiting when background agents or tasks are running
- Fixed team agents to inherit the leader's model
- Fixed "Always Allow" saving permission rules that never match again
- Fixed several hooks issues: `transcript_path` pointing to the wrong directory for resumed/forked sessions, agent `prompt` being silently deleted from settings.json on every settings write, PostToolUse block reason displaying twice, async hooks not receiving stdin with bash `read -r`, and validation error message showing an example that fails validation
- Fixed session crashes in Desktop/SDK when Read returned files containing U+2028/U+2029 characters
- Fixed terminal title being cleared on exit even when `CLAUDE_CODE_DISABLE_TERMINAL_TITLE` was set
- Fixed several permission rule matching issues: wildcard rules not matching commands with heredocs, embedded newlines, or no arguments; `sandbox.excludedCommands` failing with env var prefixes; "always allow" suggesting overly broad prefixes for nested CLI tools; and deny rules not applying to all command forms
- Fixed oversized and truncated images from Bash data-URL output
- Fixed a crash when resuming sessions that contained Bedrock API errors
- Fixed intermittent "expected boolean, received string" validation errors on Edit, Bash, and Grep tool inputs
- Fixed multi-line session titles when forking from a conversation whose first message contained newlines
- Fixed queued messages not showing attached images, and images being lost when pressing ↑ to edit a queued message
- Fixed parallel tool calls where a failed Read/WebFetch/Glob would cancel its siblings — only Bash errors now cascade
- VSCode: Fixed scroll speed in integrated terminals not matching native terminals
- VSCode: Fixed Shift+Enter submitting input instead of inserting a newline for users with older keybindings
- VSCode: Added effort level indicator on the input border
- VSCode: Added `vscode://anthropic.claude-code/open` URI handler to open a new Claude Code tab programmatically, with optional `prompt` and `session` query parameters

## 2.1.71

- Added `/loop` command to run a prompt or slash command on a recurring interval (e.g. `/loop 5m check the deploy`)
- Added cron scheduling tools for recurring prompts within a session
- Added `voice:pushToTalk` keybinding to make the voice activation key rebindable in `keybindings.json` (default: space) — modifier+letter combos like `meta+k` have zero typing interference
- Added `fmt`, `comm`, `cmp`, `numfmt`, `expr`, `test`, `printf`, `getconf`, `seq`, `tsort`, and `pr` to the bash auto-approval allowlist
- Fixed stdin freeze in long-running sessions where keystrokes stop being processed but the process stays alive
- Fixed a 5–8 second startup freeze for users with voice mode enabled, caused by CoreAudio initialization blocking the main thread after system wake
- Fixed startup UI freeze when many claude.ai proxy connectors refresh an expired OAuth token simultaneously
- Fixed forked conversations (`/fork`) sharing the same plan file, which caused plan edits in one fork to overwrite the other
- Fixed the Read tool putting oversized images into context when image processing failed, breaking subsequent turns in long image-heavy sessions
- Fixed false-positive permission prompts for compound bash commands containing heredoc commit messages
- Fixed plugin installations being lost when running multiple Claude Code instances
- Fixed claude.ai connectors failing to reconnect after OAuth token refresh
- Fixed claude.ai MCP connector startup notifications appearing for every org-configured connector instead of only previously connected ones
- Fixed background agent completion notifications missing the output file path, which made it difficult for parent agents to recover agent results after context compaction
- Fixed duplicate output in Bash tool error messages when commands exit with non-zero status
- Fixed Chrome extension auto-detection getting permanently stuck on "not installed" after running on a machine without local Chrome
- Fixed `/plugin marketplace update` failing with merge conflicts when the marketplace is pinned to a branch/tag ref
- Fixed `/plugin marketplace add owner/repo@ref` incorrectly parsing `@` — previously only `#` worked as a ref separator, causing undiagnosable errors with `strictKnownMarketplaces`
- Fixed duplicate entries in `/permissions` Workspace tab when the same directory is added with and without a trailing slash
- Fixed `--print` hanging forever when team agents are configured — the exit loop no longer waits on long-lived `in_process_teammate` tasks
- Fixed "❯ Tool loaded." appearing in the REPL after every `ToolSearch` call
- Fixed prompting for `cd <cwd> && git ...` on Windows when the model uses a mingw-style path
- Improved startup time by deferring native image processor loading to first use
- Improved bridge session reconnection to complete within seconds after laptop wake from sleep, instead of waiting up to 10 minutes
- Improved `/plugin uninstall` to disable project-scoped plugins in `.claude/settings.local.json` instead of modifying `.claude/settings.json`, so changes don't affect teammates
- Improved plugin-provided MCP server deduplication — servers that duplicate a manually-configured server (same command/URL) are now skipped, preventing duplicate connections and tool sets. Suppressions are shown in the `/plugin` menu.
- Updated `/debug` to toggle debug logging on mid-session, since debug logs are no longer written by default
- Removed startup notification noise for unauthenticated org-registered claude.ai connectors

## 2.1.70

- Fixed API 400 errors when using `ANTHROPIC_BASE_URL` with a third-party gateway — tool search now correctly detects proxy endpoints and disables `tool_reference` blocks
- Fixed `API Error: 400 This model does not support the effort parameter` when using custom Bedrock inference profiles or other model identifiers not matching standard Claude naming patterns
- Fixed empty model responses immediately after `ToolSearch` — the server renders tool schemas with system-prompt-style tags at the prompt tail, which could confuse models into stopping early
- Fixed prompt-cache bust when an MCP server with `instructions` connects after the first turn
- Fixed Enter inserting a newline instead of submitting when typing over a slow SSH connection
- Fixed clipboard corrupting non-ASCII text (CJK, emoji) on Windows/WSL by using PowerShell `Set-Clipboard`
- Fixed extra VS Code windows opening at startup on Windows when running from the VS Code integrated terminal
- Fixed voice mode failing on Windows native binary with "native audio module could not be loaded"
- Fixed push-to-talk not activating on session start when `voiceEnabled: true` was set in settings
- Fixed markdown links containing `#NNN` references incorrectly pointing to the current repository instead of the linked URL
- Fixed repeated "Model updated to Opus 4.6" notification when a project's `.claude/settings.json` has a legacy Opus model string pinned
- Fixed plugins showing as inaccurately installed in `/plugin`
- Fixed plugins showing "not found in marketplace" errors on fresh startup by auto-refreshing after marketplace installation
- Fixed `/security-review` command failing with `unknown option merge-base` on older git versions
- Fixed `/color` command having no way to reset back to the default color — `/color default`, `/color gray`, `/color reset`, and `/color none` now restore the default
- Fixed a performance regression in the `AskUserQuestion` preview dialog that re-ran markdown rendering on every keystroke in the notes input
- Fixed feature flags read during early startup never refreshing their disk cache, causing stale values to persist across sessions
- Fixed `permissions.defaultMode` settings values other than `acceptEdits` or `plan` being applied in Claude Code Remote environments — they are now ignored
- Fixed skill listing being re-injected on every `--resume` (~600 tokens saved per resume)
- Fixed teleport marker not rendering in VS Code teleported sessions
- Improved error message when microphone captures silence to distinguish from "no speech detected"
- Improved compaction to preserve images in the summarizer request, allowing prompt cache reuse for faster and cheaper compaction
- Improved `/rename` to work while Claude is processing, instead of being silently queued
- Reduced prompt input re-renders during turns by ~74%
- Reduced startup memory by ~426KB for users without custom CA certificates
- Reduced Remote Control `/poll` rate to once per 10 minutes while connected (was 1–2s), cutting server load ~300×. Reconnection is unaffected — transport loss immediately wakes fast polling.
- [VSCode] Added spark icon in VS Code activity bar that lists all Claude Code sessions, with sessions opening as full editors
- [VSCode] Added full markdown document view for plans in VS Code, with support for adding comments to provide feedback
- [VSCode] Added native MCP server management dialog — use `/mcp` in the chat panel to enable/disable servers, reconnect, and manage OAuth authentication without switching to the terminal

## 2.1.69

- Added the `/claude-api` skill for building applications with the Claude API and Anthropic SDK
- Added Ctrl+U on an empty bash prompt (`!`) to exit bash mode, matching `escape` and `backspace`
- Added numeric keypad support for selecting options in Claude's interview questions (previously only the number row above QWERTY worked)
- Added optional name argument to `/remote-control` and `claude remote-control` (`/remote-control My Project` or `--name "My Project"`) to set a custom session title visible in claude.ai/code
- Added Voice STT support for 10 new languages (20 total) — Russian, Polish, Turkish, Dutch, Ukrainian, Greek, Czech, Danish, Swedish, Norwegian
- Added effort level display (e.g., "with low effort") to the logo and spinner, making it easier to see which effort setting is active
- Added agent name display in terminal title when using `claude --agent`
- Added `sandbox.enableWeakerNetworkIsolation` setting (macOS only) to allow Go programs like `gh`, `gcloud`, and `terraform` to verify TLS certificates when using a custom MITM proxy with `httpProxyPort`
- Added `includeGitInstructions` setting (and `CLAUDE_CODE_DISABLE_GIT_INSTRUCTIONS` env var) to remove built-in commit and PR workflow instructions from Claude's system prompt
- Added `/reload-plugins` command to activate pending plugin changes without restarting
- Added a one-time startup prompt suggesting Claude Code Desktop on macOS and Windows (max 3 showings, dismissible)
- Added `${CLAUDE_SKILL_DIR}` variable for skills to reference their own directory in SKILL.md content
- Added `InstructionsLoaded` hook event that fires when CLAUDE.md or `.claude/rules/*.md` files are loaded into context
- Added `agent_id` (for subagents) and `agent_type` (for subagents and `--agent`) to hook events
- Added `worktree` field to status line hook commands with name, path, branch, and original repo directory when running in a `--worktree` session
- Added `pluginTrustMessage` in managed settings to append organization-specific context to the plugin trust warning shown before installation
- Added policy limit fetching (e.g., remote control restrictions) for Team plan OAuth users, not just Enterprise
- Added `pathPattern` to `strictKnownMarketplaces` for regex-matching file/directory marketplace sources alongside `hostPattern` restrictions
- Added plugin source type `git-subdir` to point to a subdirectory within a git repo
- Added `oauth.authServerMetadataUrl` config option for MCP servers to specify a custom OAuth metadata discovery URL when standard discovery fails
- Fixed a security issue where nested skill discovery could load skills from gitignored directories like `node_modules`
- Fixed trust dialog silently enabling all `.mcp.json` servers on first run. You'll now see the per-server approval dialog as expected
- Fixed `claude remote-control` crashing immediately on npm installs with "bad option: --sdk-url" (anthropics/claude-code#28334)
- Fixed `--model claude-opus-4-0` and `--model claude-opus-4-1` resolving to deprecated Opus versions instead of current
- Fixed macOS keychain corruption when using multiple OAuth MCP servers. Large OAuth metadata blobs could overflow the `security -i` stdin buffer, silently leaving stale credentials behind and causing repeated `/login` prompts.
- Fixed `.credentials.json` losing `subscriptionType` (showing "Claude API" instead of "Claude Pro"/"Claude Max") when the profile endpoint transiently fails during token refresh (anthropics/claude-code#30185)
- Fixed ghost dotfiles (`.bashrc`, `HEAD`, etc.) appearing as untracked files in the working directory after sandboxed Bash commands on Linux
- Fixed Shift+Enter printing `[27;2;13~` instead of inserting a newline in Ghostty over SSH
- Fixed stash (Ctrl+S) being cleared when submitting a message while Claude is working
- Fixed ctrl+o (transcript toggle) freezing for many seconds in long sessions with lots of file edits
- Fixed plan mode feedback input not supporting multi-line text entry (backslash+Enter and Shift+Enter now insert newlines)
- Fixed cursor not moving down into blank lines at the top of the input box
- Fixed `/stats` crash when transcript files contain entries with missing or malformed timestamps
- Fixed a brief hang after a streaming error on long sessions (the transcript was being fully rewritten to drop one line; it is now truncated in place)
- Fixed `--setting-sources user` not blocking dynamically discovered project skills
- Fixed duplicate CLAUDE.md, slash commands, agents, and rules when running from a worktree nested inside its main repo (e.g. `claude -w`)
- Fixed plugin Stop/SessionEnd/etc hooks not firing after any `/plugin` operation
- Fixed plugin hooks being silently dropped when two plugins use the same `${CLAUDE_PLUGIN_ROOT}/...` command template
- Fixed memory leak in long-running SDK/CCR sessions where conversation messages were retained unnecessarily
- Fixed API 400 errors in forked agents (autocompact, summarization) when resuming sessions that were interrupted mid-tool-batch
- Fixed "unexpected tool_use_id found in tool_result blocks" error when resuming conversations that start with an orphaned tool result
- Fixed teammates accidentally spawning nested teammates via the Agent tool's `name` parameter
- Fixed `CLAUDE_CODE_MAX_OUTPUT_TOKENS` being ignored during conversation compaction
- Fixed `/compact` summary rendering as a user bubble in SDK consumers (Claude Code Remote web UI, VSCode extension)
- Fixed voice space bar getting stuck after a failed voice activation (module loading race, feature flags not yet fetched)
- Fixed worktree file copy on Windows
- Fixed global `.claude` folder detection on Windows
- Fixed symlink bypass where writing new files through a symlinked parent directory could escape the working directory in `acceptEdits` mode
- Fixed sandbox prompting users to approve non-allowed domains when `allowManagedDomainsOnly` is enabled in managed settings — non-allowed domains are now blocked automatically with no bypass
- Fixed interactive tools (e.g., `AskUserQuestion`) being silently auto-allowed when listed in a skill's allowed-tools, bypassing the permission prompt and running with empty answers
- Fixed multi-GB memory spike when committing with large untracked binary files in the working tree
- Fixed Escape not interrupting a running turn when the input box has draft text. Use Up arrow to pull queued messages back for editing, or Ctrl+U to clear the input line.
- Fixed Android app crash when running local slash commands (`/voice`, `/cost`) in Remote Control sessions
- Fixed a memory leak where old message array versions accumulated in React Compiler `memoCache` over long sessions
- Fixed a memory leak where REPL render scopes accumulated over long sessions (~35MB over 1000 turns)
- Fixed memory retention in in-process teammates where the parent's full conversation history was pinned for the teammate's lifetime, preventing GC after `/clear` or auto-compact
- Fixed a memory leak in interactive mode where hook events could accumulate unboundedly during long sessions
- Fixed hang when `--mcp-config` points to a corrupted file
- Fixed slow startup when many skills/plugins are installed
- Fixed `cd <outside-dir> && <cmd>` permission prompt to surface the chained command instead of only showing "Yes, allow reading from <dir>/"
- Fixed conditional `.claude/rules/*.md` files (with `paths:` frontmatter) and nested CLAUDE.md files not loading in print mode (`claude -p`)
- Fixed `/clear` not fully clearing all session caches, reducing memory retention in long sessions
- Fixed terminal flicker caused by animated elements at the scrollback boundary
- Fixed UI frame drops on macOS when using MCP servers with OAuth (regression from 2.1.x)
- Fixed occasional frame stalls during typing caused by synchronous debug log flushes
- Fixed `TeammateIdle` and `TaskCompleted` hooks to support `{"continue": false, "stopReason": "..."}` to stop the teammate, matching `Stop` hook behavior
- Fixed `WorktreeCreate` and `WorktreeRemove` plugin hooks being silently ignored
- Fixed skill descriptions with colons (e.g., "Triggers include: X, Y, Z") failing to load from SKILL.md frontmatter
- Fixed project skills without a `description:` frontmatter field not appearing in Claude's available skills list
- Fixed `/context` showing identical token counts for all MCP tools from a server
- Fixed literal `nul` file creation on Windows when the model uses CMD-style `2>nul` redirection in Git Bash
- Fixed extra blank lines appearing below each tool call in the expanded subagent transcript view (Ctrl+O)
- Fixed Tab/arrow keys not cycling Settings tabs when `/config` search box is focused but empty
- Fixed service key OAuth sessions (CCR containers) spamming `[ERROR]` logs with 403s from profile-scoped endpoints
- Fixed inconsistent color for "Remote Control active" status indicator
- Fixed Voice waveform cursor covering the first suffix letter when dictating mid-input
- Fixed Voice input showing all 5 spaces during warmup instead of capping at ~2 (aligning with the "keep holding…" hint)
- Improved spinner performance by isolating the 50ms animation loop from the surrounding shell, reducing render and CPU overhead during turns
- Improved UI rendering performance in native binaries with React Compiler
- Improved `--worktree` startup by eliminating a git subprocess on the startup path
- Improved macOS startup by eliminating redundant settings-file reloads when managed settings resolve
- Improved macOS startup for Claude.ai enterprise/team users by skipping an unnecessary keychain lookup
- Improved MCP `-p` startup by pipelining claude.ai config fetch with local connections and using a concurrency pool instead of sequential batching
- Improved voice startup by removing imperceptible warmup pulse animations that were causing re-render stutter
- Improved MCP binary content handling: tools returning PDFs, Office documents, or audio now save decoded bytes to disk with the correct file extension instead of dumping raw base64 into the conversation context. WebFetch also saves binary responses alongside its summary.
- Improved memory usage in long sessions by stabilizing `onSubmit` across message updates
- Improved LSP tool rendering and memory context building to no longer read entire files
- Improved session upload and memory sync to avoid reading large files into memory before size/binary checks
- Improved file operation performance by avoiding reading file contents for existence checks (6 sites)
- Improved documentation to clarify that `--append-system-prompt-file` and `--system-prompt-file` work in interactive mode (the docs previously said print mode only)
- Reduced baseline memory by ~16MB by deferring Yoga WASM preloading
- Reduced memory footprint for SDK and CCR sessions using stream-json output
- Reduced memory usage when resuming large sessions (including compacted history)
- Reduced token usage on multi-agent tasks with more concise subagent final reports
- Changed Sonnet 4.5 users on Pro/Max/Team Premium to be automatically migrated to Sonnet 4.6
- Changed the `/resume` picker to show your most recent prompt instead of the first one. This also resolves some titles appearing as `(session)`.
- Changed claude.ai MCP connector failures to show a notification instead of silently disappearing from the tool list
- Changed example command suggestions to be generated deterministically instead of calling Haiku
- Changed resuming after compaction to no longer produce a preamble recap before continuing
- [SDK] Changed task creation to no longer require the `activeForm` field — the spinner falls back to the task subject
- [VSCode] Added compaction display as a collapsible "Compacted chat" card with the summary inside
- [VSCode] The permission mode picker now respects `permissions.disableBypassPermissionsMode` from your effective Claude Code settings (including managed/policy settings) — when set to `disable`, bypass permissions mode is hidden from the picker
- [VSCode] Fixed RTL text (Arabic, Hebrew, Persian) rendering reversed in the chat panel (regression in v2.1.63)

## 2.1.68

- Opus 4.6 now defaults to medium effort for Max and Team subscribers. Medium effort works well for most tasks — it's the sweet spot between speed and thoroughness. You can change this anytime with `/model`
- Re-introduced the "ultrathink" keyword to enable high effort for the next turn
- Removed Opus 4 and 4.1 from Claude Code on the first-party API — users with these models pinned are automatically moved to Opus 4.6

## 2.1.66

- Reduced spurious error logging

## 2.1.63

- Added `/simplify` and `/batch` bundled slash commands
- Fixed local slash command output like /cost appearing as user-sent messages instead of system messages in the UI
- Project configs & auto memory now shared across git worktrees of the same repository
- Added `ENABLE_CLAUDEAI_MCP_SERVERS=false` env var to opt out from making claude.ai MCP servers available
- Improved `/model` command to show the currently active model in the slash command menu
- Added HTTP hooks, which can POST JSON to a URL and receive JSON instead of running a shell command
- Fixed listener leak in bridge polling loop
- Fixed listener leak in MCP OAuth flow cleanup
- Added manual URL paste fallback during MCP OAuth authentication. If the automatic localhost redirect doesn't work, you can paste the callback URL to complete authentication.
- Fixed memory leak when navigating hooks configuration menu
- Fixed listener leak in interactive permission handler during auto-approvals
- Fixed file count cache ignoring glob ignore patterns
- Fixed memory leak in bash command prefix cache
- Fixed MCP tool/resource cache leak on server reconnect
- Fixed IDE host IP detection cache incorrectly sharing results across ports
- Fixed WebSocket listener leak on transport reconnect
- Fixed memory leak in git root detection cache that could cause unbounded growth in long-running sessions
- Fixed memory leak in JSON parsing cache that grew unbounded over long sessions
- VSCode: Fixed remote sessions not appearing in conversation history
- Fixed a race condition in the REPL bridge where new messages could arrive at the server interleaved with historical messages during the initial connection flush, causing message ordering issues.
- Fixed memory leak where long-running teammates retained all messages in AppState even after conversation compaction
- Fixed a memory leak where MCP server fetch caches were not cleared on disconnect, causing growing memory usage with servers that reconnect frequently
- Improved memory usage in long sessions with subagents by stripping heavy progress message payloads during context compaction
- Added "Always copy full response" option to the `/copy` picker. When selected, future `/copy` commands will skip the code block picker and copy the full response directly.
- VSCode: Added session rename and remove actions to the sessions list
- Fixed `/clear` not resetting cached skills, which could cause stale skill content to persist in the new conversation

## 2.1.62

- Fixed prompt suggestion cache regression that reduced cache hit rates

## 2.1.61

- Fixed concurrent writes corrupting config file on Windows

## 2.1.59

- Claude automatically saves useful context to auto-memory. Manage with /memory
- Added `/copy` command to show an interactive picker when code blocks are present, allowing selection of individual code blocks or the full response.
- Improved "always allow" prefix suggestions for compound bash commands (e.g. `cd /tmp && git fetch && git push`) to compute smarter per-subcommand prefixes instead of treating the whole command as one
- Improved ordering of short task lists
- Improved memory usage in multi-agent sessions by releasing completed subagent task state
- Fixed MCP OAuth token refresh race condition when running multiple Claude Code instances simultaneously
- Fixed shell commands not showing a clear error message when the working directory has been deleted
- Fixed config file corruption that could wipe authentication when multiple Claude Code instances ran simultaneously

## 2.1.58

- Expand Remote Control to more users

## 2.1.56

- VS Code: Fixed another cause of "command 'claude-vscode.editor.openLast' not found" crashes

## 2.1.55

- Fixed BashTool failing on Windows with EINVAL error

## 2.1.53

- Fixed a UI flicker where user input would briefly disappear after submission before the message rendered
- Fixed bulk agent kill (ctrl+f) to send a single aggregate notification instead of one per agent, and to properly clear the command queue
- Fixed graceful shutdown sometimes leaving stale sessions when using Remote Control by parallelizing teardown network calls
- Fixed `--worktree` sometimes being ignored on first launch
- Fixed a panic ("switch on corrupted value") on Windows
- Fixed a crash that could occur when spawning many processes on Windows
- Fixed a crash in the WebAssembly interpreter on Linux x64 & Windows x64
- Fixed a crash that sometimes occurred after 2 minutes on Windows ARM64

## 2.1.52

- VS Code: Fixed extension crash on Windows ("command 'claude-vscode.editor.openLast' not found")

## 2.1.51

- Added `claude remote-control` subcommand for external builds, enabling local environment serving for all users.
- Updated plugin marketplace default git timeout from 30s to 120s and added `CLAUDE_CODE_PLUGIN_GIT_TIMEOUT_MS` to configure.
- Added support for custom npm registries and specific version pinning when installing plugins from npm sources
- BashTool now skips login shell (`-l` flag) by default when a shell snapshot is available, improving command execution performance. Previously this required setting `CLAUDE_BASH_NO_LOGIN=true`.
- Fixed a security issue where `statusLine` and `fileSuggestion` hook commands could execute without workspace trust acceptance in interactive mode.
- Tool results larger than 50K characters are now persisted to disk (previously 100K). This reduces context window usage and improves conversation longevity.
- Fixed a bug where duplicate `control_response` messages (e.g. from WebSocket reconnects) could cause API 400 errors by pushing duplicate assistant messages into the conversation.
- Added `CLAUDE_CODE_ACCOUNT_UUID`, `CLAUDE_CODE_USER_EMAIL`, and `CLAUDE_CODE_ORGANIZATION_UUID` environment variables for SDK callers to provide account info synchronously, eliminating a race condition where early telemetry events lacked account metadata.
- Fixed slash command autocomplete crashing when a plugin's SKILL.md description is a YAML array or other non-string type
- The `/model` picker now shows human-readable labels (e.g., "Sonnet 4.5") instead of raw model IDs for pinned model versions, with an upgrade hint when a newer version is available.
- Managed settings can now be set via macOS plist or Windows Registry. Learn more at https://code.claude.com/docs/en/settings#settings-files

## 2.1.50

- Added support for `startupTimeout` configuration for LSP servers
- Added `WorktreeCreate` and `WorktreeRemove` hook events, enabling custom VCS setup and teardown when agent worktree isolation creates or removes worktrees.
- Fixed a bug where resumed sessions could be invisible when the working directory involved symlinks, because the session storage path was resolved at different times during startup. Also fixed session data loss on SSH disconnect by flushing session data before hooks and analytics in the graceful shutdown sequence.
- Linux: Fixed native modules not loading on systems with glibc older than 2.30 (e.g., RHEL 8)
- Fixed memory leak in agent teams where completed teammate tasks were never garbage collected from session state
- Fixed `CLAUDE_CODE_SIMPLE` to fully strip down skills, session memory, custom agents, and CLAUDE.md token counting
- Fixed `/mcp reconnect` freezing the CLI when given a server name that doesn't exist
- Fixed memory leak where completed task state objects were never removed from AppState
- Added support for `isolation: worktree` in agent definitions, allowing agents to declaratively run in isolated git worktrees.
- `CLAUDE_CODE_SIMPLE` mode now also disables MCP tools, attachments, hooks, and CLAUDE.md file loading for a fully minimal experience.
- Fixed bug where MCP tools were not discovered when tool search is enabled and a prompt is passed in as a launch argument
- Improved memory usage during long sessions by clearing internal caches after compaction
- Added `claude agents` CLI command to list all configured agents
- Improved memory usage during long sessions by clearing large tool results after they have been processed
- Fixed a memory leak where LSP diagnostic data was never cleaned up after delivery, causing unbounded memory growth in long sessions
- Fixed a memory leak where completed task output was not freed from memory, reducing memory usage in long sessions with many tasks
- Improved startup performance for headless mode (`-p` flag) by deferring Yoga WASM and UI component imports
- Fixed prompt suggestion cache regression that reduced cache hit rates
- Fixed unbounded memory growth in long sessions by capping file history snapshots
- Added `CLAUDE_CODE_DISABLE_1M_CONTEXT` environment variable to disable 1M context window support
- Opus 4.6 (fast mode) now includes the full 1M context window
- VSCode: Added `/extra-usage` command support in VS Code sessions
- Fixed memory leak where TaskOutput retained recent lines after cleanup
- Fixed memory leak in CircularBuffer where cleared items were retained in the backing array
- Fixed memory leak in shell command execution where ChildProcess and AbortController references were retained after cleanup

## 2.1.49

- Improved MCP OAuth authentication with step-up auth support and discovery caching, reducing redundant network requests during server connections
- Added `--worktree` (`-w`) flag to start Claude in an isolated git worktree
- Subagents support `isolation: "worktree"` for working in a temporary git worktree
- Added Ctrl+F keybinding to kill background agents (two-press confirmation)
- Agent definitions support `background: true` to always run as a background task
- Plugins can ship `settings.json` for default configuration
- Fixed file-not-found errors to suggest corrected paths when the model drops the repo folder
- Fixed Ctrl+C and ESC being silently ignored when background agents are running and the main thread is idle. Pressing twice within 3 seconds now kills all background agents.
- Fixed prompt suggestion cache regression that reduced cache hit rates.
- Fixed `plugin enable` and `plugin disable` to auto-detect the correct scope when `--scope` is not specified, instead of always defaulting to user scope
- Simple mode (`CLAUDE_CODE_SIMPLE`) now includes the file edit tool in addition to the Bash tool, allowing direct file editing in simple mode.
- Permission suggestions are now populated when safety checks trigger an ask response, enabling SDK consumers to display permission options
- Sonnet 4.5 with 1M context is being removed from the Max plan in favor of our frontier Sonnet 4.6 model, which now has 1M context. Please switch in /model.
- Fixed verbose mode not updating thinking block display when toggled via `/config` — memo comparators now correctly detect verbose changes
- Fixed unbounded WASM memory growth during long sessions by periodically resetting the tree-sitter parser
- Fixed potential rendering issues caused by stale yoga layout references
- Improved performance in non-interactive mode (`-p`) by skipping unnecessary API calls during startup
- Improved performance by caching authentication failures for HTTP and SSE MCP servers, avoiding repeated connection attempts to servers requiring auth
- Fixed unbounded memory growth during long-running sessions caused by Yoga WASM linear memory never shrinking
- SDK model info now includes `supportsEffort`, `supportedEffortLevels`, and `supportsAdaptiveThinking` fields so consumers can discover model capabilities.
- Added `ConfigChange` hook event that fires when configuration files change during a session, enabling enterprise security auditing and optional blocking of settings changes.
- Improved startup performance by caching MCP auth failures to avoid redundant connection attempts
- Improved startup performance by reducing HTTP calls for analytics token counting
- Improved startup performance by batching MCP tool token counting into a single API call
- Fixed `disableAllHooks` setting to respect managed settings hierarchy — non-managed settings can no longer disable managed hooks set by policy (#26637)
- Fixed `--resume` session picker showing raw XML tags for sessions that start with commands like `/clear`. Now correctly falls through to the session ID fallback.
- Improved permission prompts for path safety and working directory blocks to show the reason for the restriction instead of a bare prompt with no context

## 2.1.47

- Fixed FileWriteTool line counting to preserve intentional trailing blank lines instead of stripping them with `trimEnd()`.
- Fixed Windows terminal rendering bugs caused by `os.EOL` (`\r\n`) in display code — line counts now show correct values instead of always showing 1 on Windows.
- Improved VS Code plan preview: auto-updates as Claude iterates, enables commenting only when the plan is ready for review, and keeps the preview open when rejecting so Claude can revise.
- Fixed a bug where bold and colored text in markdown output could shift to the wrong characters on Windows due to `\r\n` line endings.
- Fixed compaction failing when conversation contains many PDF documents by stripping document blocks alongside images before sending to the compaction API (anthropics/claude-code#26188)
- Improved memory usage in long-running sessions by releasing API stream buffers, agent context, and skill state after use
- Improved startup performance by deferring SessionStart hook execution, reducing time-to-interactive by ~500ms.
- Fixed an issue where bash tool output was silently discarded on Windows when using MSYS2 or Cygwin shells.
- Improved performance of `@` file mentions - file suggestions now appear faster by pre-warming the index on startup and using session-based caching with background refresh.
- Improved memory usage by trimming agent task message history after tasks complete
- Improved memory usage during long agent sessions by eliminating O(n²) message accumulation in progress updates
- Fixed the bash permission classifier to validate that returned match descriptions correspond to actual input rules, preventing hallucinated descriptions from incorrectly granting permissions
- Fixed user-defined agents only loading one file on NFS/FUSE filesystems that report zero inodes (anthropics/claude-code#26044)
- Fixed plugin agent skills silently failing to load when referenced by bare name instead of fully-qualified plugin name (anthropics/claude-code#25834)
- Search patterns in collapsed tool results are now displayed in quotes for clarity
- Windows: Fixed CWD tracking temp files never being cleaned up, causing them to accumulate indefinitely (anthropics/claude-code#17600)
- Use `ctrl+f` to kill all background agents instead of double-pressing ESC. Background agents now continue running when you press ESC to cancel the main thread, giving you more control over agent lifecycle.
- Fixed API 400 errors ("thinking blocks cannot be modified") that occurred in sessions with concurrent agents, caused by interleaved streaming content blocks preventing proper message merging.
- Simplified teammate navigation to use only Shift+Down (with wrapping) instead of both Shift+Up and Shift+Down.
- Fixed an issue where a single file write/edit error would abort all other parallel file write/edit operations. Independent file mutations now complete even when a sibling fails.
- Added `last_assistant_message` field to Stop and SubagentStop hook inputs, providing the final assistant response text so hooks can access it without parsing transcript files.
- Fixed custom session titles set via `/rename` being lost after resuming a conversation (anthropics/claude-code#23610)
- Fixed collapsed read/search hint text overflowing on narrow terminals by truncating from the start.
- Fixed an issue where bash commands with backslash-newline continuation lines (e.g., long commands split across multiple lines with `\`) would produce spurious empty arguments, potentially breaking command execution.
- Fixed built-in slash commands (`/help`, `/model`, `/compact`, etc.) being hidden from the autocomplete dropdown when many user skills are installed (anthropics/claude-code#22020)
- Fixed MCP servers not appearing in the MCP Management Dialog after deferred loading
- Fixed session name persisting in status bar after `/clear` command (anthropics/claude-code#26082)
- Fixed crash when a skill's `name` or `description` in SKILL.md frontmatter is a bare number (e.g., `name: 3000`) — the value is now properly coerced to a string (anthropics/claude-code#25837)
- Fixed /resume silently dropping sessions when the first message exceeds 16KB or uses array-format content (anthropics/claude-code#25721)
- Added `chat:newline` keybinding action for configurable multi-line input (anthropics/claude-code#26075)
- Added `added_dirs` to the statusline JSON `workspace` section, exposing directories added via `/add-dir` to external scripts (anthropics/claude-code#26096)
- Fixed `claude doctor` misclassifying mise and asdf-managed installations as native installs (anthropics/claude-code#26033)
- Fixed zsh heredoc failing with "read-only file system" error in sandboxed commands (anthropics/claude-code#25990)
- Fixed agent progress indicator showing inflated tool use count (anthropics/claude-code#26023)
- Fixed image pasting not working on WSL2 systems where Windows copies images as BMP format (anthropics/claude-code#25935)
- Fixed background agent results returning raw transcript data instead of the agent's final answer (anthropics/claude-code#26012)
- Fixed Warp terminal incorrectly prompting for Shift+Enter setup when it supports it natively (anthropics/claude-code#25957)
- Fixed CJK wide characters causing misaligned timestamps and layout elements in the TUI (anthropics/claude-code#26084)
- Fixed custom agent `model` field in `.claude/agents/*.md` being ignored when spawning team teammates (anthropics/claude-code#26064)
- Fixed plan mode being lost after context compaction, causing the model to switch from planning to implementation mode (anthropics/claude-code#26061)
- Fixed `alwaysThinkingEnabled: true` in settings.json not enabling thinking mode on Bedrock and Vertex providers (anthropics/claude-code#26074)
- Fixed `tool_decision` OTel telemetry event not being emitted in headless/SDK mode (anthropics/claude-code#26059)
- Fixed session name being lost after context compaction — renamed sessions now preserve their custom title through compaction (anthropics/claude-code#26121)
- Increased initial session count in resume picker from 10 to 50 for faster session discovery (anthropics/claude-code#26123)
- Windows: fixed worktree session matching when drive letter casing differs (anthropics/claude-code#26123)
- Fixed `/resume <session-id>` failing to find sessions whose first message exceeds 16KB (anthropics/claude-code#25920)
- Fixed "Always allow" on multiline bash commands creating invalid permission patterns that corrupt settings (anthropics/claude-code#25909)
- Fixed React crash (error #31) when a skill's `argument-hint` in SKILL.md frontmatter uses YAML sequence syntax (e.g., `[topic: foo | bar]`) — the value is now properly coerced to a string (anthropics/claude-code#25826)
- Fixed crash when using `/fork` on sessions that used web search — null entries in search results from transcript deserialization are now handled gracefully (anthropics/claude-code#25811)
- Fixed read-only git commands triggering FSEvents file watcher loops on macOS by adding --no-optional-locks flag (anthropics/claude-code#25750)
- Fixed custom agents and skills not being discovered when running from a git worktree — project-level `.claude/agents/` and `.claude/skills/` from the main repository are now included (anthropics/claude-code#25816)
- Fixed non-interactive subcommands like `claude doctor` and `claude plugin validate` being blocked inside nested Claude sessions (anthropics/claude-code#25803)
- Windows: Fixed the same CLAUDE.md file being loaded twice when drive letter casing differs between paths (anthropics/claude-code#25756)
- Fixed inline code spans in markdown being incorrectly parsed as bash commands (anthropics/claude-code#25792)
- Fixed teammate spinners not respecting custom spinnerVerbs from settings (anthropics/claude-code#25748)
- Fixed shell commands permanently failing after a command deletes its own working directory (anthropics/claude-code#26136)
- Fixed hooks (PreToolUse, PostToolUse) silently failing to execute on Windows by using Git Bash instead of cmd.exe (anthropics/claude-code#25981)
- Fixed LSP `findReferences` and other location-based operations returning results from gitignored files (e.g., `node_modules/`, `venv/`) (anthropics/claude-code#26051)
- Moved config backup files from home directory root to `~/.claude/backups/` to reduce home directory clutter (anthropics/claude-code#26130)
- Fixed sessions with large first prompts (>16KB) disappearing from the /resume list (anthropics/claude-code#26140)
- Fixed shell functions with double-underscore prefixes (e.g., `__git_ps1`) not being preserved across shell sessions (anthropics/claude-code#25824)
- Fixed spinner showing "0 tokens" counter before any tokens have been received (anthropics/claude-code#26105)
- VSCode: Fixed conversation messages appearing dimmed while the AskUserQuestion dialog is open (anthropics/claude-code#26078)
- Fixed background tasks failing in git worktrees due to remote URL resolution reading from worktree-specific gitdir instead of the main repository config (anthropics/claude-code#26065)
- Fixed Right Alt key leaving visible `[25~` escape sequence residue in the input field on Windows/Git Bash terminals (anthropics/claude-code#25943)
- The `/rename` command now updates the terminal tab title by default (anthropics/claude-code#25789)
- Fixed Edit tool silently corrupting Unicode curly quotes (\u201c\u201d \u2018\u2019) by replacing them with straight quotes when making edits (anthropics/claude-code#26141)
- Fixed OSC 8 hyperlinks only being clickable on the first line when link text wraps across multiple terminal lines.

## 2.1.46

- Fixed orphaned CC processes after terminal disconnect on macOS
- Added support for using claude.ai MCP connectors in Claude Code

## 2.1.45

- Added support for Claude Sonnet 4.6
- Added support for reading `enabledPlugins` and `extraKnownMarketplaces` from `--add-dir` directories
- Added `spinnerTipsOverride` setting to customize spinner tips — configure `tips` with an array of custom tip strings, and optionally set `excludeDefault: true` to show only your custom tips instead of the built-in ones
- Added `SDKRateLimitInfo` and `SDKRateLimitEvent` types to the SDK, enabling consumers to receive rate limit status updates including utilization, reset times, and overage information
- Fixed Agent Teams teammates failing on Bedrock, Vertex, and Foundry by propagating API provider environment variables to tmux-spawned processes (anthropics/claude-code#23561)
- Fixed sandbox "operation not permitted" errors when writing temporary files on macOS by using the correct per-user temp directory (anthropics/claude-code#21654)
- Fixed Task tool (backgrounded agents) crashing with a `ReferenceError` on completion (anthropics/claude-code#22087)
- Fixed autocomplete suggestions not being accepted on Enter when images are pasted in the input
- Fixed skills invoked by subagents incorrectly appearing in main session context after compaction
- Fixed excessive `.claude.json.backup` files accumulating on every startup
- Fixed plugin-provided commands, agents, and hooks not being available immediately after installation without requiring a restart
- Improved startup performance by removing eager loading of session history for stats caching
- Improved memory usage for shell commands that produce large output — RSS no longer grows unboundedly with command output size
- Improved collapsed read/search groups to show the current file or search pattern being processed beneath the summary line while active
- [VSCode] Improved permission destination choice (project/user/session) to persist across sessions

## 2.1.44

- Fixed ENAMETOOLONG errors for deeply-nested directory paths
- Fixed auth refresh errors

## 2.1.43

- Fixed AWS auth refresh hanging indefinitely by adding a 3-minute timeout
- Fixed spurious warnings for non-agent markdown files in `.claude/agents/` directory
- Fixed structured-outputs beta header being sent unconditionally on Vertex/Bedrock

## 2.1.42

- Improved startup performance by deferring Zod schema construction
- Improved prompt cache hit rates by moving date out of system prompt
- Added one-time Opus 4.6 effort callout for eligible users
- Fixed /resume showing interrupt messages as session titles
- Fixed image dimension limit errors to suggest /compact

## 2.1.41

- Added guard against launching Claude Code inside another Claude Code session
- Fixed Agent Teams using wrong model identifier for Bedrock, Vertex, and Foundry customers
- Fixed a crash when MCP tools return image content during streaming
- Fixed /resume session previews showing raw XML tags instead of readable command names
- Improved model error messages for Bedrock/Vertex/Foundry users with fallback suggestions
- Fixed plugin browse showing misleading "Space to Toggle" hint for already-installed plugins
- Fixed hook blocking errors (exit code 2) not showing stderr to the user
- Added `speed` attribute to OTel events and trace spans for fast mode visibility
- Added `claude auth login`, `claude auth status`, and `claude auth logout` CLI subcommands
- Added Windows ARM64 (win32-arm64) native binary support
- Improved `/rename` to auto-generate session name from conversation context when called without arguments
- Improved narrow terminal layout for prompt footer
- Fixed file resolution failing for @-mentions with anchor fragments (e.g., `@README.md#installation`)
- Fixed FileReadTool blocking the process on FIFOs, `/dev/stdin`, and large files
- Fixed background task notifications not being delivered in streaming Agent SDK mode
- Fixed cursor jumping to end on each keystroke in classifier rule input
- Fixed markdown link display text being dropped for raw URL
- Fixed auto-compact failure error notifications being shown to users
- Fixed permission wait time being included in subagent elapsed time display
- Fixed proactive ticks firing while in plan mode
- Fixed clear stale permission rules when settings change on disk
- Fixed hook blocking errors showing stderr content in UI

## 2.1.39

- Improved terminal rendering performance
- Fixed fatal errors being swallowed instead of displayed
- Fixed process hanging after session close
- Fixed character loss at terminal screen boundary
- Fixed blank lines in verbose transcript view

## 2.1.38

- Fixed VS Code terminal scroll-to-top regression introduced in 2.1.37
- Fixed Tab key queueing slash commands instead of autocompleting
- Fixed bash permission matching for commands using environment variable wrappers
- Fixed text between tool uses disappearing when not using streaming
- Fixed duplicate sessions when resuming in VS Code extension
- Improved heredoc delimiter parsing to prevent command smuggling
- Blocked writes to `.claude/skills` directory in sandbox mode

## 2.1.37

- Fixed an issue where /fast was not immediately available after enabling /extra-usage

## 2.1.36

- Fast mode is now available for Opus 4.6. Learn more at https://code.claude.com/docs/en/fast-mode

## 2.1.34

- Fixed a crash when agent teams setting changed between renders
- Fixed a bug where commands excluded from sandboxing (via `sandbox.excludedCommands` or `dangerouslyDisableSandbox`) could bypass the Bash ask permission rule when `autoAllowBashIfSandboxed` was enabled

## 2.1.33

- Fixed agent teammate sessions in tmux to send and receive messages
- Fixed warnings about agent teams not being available on your current plan
- Added `TeammateIdle` and `TaskCompleted` hook events for multi-agent workflows
- Added support for restricting which sub-agents can be spawned via `Task(agent_type)` syntax in agent "tools" frontmatter
- Added `memory` frontmatter field support for agents, enabling persistent memory with `user`, `project`, or `local` scope
- Added plugin name to skill descriptions and `/skills` menu for better discoverability
- Fixed an issue where submitting a new message while the model was in extended thinking would interrupt the thinking phase
- Fixed an API error that could occur when aborting mid-stream, where whitespace text combined with a thinking block would bypass normalization and produce an invalid request
- Fixed API proxy compatibility issue where 404 errors on streaming endpoints no longer triggered non-streaming fallback
- Fixed an issue where proxy settings configured via `settings.json` environment variables were not applied to WebFetch and other HTTP requests on the Node.js build
- Fixed `/resume` session picker showing raw XML markup instead of clean titles for sessions started with slash commands
- Improved error messages for API connection failures — now shows specific cause (e.g., ECONNREFUSED, SSL errors) instead of generic "Connection error"
- Errors from invalid managed settings are now surfaced
- VSCode: Added support for remote sessions, allowing OAuth users to browse and resume sessions from claude.ai
- VSCode: Added git branch and message count to the session picker, with support for searching by branch name
- VSCode: Fixed scroll-to-bottom under-scrolling on initial session load and session switch

## 2.1.32

- Claude Opus 4.6 is now available!
- Added research preview agent teams feature for multi-agent collaboration (token-intensive feature, requires setting CLAUDE_CODE_EXPERIMENTAL_AGENT_TEAMS=1)
- Claude now automatically records and recalls memories as it works
- Added "Summarize from here" to the message selector, allowing partial conversation summarization.
- Skills defined in `.claude/skills/` within additional directories (`--add-dir`) are now loaded automatically.
- Fixed `@` file completion showing incorrect relative paths when running from a subdirectory
- Updated --resume to re-use --agent value specified in previous conversation by default.
- Fixed: Bash tool no longer throws "Bad substitution" errors when heredocs contain JavaScript template literals like `${index + 1}`, which previously interrupted tool execution
- Skill character budget now scales with context window (2% of context), so users with larger context windows can see more skill descriptions without truncation
- Fixed Thai/Lao spacing vowels (สระ า, ำ) not rendering correctly in the input field
- VSCode: Fixed slash commands incorrectly being executed when pressing Enter with preceding text in the input field
- VSCode: Added spinner when loading past conversations list

## 2.1.31

- Added session resume hint on exit, showing how to continue your conversation later
- Added support for full-width (zenkaku) space input from Japanese IME in checkbox selection
- Fixed PDF too large errors permanently locking up sessions, requiring users to start a new conversation
- Fixed bash commands incorrectly reporting failure with "Read-only file system" errors when sandbox mode was enabled
- Fixed a crash that made sessions unusable after entering plan mode when project config in `~/.claude.json` was missing default fields
- Fixed `temperatureOverride` being silently ignored in the streaming API path, causing all streaming requests to use the default temperature (1) regardless of the configured override
- Fixed LSP shutdown/exit compatibility with strict language servers that reject null params
- Improved system prompts to more clearly guide the model toward using dedicated tools (Read, Edit, Glob, Grep) instead of bash equivalents (`cat`, `sed`, `grep`, `find`), reducing unnecessary bash command usage
- Improved PDF and request size error messages to show actual limits (100 pages, 20MB)
- Reduced layout jitter in the terminal when the spinner appears and disappears during streaming
- Removed misleading Anthropic API pricing from model selector for third-party provider (Bedrock, Vertex, Foundry) users

## 2.1.30

- Added `pages` parameter to the Read tool for PDFs, allowing specific page ranges to be read (e.g., `pages: "1-5"`). Large PDFs (>10 pages) now return a lightweight reference when `@` mentioned instead of being inlined into context.
- Added pre-configured OAuth client credentials for MCP servers that don't support Dynamic Client Registration (e.g., Slack). Use `--client-id` and `--client-secret` with `claude mcp add`.
- Added `/debug` for Claude to help troubleshoot the current session
- Added support for additional `git log` and `git show` flags in read-only mode (e.g., `--topo-order`, `--cherry-pick`, `--format`, `--raw`)
- Added token count, tool uses, and duration metrics to Task tool results
- Added reduced motion mode to the config
- Fixed phantom "(no content)" text blocks appearing in API conversation history, reducing token waste and potential model confusion
- Fixed prompt cache not correctly invalidating when tool descriptions or input schemas changed, only when tool names changed
- Fixed 400 errors that could occur after running `/login` when the conversation contained thinking blocks
- Fixed a hang when resuming sessions with corrupted transcript files containing `parentUuid` cycles
- Fixed rate limit message showing incorrect "/upgrade" suggestion for Max 20x users when extra-usage is unavailable
- Fixed permission dialogs stealing focus while actively typing
- Fixed subagents not being able to access SDK-provided MCP tools because they were not synced to the shared application state
- Fixed a regression where Windows users with a `.bashrc` file could not run bash commands
- Improved memory usage for `--resume` (68% reduction for users with many sessions) by replacing the session index with lightweight stat-based loading and progressive enrichment
- Improved `TaskStop` tool to display the stopped command/task description in the result line instead of a generic "Task stopped" message
- Changed `/model` to execute immediately instead of being queued
- [VSCode] Added multiline input support to the "Other" text input in question dialogs (use Shift+Enter for new lines)
- [VSCode] Fixed duplicate sessions appearing in the session list when starting a new conversation

## 2.1.29

- Fixed startup performance issues when resuming sessions that have `saved_hook_context`

## 2.1.27

- Added tool call failures and denials to debug logs
- Fixed context management validation error for gateway users, ensuring `CLAUDE_CODE_DISABLE_EXPERIMENTAL_BETAS=1` avoids the error
- Added `--from-pr` flag to resume sessions linked to a specific GitHub PR number or URL
- Sessions are now automatically linked to PRs when created via `gh pr create`
- Fixed /context command not displaying colored output
- Fixed status bar duplicating background task indicator when PR status was shown
- Windows: Fixed bash command execution failing for users with `.bashrc` files
- Windows: Fixed console windows flashing when spawning child processes
- VSCode: Fixed OAuth token expiration causing 401 errors after extended sessions

## 2.1.25

- Fixed beta header validation error for gateway users on Bedrock and Vertex, ensuring `CLAUDE_CODE_DISABLE_EXPERIMENTAL_BETAS=1` avoids the error

## 2.1.23

- Added customizable spinner verbs setting (`spinnerVerbs`)
- Fixed mTLS and proxy connectivity for users behind corporate proxies or using client certificates
- Fixed per-user temp directory isolation to prevent permission conflicts on shared systems
- Fixed a race condition that could cause 400 errors when prompt caching scope was enabled
- Fixed pending async hooks not being cancelled when headless streaming sessions ended
- Fixed tab completion not updating the input field when accepting a suggestion
- Fixed ripgrep search timeouts silently returning empty results instead of reporting errors
- Improved terminal rendering performance with optimized screen data layout
- Changed Bash commands to show timeout duration alongside elapsed time
- Changed merged pull requests to show a purple status indicator in the prompt footer
- [IDE] Fixed model options displaying incorrect region strings for Bedrock users in headless mode

## 2.1.22

- Fixed structured outputs for non-interactive (-p) mode

## 2.1.21

- Added support for full-width (zenkaku) number input from Japanese IME in option selection prompts
- Fixed shell completion cache files being truncated on exit
- Fixed API errors when resuming sessions that were interrupted during tool execution
- Fixed auto-compact triggering too early on models with large output token limits
- Fixed task IDs potentially being reused after deletion
- Fixed file search not working in VS Code extension on Windows
- Improved read/search progress indicators to show "Reading…" while in progress and "Read" when complete
- Improved Claude to prefer file operation tools (Read, Edit, Write) over bash equivalents (cat, sed, awk)
- [VSCode] Added automatic Python virtual environment activation, ensuring `python` and `pip` commands use the correct interpreter (configurable via `claudeCode.usePythonEnvironment` setting)
- [VSCode] Fixed message action buttons having incorrect background colors

## 2.1.20

- Added arrow key history navigation in vim normal mode when cursor cannot move further
- Added external editor shortcut (Ctrl+G) to the help menu for better discoverability
- Added PR review status indicator to the prompt footer, showing the current branch's PR state (approved, changes requested, pending, or draft) as a colored dot with a clickable link
- Added support for loading `CLAUDE.md` files from additional directories specified via `--add-dir` flag (requires setting `CLAUDE_CODE_ADDITIONAL_DIRECTORIES_CLAUDE_MD=1`)
- Added ability to delete tasks via the `TaskUpdate` tool
- Fixed session compaction issues that could cause resume to load full history instead of the compact summary
- Fixed agents sometimes ignoring user messages sent while actively working on a task
- Fixed wide character (emoji, CJK) rendering artifacts where trailing columns were not cleared when replaced by narrower characters
- Fixed JSON parsing errors when MCP tool responses contain special Unicode characters
- Fixed up/down arrow keys in multi-line and wrapped text input to prioritize cursor movement over history navigation
- Fixed draft prompt being lost when pressing UP arrow to navigate command history
- Fixed ghost text flickering when typing slash commands mid-input
- Fixed marketplace source removal not properly deleting settings
- Fixed duplicate output in some commands like `/context`
- Fixed task list sometimes showing outside the main conversation view
- Fixed syntax highlighting for diffs occurring within multiline constructs like Python docstrings
- Fixed crashes when cancelling tool use
- Improved `/sandbox` command UI to show dependency status with installation instructions when dependencies are missing
- Improved thinking status text with a subtle shimmer animation
- Improved task list to dynamically adjust visible items based on terminal height
- Improved fork conversation hint to show how to resume the original session
- Changed collapsed read/search groups to show present tense ("Reading", "Searching for") while in progress, and past tense ("Read", "Searched for") when complete
- Changed `ToolSearch` results to appear as a brief notification instead of inline in the conversation
- Changed the `/commit-push-pr` skill to automatically post PR URLs to Slack channels when configured via MCP tools
- Changed the `/copy` command to be available to all users
- Changed background agents to prompt for tool permissions before launching
- Changed permission rules like `Bash(*)` to be accepted and treated as equivalent to `Bash`
- Changed config backups to be timestamped and rotated (keeping 5 most recent) to prevent data loss

## 2.1.19

- Added env var `CLAUDE_CODE_ENABLE_TASKS`, set to `false` to keep the old system temporarily
- Added shorthand `$0`, `$1`, etc. for accessing individual arguments in custom commands
- Fixed crashes on processors without AVX instruction support
- Fixed dangling Claude Code processes when terminal is closed by catching EIO errors from `process.exit()` and using SIGKILL as fallback
- Fixed `/rename` and `/tag` not updating the correct session when resuming from a different directory (e.g., git worktrees)
- Fixed resuming sessions by custom title not working when run from a different directory
- Fixed pasted text content being lost when using prompt stash (Ctrl+S) and restore
- Fixed agent list displaying "Sonnet (default)" instead of "Inherit (default)" for agents without an explicit model setting
- Fixed backgrounded hook commands not returning early, potentially causing the session to wait on a process that was intentionally backgrounded
- Fixed file write preview omitting empty lines
- Changed skills without additional permissions or hooks to be allowed without requiring approval
- Changed indexed argument syntax from `$ARGUMENTS.0` to `$ARGUMENTS[0]` (bracket syntax)
- [SDK] Added replay of `queued_command` attachment messages as `SDKUserMessageReplay` events when `replayUserMessages` is enabled
- [VSCode] Enabled session forking and rewind functionality for all users

## 2.1.18

- Added customizable keyboard shortcuts. Configure keybindings per context, create chord sequences, and personalize your workflow. Run `/keybindings` to get started. Learn more at https://code.claude.com/docs/en/keybindings

## 2.1.17

- Fixed crashes on processors without AVX instruction support

## 2.1.16

- Added new task management system, including new capabilities like dependency tracking
- [VSCode] Added native plugin management support
- [VSCode] Added ability for OAuth users to browse and resume remote Claude sessions from the Sessions dialog
- Fixed out-of-memory crashes when resuming sessions with heavy subagent usage
- Fixed an issue where the "context remaining" warning was not hidden after running `/compact`
- Fixed session titles on the resume screen not respecting the user's language setting
- [IDE] Fixed a race condition on Windows where the Claude Code sidebar view container would not appear on start

## 2.1.15

- Added deprecation notification for npm installations - run `claude install` or see https://code.claude.com/docs/en/setup for more options
- Improved UI rendering performance with React Compiler
- Fixed the "Context left until auto-compact" warning not disappearing after running `/compact`
- Fixed MCP stdio server timeout not killing child process, which could cause UI freezes

## 2.1.14

- Added history-based autocomplete in bash mode (`!`) - type a partial command and press Tab to complete from your bash command history
- Added search to installed plugins list - type to filter by name or description
- Added support for pinning plugins to specific git commit SHAs, allowing marketplace entries to install exact versions
- Fixed a regression where the context window blocking limit was calculated too aggressively, blocking users at ~65% context usage instead of the intended ~98%
- Fixed memory issues that could cause crashes when running parallel subagents
- Fixed memory leak in long-running sessions where stream resources were not cleaned up after shell commands completed
- Fixed `@` symbol incorrectly triggering file autocomplete suggestions in bash mode
- Fixed `@`-mention menu folder click behavior to navigate into directories instead of selecting them
- Fixed `/feedback` command generating invalid GitHub issue URLs when description is very long
- Fixed `/context` command to show the same token count and percentage as the status line in verbose mode
- Fixed an issue where `/config`, `/context`, `/model`, and `/todos` command overlays could close unexpectedly
- Fixed slash command autocomplete selecting wrong command when typing similar commands (e.g., `/context` vs `/compact`)
- Fixed inconsistent back navigation in plugin marketplace when only one marketplace is configured
- Fixed iTerm2 progress bar not clearing properly on exit, preventing lingering indicators and bell sounds
- Improved backspace to delete pasted text as a single token instead of one character at a time
- [VSCode] Added `/usage` command to display current plan usage

## 2.1.12

- Fixed message rendering bug

## 2.1.11

- Fixed excessive MCP connection requests for HTTP/SSE transports

## 2.1.10

- Added new `Setup` hook event that can be triggered via `--init`, `--init-only`, or `--maintenance` CLI flags for repository setup and maintenance operations
- Added keyboard shortcut 'c' to copy OAuth URL when browser doesn't open automatically during login
- Fixed a crash when running bash commands containing heredocs with JavaScript template literals like `${index + 1}`
- Improved startup to capture keystrokes typed before the REPL is fully ready
- Improved file suggestions to show as removable attachments instead of inserting text when accepted
- [VSCode] Added install count display to plugin listings
- [VSCode] Added trust warning when installing plugins

## 2.1.9

- Added `auto:N` syntax for configuring the MCP tool search auto-enable threshold, where N is the context window percentage (0-100)
- Added `plansDirectory` setting to customize where plan files are stored
- Added external editor support (Ctrl+G) in AskUserQuestion "Other" input field
- Added session URL attribution to commits and PRs created from web sessions
- Added support for `PreToolUse` hooks to return `additionalContext` to the model
- Added `${CLAUDE_SESSION_ID}` string substitution for skills to access the current session ID
- Fixed long sessions with parallel tool calls failing with an API error about orphan tool_result blocks
- Fixed MCP server reconnection hanging when cached connection promise never resolves
- Fixed Ctrl+Z suspend not working in terminals using Kitty keyboard protocol (Ghostty, iTerm2, kitty, WezTerm)

## 2.1.7

- Added `showTurnDuration` setting to hide turn duration messages (e.g., "Cooked for 1m 6s")
- Added ability to provide feedback when accepting permission prompts
- Added inline display of agent's final response in task notifications, making it easier to see results without reading the full transcript file
- Fixed security vulnerability where wildcard permission rules could match compound commands containing shell operators
- Fixed false "file modified" errors on Windows when cloud sync tools, antivirus scanners, or Git touch file timestamps without changing content
- Fixed orphaned tool_result errors when sibling tools fail during streaming execution
- Fixed context window blocking limit being calculated using the full context window instead of the effective context window (which reserves space for max output tokens)
- Fixed spinner briefly flashing when running local slash commands like `/model` or `/theme`
- Fixed terminal title animation jitter by using fixed-width braille characters
- Fixed plugins with git submodules not being fully initialized when installed
- Fixed bash commands failing on Windows when temp directory paths contained characters like `t` or `n` that were misinterpreted as escape sequences
- Improved typing responsiveness by reducing memory allocation overhead in terminal rendering
- Enabled MCP tool search auto mode by default for all users. When MCP tool descriptions exceed 10% of the context window, they are automatically deferred and discovered via the MCPSearch tool instead of being loaded upfront. This reduces context usage for users with many MCP tools configured. Users can disable this by adding `MCPSearch` to `disallowedTools` in their settings.
- Changed OAuth and API Console URLs from console.anthropic.com to platform.claude.com
- [VSCode] Fixed `claudeProcessWrapper` setting passing the wrapper path instead of the Claude binary path

## 2.1.6

- Added search functionality to `/config` command for quickly filtering settings
- Added Updates section to `/doctor` showing auto-update channel and available npm versions (stable/latest)
- Added date range filtering to `/stats` command - press `r` to cycle between Last 7 days, Last 30 days, and All time
- Added automatic discovery of skills from nested `.claude/skills` directories when working with files in subdirectories
- Added `context_window.used_percentage` and `context_window.remaining_percentage` fields to status line input for easier context window display
- Added an error display when the editor fails during Ctrl+G
- Fixed permission bypass via shell line continuation that could allow blocked commands to execute
- Fixed false "File has been unexpectedly modified" errors when file watchers touch files without changing content
- Fixed text styling (bold, colors) getting progressively misaligned in multi-line responses
- Fixed the feedback panel closing unexpectedly when typing 'n' in the description field
- Fixed rate limit warning appearing at low usage after weekly reset (now requires 70% usage)
- Fixed rate limit options menu incorrectly auto-opening when resuming a previous session
- Fixed numpad keys outputting escape sequences instead of characters in Kitty keyboard protocol terminals
- Fixed Option+Return not inserting newlines in Kitty keyboard protocol terminals
- Fixed corrupted config backup files accumulating in the home directory (now only one backup is created per config file)
- Fixed `mcp list` and `mcp get` commands leaving orphaned MCP server processes
- Fixed visual artifacts in ink2 mode when nodes become hidden via `display:none`
- Improved the external CLAUDE.md imports approval dialog to show which files are being imported and from where
- Improved the `/tasks` dialog to go directly to task details when there's only one background task running
- Improved @ autocomplete with icons for different suggestion types and single-line formatting
- Updated "Help improve Claude" setting fetch to refresh OAuth and retry when it fails due to a stale OAuth token
- Changed task notification display to cap at 3 lines with overflow summary when multiple background tasks complete simultaneously
- Changed terminal title to "Claude Code" on startup for better window identification
- Removed ability to @-mention MCP servers to enable/disable - use `/mcp enable <name>` instead
- [VSCode] Fixed usage indicator not updating after manual compact

## 2.1.5

- Added `CLAUDE_CODE_TMPDIR` environment variable to override the temp directory used for internal temp files, useful for environments with custom temp directory requirements

## 2.1.4

- Added `CLAUDE_CODE_DISABLE_BACKGROUND_TASKS` environment variable to disable all background task functionality including auto-backgrounding and the Ctrl+B shortcut
- Fixed "Help improve Claude" setting fetch to refresh OAuth and retry when it fails due to a stale OAuth token

## 2.1.3

- Merged slash commands and skills, simplifying the mental model with no change in behavior
- Added release channel (`stable` or `latest`) toggle to `/config`
- Added detection and warnings for unreachable permission rules, with warnings in `/doctor` and after saving rules that include the source of each rule and actionable fix guidance
- Fixed plan files persisting across `/clear` commands, now ensuring a fresh plan file is used after clearing a conversation
- Fixed false skill duplicate detection on filesystems with large inodes (e.g., ExFAT) by using 64-bit precision for inode values
- Fixed mismatch between background task count in status bar and items shown in tasks dialog
- Fixed sub-agents using the wrong model during conversation compaction
- Fixed web search in sub-agents using incorrect model
- Fixed trust dialog acceptance when running from the home directory not enabling trust-requiring features like hooks during the session
- Improved terminal rendering stability by preventing uncontrolled writes from corrupting cursor state
- Improved slash command suggestion readability by truncating long descriptions to 2 lines
- Changed tool hook execution timeout from 60 seconds to 10 minutes
- [VSCode] Added clickable destination selector for permission requests, allowing you to choose where settings are saved (this project, all projects, shared with team, or session only)

## 2.1.2

- Added source path metadata to images dragged onto the terminal, helping Claude understand where images originated
- Added clickable hyperlinks for file paths in tool output in terminals that support OSC 8 (like iTerm)
- Added support for Windows Package Manager (winget) installations with automatic detection and update instructions
- Added Shift+Tab keyboard shortcut in plan mode to quickly select "auto-accept edits" option
- Added `FORCE_AUTOUPDATE_PLUGINS` environment variable to allow plugin autoupdate even when the main auto-updater is disabled
- Added `agent_type` to SessionStart hook input, populated if `--agent` is specified
- Fixed a command injection vulnerability in bash command processing where malformed input could execute arbitrary commands
- Fixed a memory leak where tree-sitter parse trees were not being freed, causing WASM memory to grow unbounded over long sessions
- Fixed binary files (images, PDFs, etc.) being accidentally included in memory when using `@include` directives in CLAUDE.md files
- Fixed updates incorrectly claiming another installation is in progress
- Fixed crash when socket files exist in watched directories (defense-in-depth for EOPNOTSUPP errors)
- Fixed remote session URL and teleport being broken when using `/tasks` command
- Fixed MCP tool names being exposed in analytics events by sanitizing user-specific server configurations
- Improved Option-as-Meta hint on macOS to show terminal-specific instructions for native CSIu terminals like iTerm2, Kitty, and WezTerm
- Improved error message when pasting images over SSH to suggest using `scp` instead of the unhelpful clipboard shortcut hint
- Improved permission explainer to not flag routine dev workflows (git fetch/rebase, npm install, tests, PRs) as medium risk
- Changed large bash command outputs to be saved to disk instead of truncated, allowing Claude to read the full content
- Changed large tool outputs to be persisted to disk instead of truncated, providing full output access via file references
- Changed `/plugins` installed tab to unify plugins and MCPs with scope-based grouping
- Deprecated Windows managed settings path `C:\ProgramData\ClaudeCode\managed-settings.json` - administrators should migrate to `C:\Program Files\ClaudeCode\managed-settings.json`
- [SDK] Changed minimum zod peer dependency to ^4.0.0
- [VSCode] Fixed usage display not updating after manual compact

## 2.1.0

- Added automatic skill hot-reload - skills created or modified in `~/.claude/skills` or `.claude/skills` are now immediately available without restarting the session
- Added support for running skills and slash commands in a forked sub-agent context using `context: fork` in skill frontmatter
- Added support for `agent` field in skills to specify agent type for execution
- Added `language` setting to configure Claude's response language (e.g., language: "japanese")
- Changed Shift+Enter to work out of the box in iTerm2, WezTerm, Ghostty, and Kitty without modifying terminal configs
- Added `respectGitignore` support in `settings.json` for per-project control over @-mention file picker behavior
- Added `IS_DEMO` environment variable to hide email and organization from the UI, useful for streaming or recording sessions
- Fixed security issue where sensitive data (OAuth tokens, API keys, passwords) could be exposed in debug logs
- Fixed files and skills not being properly discovered when resuming sessions with `-c` or `--resume`
- Fixed pasted content being lost when replaying prompts from history using up arrow or Ctrl+R search
- Fixed Esc key with queued prompts to only move them to input without canceling the running task
- Reduced permission prompts for complex bash commands
- Fixed command search to prioritize exact and prefix matches on command names over fuzzy matches in descriptions
- Fixed PreToolUse hooks to allow `updatedInput` when returning `ask` permission decision, enabling hooks to act as middleware while still requesting user consent
- Fixed plugin path resolution for file-based marketplace sources
- Fixed LSP tool being incorrectly enabled when no LSP servers were configured
- Fixed background tasks failing with "git repository not found" error for repositories with dots in their names
- Fixed Claude in Chrome support for WSL environments
- Fixed Windows native installer silently failing when executable creation fails
- Improved CLI help output to display options and subcommands in alphabetical order for easier navigation
- Added wildcard pattern matching for Bash tool permissions using `*` at any position in rules (e.g., `Bash(npm *)`, `Bash(* install)`, `Bash(git * main)`)
- Added unified Ctrl+B backgrounding for both bash commands and agents - pressing Ctrl+B now backgrounds all running foreground tasks simultaneously
- Added support for MCP `list_changed` notifications, allowing MCP servers to dynamically update their available tools, prompts, and resources without requiring reconnection
- Added `/teleport` and `/remote-env` slash commands for claude.ai subscribers, allowing them to resume and configure remote sessions
- Added support for disabling specific agents using `Task(AgentName)` syntax in settings.json permissions or the `--disallowedTools` CLI flag
- Added hooks support to agent frontmatter, allowing agents to define PreToolUse, PostToolUse, and Stop hooks scoped to the agent's lifecycle
- Added hooks support for skill and slash command frontmatter
- Added new Vim motions: `;` and `,` to repeat f/F/t/T motions, `y` operator for yank with `yy`/`Y`, `p`/`P` for paste, text objects (`iw`, `aw`, `iW`, `aW`, `i"`, `a"`, `i'`, `a'`, `i(`, `a(`, `i[`, `a[`, `i{`, `a{`), `>>` and `<<` for indent/dedent, and `J` to join lines
- Added `/plan` command shortcut to enable plan mode directly from the prompt
- Added slash command autocomplete support when `/` appears anywhere in input, not just at the beginning
- Added `--tools` flag support in interactive mode to restrict which built-in tools Claude can use during interactive sessions
- Added `CLAUDE_CODE_FILE_READ_MAX_OUTPUT_TOKENS` environment variable to override the default file read token limit
- Added support for `once: true` config for hooks
- Added support for YAML-style lists in frontmatter `allowed-tools` field for cleaner skill declarations
- Added support for prompt and agent hook types from plugins (previously only command hooks were supported)
- Added Cmd+V support for image paste in iTerm2 (maps to Ctrl+V)
- Added left/right arrow key navigation for cycling through tabs in dialogs
- Added real-time thinking block display in Ctrl+O transcript mode
- Added filepath to full output in background bash task details dialog
- Added Skills as a separate category in the context visualization
- Fixed OAuth token refresh not triggering when server reports token expired but local expiration check disagrees
- Fixed session persistence getting stuck after transient server errors by recovering from 409 conflicts when the entry was actually stored
- Fixed session resume failures caused by orphaned tool results during concurrent tool execution
- Fixed a race condition where stale OAuth tokens could be read from the keychain cache during concurrent token refresh attempts
- Fixed AWS Bedrock subagents not inheriting EU/APAC cross-region inference model configuration, causing 403 errors when IAM permissions are scoped to specific regions
- Fixed API context overflow when background tasks produce large output by truncating to 30K chars with file path reference
- Fixed a hang when reading FIFO files by skipping symlink resolution for special file types
- Fixed terminal keyboard mode not being reset on exit in Ghostty, iTerm2, Kitty, and WezTerm
- Fixed Alt+B and Alt+F (word navigation) not working in iTerm2, Ghostty, Kitty, and WezTerm
- Fixed `${CLAUDE_PLUGIN_ROOT}` not being substituted in plugin `allowed-tools` frontmatter, which caused tools to incorrectly require approval
- Fixed files created by the Write tool using hardcoded 0o600 permissions instead of respecting the system umask
- Fixed commands with `$()` command substitution failing with parse errors
- Fixed multi-line bash commands with backslash continuations being incorrectly split and flagged for permissions
- Fixed bash command prefix extraction to correctly identify subcommands after global options (e.g., `git -C /path log` now correctly matches `Bash(git log:*)` rules)
- Fixed slash commands passed as CLI arguments (e.g., `claude /context`) not being executed properly
- Fixed pressing Enter after Tab-completing a slash command selecting a different command instead of submitting the completed one
- Fixed slash command argument hint flickering and inconsistent display when typing commands with arguments
- Fixed Claude sometimes redundantly invoking the Skill tool when running slash commands directly
- Fixed skill token estimates in `/context` to accurately reflect frontmatter-only loading
- Fixed subagents sometimes not inheriting the parent's model by default
- Fixed model picker showing incorrect selection for Bedrock/Vertex users using `--model haiku`
- Fixed duplicate Bash commands appearing in permission request option labels
- Fixed noisy output when background tasks complete - now shows clean completion message instead of raw output
- Fixed background task completion notifications to appear proactively with bullet point
- Fixed forked slash commands showing "AbortError" instead of "Interrupted" message when cancelled
- Fixed cursor disappearing after dismissing permission dialogs
- Fixed `/hooks` menu selecting wrong hook type when scrolling to a different option
- Fixed images in queued prompts showing as "[object Object]" when pressing Esc to cancel
- Fixed images being silently dropped when queueing messages while backgrounding a task
- Fixed large pasted images failing with "Image was too large" error
- Fixed extra blank lines in multiline prompts containing CJK characters (Japanese, Chinese, Korean)
- Fixed ultrathink keyword highlighting being applied to wrong characters when user prompt text wraps to multiple lines
- Fixed collapsed "Reading X files…" indicator incorrectly switching to past tense when thinking blocks appear mid-stream
- Fixed Bash read commands (like `ls` and `cat`) not being counted in collapsed read/search groups, causing groups to incorrectly show "Read 0 files"
- Fixed spinner token counter to properly accumulate tokens from subagents during execution
- Fixed memory leak in git diff parsing where sliced strings retained large parent strings
- Fixed race condition where LSP tool could return "no server available" during startup
- Fixed feedback submission hanging indefinitely when network requests timeout
- Fixed search mode in plugin discovery and log selector views exiting when pressing up arrow
- Fixed hook success message showing trailing colon when hook has no output
- Multiple optimizations to improve startup performance
- Improved terminal rendering performance when using native installer or Bun, especially for text with emoji, ANSI codes, and Unicode characters
- Improved performance when reading Jupyter notebooks with many cells
- Improved reliability for piped input like `cat refactor.md | claude`
- Improved reliability for AskQuestion tool
- Improved sed in-place edit commands to render as file edits with diff preview
- Improved Claude to automatically continue when response is cut off due to output token limit, instead of showing an error message
- Improved compaction reliability
- Improved subagents (Task tool) to continue working after permission denial, allowing them to try alternative approaches
- Improved skills to show progress while executing, displaying tool uses as they happen
- Improved skills from `/skills/` directories to be visible in the slash command menu by default (opt-out with `user-invocable: false` in frontmatter)
- Improved skill suggestions to prioritize recently and frequently used skills
- Improved spinner feedback when waiting for the first response token
- Improved token count display in spinner to include tokens from background agents
- Improved incremental output for async agents to give the main thread more control and visibility
- Improved permission prompt UX with Tab hint moved to footer, cleaner Yes/No input labels with contextual placeholders
- Improved the Claude in Chrome notification with shortened help text and persistent display until dismissed
- Improved macOS screenshot paste reliability with TIFF format support
- Improved `/stats` output
- Updated Atlassian MCP integration to use a more reliable default configuration (streamable HTTP)
- Changed "Interrupted" message color from red to grey for a less alarming appearance
- Removed permission prompt when entering plan mode - users can now enter plan mode without approval
- Removed underline styling from image reference links
- [SDK] Changed minimum zod peer dependency to ^4.0.0
- [VSCode] Added currently selected model name to the context menu
- [VSCode] Added descriptive labels on auto-accept permission button (e.g., "Yes, allow npm for this project" instead of "Yes, and don't ask again")
- [VSCode] Fixed paragraph breaks not rendering in markdown content
- [VSCode] Fixed scrolling in the extension inadvertently scrolling the parent iframe
- [Windows] Fixed issue with improper rendering

## 2.0.76

- Fixed issue with macOS code-sign warning when using Claude in Chrome integration

## 2.0.75

- Minor bugfixes

## 2.0.74

- Added LSP (Language Server Protocol) tool for code intelligence features like go-to-definition, find references, and hover documentation
- Added `/terminal-setup` support for Kitty, Alacritty, Zed, and Warp terminals
- Added ctrl+t shortcut in `/theme` to toggle syntax highlighting on/off
- Added syntax highlighting info to theme picker
- Added guidance for macOS users when Alt shortcuts fail due to terminal configuration
- Fixed skill `allowed-tools` not being applied to tools invoked by the skill
- Fixed Opus 4.5 tip incorrectly showing when user was already using Opus
- Fixed a potential crash when syntax highlighting isn't initialized correctly
- Fixed visual bug in `/plugins discover` where list selection indicator showed while search box was focused
- Fixed macOS keyboard shortcuts to display 'opt' instead of 'alt'
- Improved `/context` command visualization with grouped skills and agents by source, slash commands, and sorted token count
- [Windows] Fixed issue with improper rendering
- [VSCode] Added gift tag pictogram for year-end promotion message

## 2.0.73

- Added clickable `[Image #N]` links that open attached images in the default viewer
- Added alt-y yank-pop to cycle through kill ring history after ctrl-y yank
- Added search filtering to the plugin discover screen (type to filter by name, description, or marketplace)
- Added support for custom session IDs when forking sessions with `--session-id` combined with `--resume` or `--continue` and `--fork-session`
- Fixed slow input history cycling and race condition that could overwrite text after message submission
- Improved `/theme` command to open theme picker directly
- Improved theme picker UI
- Improved search UX across resume session, permissions, and plugins screens with a unified SearchBox component
- [VSCode] Added tab icon badges showing pending permissions (blue) and unread completions (orange)

## 2.0.72

- Added Claude in Chrome (Beta) feature that works with the Chrome extension (https://claude.ai/chrome) to let you control your browser directly from Claude Code
- Reduced terminal flickering
- Added scannable QR code to mobile app tip for quick app downloads
- Added loading indicator when resuming conversations for better feedback
- Fixed `/context` command not respecting custom system prompts in non-interactive mode
- Fixed order of consecutive Ctrl+K lines when pasting with Ctrl+Y
- Improved @ mention file suggestion speed (~3× faster in git repositories)
- Improved file suggestion performance in repos with `.ignore` or `.rgignore` files
- Improved settings validation errors to be more prominent
- Changed thinking toggle from Tab to Alt+T to avoid accidental triggers

## 2.0.71

- Added /config toggle to enable/disable prompt suggestions
- Added `/settings` as an alias for the `/config` command
- Fixed @ file reference suggestions incorrectly triggering when cursor is in the middle of a path
- Fixed MCP servers from `.mcp.json` not loading when using `--dangerously-skip-permissions`
- Fixed permission rules incorrectly rejecting valid bash commands containing shell glob patterns (e.g., `ls *.txt`, `for f in *.png`)
- Bedrock: Environment variable `ANTHROPIC_BEDROCK_BASE_URL` is now respected for token counting and inference profile listing
- New syntax highlighting engine for native build

## 2.0.70

- Added Enter key to accept and submit prompt suggestions immediately (tab still accepts for editing)
- Added wildcard syntax `mcp__server__*` for MCP tool permissions to allow or deny all tools from a server
- Added auto-update toggle for plugin marketplaces, allowing per-marketplace control over automatic updates
- Added `current_usage` field to status line input, enabling accurate context window percentage calculations
- Fixed input being cleared when processing queued commands while the user was typing
- Fixed prompt suggestions replacing typed input when pressing Tab
- Fixed diff view not updating when terminal is resized
- Improved memory usage by 3x for large conversations
- Improved resolution of stats screenshots copied to clipboard (Ctrl+S) for crisper images
- Removed # shortcut for quick memory entry (tell Claude to edit your CLAUDE.md instead)
- Fix thinking mode toggle in /config not persisting correctly
- Improve UI for file creation permission dialog

## 2.0.69

- Minor bugfixes

## 2.0.68

- Fixed IME (Input Method Editor) support for languages like Chinese, Japanese, and Korean by correctly positioning the composition window at the cursor
- Fixed a bug where disallowed MCP tools were visible to the model
- Fixed an issue where steering messages could be lost while a subagent is working
- Fixed Option+Arrow word navigation treating entire CJK (Chinese, Japanese, Korean) text sequences as a single word instead of navigating by word boundaries
- Improved plan mode exit UX: show simplified yes/no dialog when exiting with empty or missing plan instead of throwing an error
- Add support for enterprise managed settings. Contact your Anthropic account team to enable this feature.

## 2.0.67

- Thinking mode is now enabled by default for Opus 4.5
- Thinking mode configuration has moved to /config
- Added search functionality to `/permissions` command with `/` keyboard shortcut for filtering rules by tool name
- Show reason why autoupdater is disabled in `/doctor`
- Fixed false "Another process is currently updating Claude" error when running `claude update` while another instance is already on the latest version
- Fixed MCP servers from `.mcp.json` being stuck in pending state when running in non-interactive mode (`-p` flag or piped input)
- Fixed scroll position resetting after deleting a permission rule in `/permissions`
- Fixed word deletion (opt+delete) and word navigation (opt+arrow) not working correctly with non-Latin text such as Cyrillic, Greek, Arabic, Hebrew, Thai, and Chinese
- Fixed `claude install --force` not bypassing stale lock files
- Fixed consecutive @~/ file references in CLAUDE.md being incorrectly parsed due to markdown strikethrough interference
- Windows: Fixed plugin MCP servers failing due to colons in log directory paths

## 2.0.65

- Added ability to switch models while writing a prompt using alt+p (linux, windows), option+p (macos).
- Added context window information to status line input
- Added `fileSuggestion` setting for custom `@` file search commands
- Added `CLAUDE_CODE_SHELL` environment variable to override automatic shell detection (useful when login shell differs from actual working shell)
- Fixed prompt not being saved to history when aborting a query with Escape
- Fixed Read tool image handling to identify format from bytes instead of file extension

## 2.0.64

- Made auto-compacting instant
- Agents and bash commands can run asynchronously and send messages to wake up the main agent
- /stats now provides users with interesting CC stats, such as favorite model, usage graph, usage streak
- Added named session support: use `/rename` to name sessions, `/resume <name>` in REPL or `claude --resume <name>` from the terminal to resume them
- Added support for .claude/rules/`.  See https://code.claude.com/docs/en/memory for details.
- Added image dimension metadata when images are resized, enabling accurate coordinate mappings for large images
- Fixed auto-loading .env when using native installer
- Fixed `--system-prompt` being ignored when using `--continue` or `--resume` flags
- Improved `/resume` screen with grouped forked sessions and keyboard shortcuts for preview (P) and rename (R)
- VSCode: Added copy-to-clipboard button on code blocks and bash tool inputs
- VSCode: Fixed extension not working on Windows ARM64 by falling back to x64 binary via emulation
- Bedrock: Improve efficiency of token counting
- Bedrock: Add support for `aws login` AWS Management Console credentials
- Unshipped AgentOutputTool and BashOutputTool, in favor of a new unified TaskOutputTool

## 2.0.62

- Added "(Recommended)" indicator for multiple-choice questions, with the recommended option moved to the top of the list
- Added `attribution` setting to customize commit and PR bylines (deprecates `includeCoAuthoredBy`)
- Fixed duplicate slash commands appearing when ~/.claude is symlinked to a project directory
- Fixed slash command selection not working when multiple commands share the same name
- Fixed an issue where skill files inside symlinked skill directories could become circular symlinks
- Fixed running versions getting removed because lock file incorrectly going stale
- Fixed IDE diff tab not closing when rejecting file changes

## 2.0.61

- Reverted VSCode support for multiple terminal clients due to responsiveness issues.

## 2.0.60

- Added background agent support. Agents run in the background while you work
- Added --disable-slash-commands CLI flag to disable all slash commands
- Added model name to "Co-Authored-By" commit messages
- Enabled "/mcp enable [server-name]" or "/mcp disable [server-name]" to quickly toggle all servers
- Updated Fetch to skip summarization for pre-approved websites
- VSCode: Added support for multiple terminal clients connecting to the IDE server simultaneously

## 2.0.59

- Added --agent CLI flag to override the agent setting for the current session
- Added `agent` setting to configure main thread with a specific agent's system prompt, tool restrictions, and model
- VS Code: Fixed .claude.json config file being read from incorrect location

## 2.0.58

- Pro users now have access to Opus 4.5 as part of their subscription!
- Fixed timer duration showing "11m 60s" instead of "12m 0s"
- Windows: Managed settings now prefer `C:\Program Files\ClaudeCode` if it exists. Support for `C:\ProgramData\ClaudeCode` will be removed in a future version.

## 2.0.57

- Added feedback input when rejecting plans, allowing users to tell Claude what to change
- VSCode: Added streaming message support for real-time response display

## 2.0.56

- Added setting to enable/disable terminal progress bar (OSC 9;4)
- VSCode Extension: Added support for VS Code's secondary sidebar (VS Code 1.97+), allowing Claude Code to be displayed in the right sidebar while keeping the file explorer on the left. Requires setting sidebar as Preferred Location in the config.

## 2.0.55

- Fixed proxy DNS resolution being forced on by default. Now opt-in via `CLAUDE_CODE_PROXY_RESOLVES_HOSTS=true` environment variable
- Fixed keyboard navigation becoming unresponsive when holding down arrow keys in memory location selector
- Improved AskUserQuestion tool to auto-submit single-select questions on the last question, eliminating the extra review screen for simple question flows
- Improved fuzzy matching for `@` file suggestions with faster, more accurate results

## 2.0.54

- Hooks: Enable PermissionRequest hooks to process 'always allow' suggestions and apply permission updates
- Fix issue with excessive iTerm notifications

## 2.0.52

- Fixed duplicate message display when starting Claude with a command line argument
- Fixed `/usage` command progress bars to fill up as usage increases (instead of showing remaining percentage)
- Fixed image pasting not working on Linux systems running Wayland (now falls back to wl-paste when xclip is unavailable)
- Permit some uses of `$!` in bash commands

## 2.0.51

- Added Opus 4.5! https://www.anthropic.com/news/claude-opus-4-5
- Introducing Claude Code for Desktop: https://claude.com/download
- To give you room to try out our new model, we've updated usage limits for Claude Code users. See the Claude Opus 4.5 blog for full details
- Pro users can now purchase extra usage for access to Opus 4.5 in Claude Code
- Plan Mode now builds more precise plans and executes more thoroughly
- Usage limit notifications now easier to understand
- Switched `/usage` back to "% used"
- Fixed handling of thinking errors
- Fixed performance regression

## 2.0.50

- Fixed bug preventing calling MCP tools that have nested references in their input schemas
- Silenced a noisy but harmless error during upgrades
- Improved ultrathink text display
- Improved clarity of 5-hour session limit warning message

## 2.0.49

- Added readline-style ctrl-y for pasting deleted text
- Improved clarity of usage limit warning message
- Fixed handling of subagent permissions

## 2.0.47

- Improved error messages and validation for `claude --teleport`
- Improved error handling in `/usage`
- Fixed race condition with history entry not getting logged at exit
- Fixed Vertex AI configuration not being applied from `settings.json`

## 2.0.46

- Fixed image files being reported with incorrect media type when format cannot be detected from metadata

## 2.0.45

- Added support for Microsoft Foundry! See https://code.claude.com/docs/en/azure-ai-foundry
- Added `PermissionRequest` hook to automatically approve or deny tool permission requests with custom logic
- Send background tasks to Claude Code on the web by starting a message with `&`

## 2.0.43

- Added `permissionMode` field for custom agents
- Added `tool_use_id` field to `PreToolUseHookInput` and `PostToolUseHookInput` types
- Added skills frontmatter field to declare skills to auto-load for subagents
- Added the `SubagentStart` hook event
- Fixed nested `CLAUDE.md` files not loading when @-mentioning files
- Fixed duplicate rendering of some messages in the UI
- Fixed some visual flickers
- Fixed NotebookEdit tool inserting cells at incorrect positions when cell IDs matched the pattern `cell-N`

## 2.0.42

- Added `agent_id` and `agent_transcript_path` fields to `SubagentStop` hooks.

## 2.0.41

- Added `model` parameter to prompt-based stop hooks, allowing users to specify a custom model for hook evaluation
- Fixed slash commands from user settings being loaded twice, which could cause rendering issues
- Fixed incorrect labeling of user settings vs project settings in command descriptions
- Fixed crash when plugin command hooks timeout during execution
- Fixed: Bedrock users no longer see duplicate Opus entries in the /model picker when using `--model haiku`
- Fixed broken security documentation links in trust dialogs and onboarding
- Fixed issue where pressing ESC to close the diff modal would also interrupt the model
- ctrl-r history search landing on a slash command no longer cancels the search
- SDK: Support custom timeouts for hooks
- Allow more safe git commands to run without approval
- Plugins: Added support for sharing and installing output styles
- Teleporting a session from web will automatically set the upstream branch

## 2.0.37

- Fixed how idleness is computed for notifications
- Hooks: Added matcher values for Notification hook events
- Output Styles: Added `keep-coding-instructions` option to frontmatter

## 2.0.36

- Fixed: DISABLE_AUTOUPDATER environment variable now properly disables package manager update notifications
- Fixed queued messages being incorrectly executed as bash commands
- Fixed input being lost when typing while a queued message is processed

## 2.0.35

- Improve fuzzy search results when searching commands
- Improved VS Code extension to respect `chat.fontSize` and `chat.fontFamily` settings throughout the entire UI, and apply font changes immediately without requiring reload
- Added `CLAUDE_CODE_EXIT_AFTER_STOP_DELAY` environment variable to automatically exit SDK mode after a specified idle duration, useful for automated workflows and scripts
- Migrated `ignorePatterns` from project config to deny permissions in the localSettings.
- Fixed menu navigation getting stuck on items with empty string or other falsy values (e.g., in the `/hooks` menu)

## 2.0.34

- VSCode Extension: Added setting to configure the initial permission mode for new conversations
- Improved file path suggestion performance with native Rust-based fuzzy finder
- Fixed infinite token refresh loop that caused MCP servers with OAuth (e.g., Slack) to hang during connection
- Fixed memory crash when reading or writing large files (especially base64-encoded images)

## 2.0.33

- Native binary installs now launch quicker.
- Fixed `claude doctor` incorrectly detecting Homebrew vs npm-global installations by properly resolving symlinks
- Fixed `claude mcp serve` exposing tools with incompatible outputSchemas

## 2.0.32

- Un-deprecate output styles based on community feedback
- Added `companyAnnouncements` setting for displaying announcements on startup
- Fixed hook progress messages not updating correctly during PostToolUse hook execution

## 2.0.31

- Windows: native installation uses shift+tab as shortcut for mode switching, instead of alt+m
- Vertex: add support for Web Search on supported models
- VSCode: Adding the respectGitIgnore configuration to include .gitignored files in file searches (defaults to true)
- Fixed a bug with subagents and MCP servers related to "Tool names must be unique" error
- Fixed issue causing `/compact` to fail with `prompt_too_long` by making it respect existing compact boundaries
- Fixed plugin uninstall not removing plugins

## 2.0.30

- Added helpful hint to run `security unlock-keychain` when encountering API key errors on macOS with locked keychain
- Added `allowUnsandboxedCommands` sandbox setting to disable the dangerouslyDisableSandbox escape hatch at policy level
- Added `disallowedTools` field to custom agent definitions for explicit tool blocking
- Added prompt-based stop hooks
- VSCode: Added respectGitIgnore configuration to include .gitignored files in file searches (defaults to true)
- Enabled SSE MCP servers on native build
- Deprecated output styles. Review options in `/output-style` and use --system-prompt-file, --system-prompt, --append-system-prompt, CLAUDE.md, or plugins instead
- Removed support for custom ripgrep configuration, resolving an issue where Search returns no results and config discovery fails
- Fixed Explore agent creating unwanted .md investigation files during codebase exploration
- Fixed a bug where `/context` would sometimes fail with "max_tokens must be greater than thinking.budget_tokens" error message
- Fixed `--mcp-config` flag to correctly override file-based MCP configurations
- Fixed bug that saved session permissions to local settings
- Fixed MCP tools not being available to sub-agents
- Fixed hooks and plugins not executing when using --dangerously-skip-permissions flag
- Fixed delay when navigating through typeahead suggestions with arrow keys
- VSCode: Restored selection indicator in input footer showing current file or code selection status

## 2.0.28

- Plan mode: introduced new Plan subagent
- Subagents: claude can now choose to resume subagents
- Subagents: claude can dynamically choose the model used by its subagents
- SDK: added --max-budget-usd flag
- Discovery of custom slash commands, subagents, and output styles no longer respects .gitignore
- Stop `/terminal-setup` from adding backslash to `Shift + Enter` in VS Code
- Add branch and tag support for git-based plugins and marketplaces using fragment syntax (e.g., `owner/repo#branch`)
- Fixed a bug where macOS permission prompts would show up upon initial launch when launching from home directory
- Various other bug fixes

## 2.0.27

- New UI for permission prompts
- Added current branch filtering and search to session resume screen for easier navigation
- Fixed directory @-mention causing "No assistant message found" error
- VSCode Extension: Add config setting to include .gitignored files in file searches
- VSCode Extension: Bug fixes for unrelated 'Warmup' conversations, and configuration/settings occasionally being reset to defaults

## 2.0.25

- Removed legacy SDK entrypoint. Please migrate to @anthropic-ai/claude-agent-sdk for future SDK updates: https://platform.claude.com/docs/en/agent-sdk/migration-guide

## 2.0.24

- Fixed a bug where project-level skills were not loading when --setting-sources 'project' was specified
- Claude Code Web: Support for Web -> CLI teleport
- Sandbox: Releasing a sandbox mode for the BashTool on Linux & Mac
- Bedrock: Display awsAuthRefresh output when auth is required

## 2.0.22

- Fixed content layout shift when scrolling through slash commands
- IDE: Add toggle to enable/disable thinking.
- Fix bug causing duplicate permission prompts with parallel tool calls
- Add support for enterprise managed MCP allowlist and denylist

## 2.0.21

- Support MCP `structuredContent` field in tool responses
- Added an interactive question tool
- Claude will now ask you questions more often in plan mode
- Added Haiku 4.5 as a model option for Pro users
- Fixed an issue where queued commands don't have access to previous messages' output

## 2.0.20

- Added support for Claude Skills

## 2.0.19

- Auto-background long-running bash commands instead of killing them. Customize with BASH_DEFAULT_TIMEOUT_MS
- Fixed a bug where Haiku was unnecessarily called in print mode

## 2.0.17

- Added Haiku 4.5 to model selector!
- Haiku 4.5 automatically uses Sonnet in plan mode, and Haiku for execution (i.e. SonnetPlan by default)
- 3P (Bedrock and Vertex) are not automatically upgraded yet. Manual upgrading can be done through setting `ANTHROPIC_DEFAULT_HAIKU_MODEL`
- Introducing the Explore subagent. Powered by Haiku it'll search through your codebase efficiently to save context!
- OTEL: support HTTP_PROXY and HTTPS_PROXY
- `CLAUDE_CODE_DISABLE_NONESSENTIAL_TRAFFIC` now disables release notes fetching

## 2.0.15

- Fixed bug with resuming where previously created files needed to be read again before writing
- Fixed bug with `-p` mode where @-mentioned files needed to be read again before writing

## 2.0.14

- Fix @-mentioning MCP servers to toggle them on/off
- Improve permission checks for bash with inline env vars
- Fix ultrathink + thinking toggle
- Reduce unnecessary logins
- Document --system-prompt
- Several improvements to rendering
- Plugins UI polish

## 2.0.13

- Fixed `/plugin` not working on native build

## 2.0.12

- **Plugin System Released**: Extend Claude Code with custom commands, agents, hooks, and MCP servers from marketplaces
- `/plugin install`, `/plugin enable/disable`, `/plugin marketplace` commands for plugin management
- Repository-level plugin configuration via `extraKnownMarketplaces` for team collaboration
- `/plugin validate` command for validating plugin structure and configuration
- Plugin announcement blog post at https://www.anthropic.com/news/claude-code-plugins
- Plugin documentation available at https://code.claude.com/docs/en/plugins
- Comprehensive error messages and diagnostics via `/doctor` command
- Avoid flickering in `/model` selector
- Improvements to `/help`
- Avoid mentioning hooks in `/resume` summaries
- Changes to the "verbose" setting in `/config` now persist across sessions

## 2.0.11

- Reduced system prompt size by 1.4k tokens
- IDE: Fixed keyboard shortcuts and focus issues for smoother interaction
- Fixed Opus fallback rate limit errors appearing incorrectly
- Fixed /add-dir command selecting wrong default tab

## 2.0.10

- Rewrote terminal renderer for buttery smooth UI
- Enable/disable MCP servers by @mentioning, or in /mcp
- Added tab completion for shell commands in bash mode
- PreToolUse hooks can now modify tool inputs
- Press Ctrl-G to edit your prompt in your system's configured text editor
- Fixes for bash permission checks with environment variables in the command

## 2.0.9

- Fix regression where bash backgrounding stopped working

## 2.0.8

- Update Bedrock default Sonnet model to `global.anthropic.claude-sonnet-4-5-20250929-v1:0`
- IDE: Add drag-and-drop support for files and folders in chat
- /context: Fix counting for thinking blocks
- Improve message rendering for users with light themes on dark terminals
- Remove deprecated .claude.json allowedTools, ignorePatterns, env, and todoFeatureEnabled config options (instead, configure these in your settings.json)

## 2.0.5

- IDE: Fix IME unintended message submission with Enter and Tab
- IDE: Add "Open in Terminal" link in login screen
- Fix unhandled OAuth expiration 401 API errors
- SDK: Added SDKUserMessageReplay.isReplay to prevent duplicate messages

## 2.0.1

- Skip Sonnet 4.5 default model setting change for Bedrock and Vertex
- Various bug fixes and presentation improvements

## 2.0.0

- New native VS Code extension
- Fresh coat of paint throughout the whole app
- /rewind a conversation to undo code changes
- /usage command to see plan limits
- Tab to toggle thinking (sticky across sessions)
- Ctrl-R to search history
- Unshipped claude config command
- Hooks: Reduced PostToolUse 'tool_use' ids were found without 'tool_result' blocks errors
- SDK: The Claude Code SDK is now the Claude Agent SDK
- Add subagents dynamically with `--agents` flag

## 1.0.126

- Enable /context command for Bedrock and Vertex
- Add mTLS support for HTTP-based OpenTelemetry exporters

## 1.0.124

- Set `CLAUDE_BASH_NO_LOGIN` environment variable to 1 or true to to skip login shell for BashTool
- Fix Bedrock and Vertex environment variables evaluating all strings as truthy
- No longer inform Claude of the list of allowed tools when permission is denied
- Fixed security vulnerability in Bash tool permission checks
- Improved VSCode extension performance for large files

## 1.0.123

- Bash permission rules now support output redirections when matching (e.g., `Bash(python:*)` matches `python script.py > output.txt`)
- Fixed thinking mode triggering on negation phrases like "don't think"
- Fixed rendering performance degradation during token streaming
- Added SlashCommand tool, which enables Claude to invoke your slash commands. https://code.claude.com/docs/en/slash-commands#SlashCommand-tool
- Enhanced BashTool environment snapshot logging
- Fixed a bug where resuming a conversation in headless mode would sometimes enable thinking unnecessarily
- Migrated --debug logging to a file, to enable easy tailing & filtering

## 1.0.120

- Fix input lag during typing, especially noticeable with large prompts
- Improved VSCode extension command registry and sessions dialog user experience
- Enhanced sessions dialog responsiveness and visual feedback
- Fixed IDE compatibility issue by removing worktree support check
- Fixed security vulnerability where Bash tool permission checks could be bypassed using prefix matching

## 1.0.119

- Fix Windows issue where process visually freezes on entering interactive mode
- Support dynamic headers for MCP servers via headersHelper configuration
- Fix thinking mode not working in headless sessions
- Fix slash commands now properly update allowed tools instead of replacing them

## 1.0.117

- Add Ctrl-R history search to recall previous commands like bash/zsh
- Fix input lag while typing, especially on Windows
- Add sed command to auto-allowed commands in acceptEdits mode
- Fix Windows PATH comparison to be case-insensitive for drive letters
- Add permissions management hint to /add-dir output

## 1.0.115

- Improve thinking mode display with enhanced visual effects
- Type /t to temporarily disable thinking mode in your prompt
- Improve path validation for glob and grep tools
- Show condensed output for post-tool hooks to reduce visual clutter
- Fix visual feedback when loading state completes
- Improve UI consistency for permission request dialogs

## 1.0.113

- Deprecated piped input in interactive mode
- Move Ctrl+R keybinding for toggling transcript to Ctrl+O

## 1.0.112

- Transcript mode (Ctrl+R): Added the model used to generate each assistant message
- Addressed issue where some Claude Max users were incorrectly recognized as Claude Pro users
- Hooks: Added systemMessage support for SessionEnd hooks
- Added `spinnerTipsEnabled` setting to disable spinner tips
- IDE: Various improvements and bug fixes

## 1.0.111

- /model now validates provided model names
- Fixed Bash tool crashes caused by malformed shell syntax parsing

## 1.0.110

- /terminal-setup command now supports WezTerm
- MCP: OAuth tokens now proactively refresh before expiration
- Fixed reliability issues with background Bash processes

## 1.0.109

- SDK: Added partial message streaming support via `--include-partial-messages` CLI flag

## 1.0.106

- Windows: Fixed path permission matching to consistently use POSIX format (e.g., `Read(//c/Users/...)`)

## 1.0.97

- Settings: /doctor now validates permission rule syntax and suggests corrections

## 1.0.94

- Vertex: add support for global endpoints for supported models
- /memory command now allows direct editing of all imported memory files
- SDK: Add custom tools as callbacks
- Added /todos command to list current todo items

## 1.0.93

- Windows: Add alt + v shortcut for pasting images from clipboard
- Support NO_PROXY environment variable to bypass proxy for specified hostnames and IPs

## 1.0.90

- Settings file changes take effect immediately - no restart required

## 1.0.88

- Fixed issue causing "OAuth authentication is currently not supported"
- Status line input now includes `exceeds_200k_tokens`
- Fixed incorrect usage tracking in /cost.
- Introduced `ANTHROPIC_DEFAULT_SONNET_MODEL` and `ANTHROPIC_DEFAULT_OPUS_MODEL` for controlling model aliases opusplan, opus, and sonnet.
- Bedrock: Updated default Sonnet model to Sonnet 4

## 1.0.86

- Added /context to help users self-serve debug context issues
- SDK: Added UUID support for all SDK messages
- SDK: Added `--replay-user-messages` to replay user messages back to stdout

## 1.0.85

- Status line input now includes session cost info
- Hooks: Introduced SessionEnd hook

## 1.0.84

- Fix tool_use/tool_result id mismatch error when network is unstable
- Fix Claude sometimes ignoring real-time steering when wrapping up a task
- @-mention: Add ~/.claude/\* files to suggestions for easier agent, output style, and slash command editing
- Use built-in ripgrep by default; to opt out of this behavior, set USE_BUILTIN_RIPGREP=0

## 1.0.83

- @-mention: Support files with spaces in path
- New shimmering spinner

## 1.0.82

- SDK: Add request cancellation support
- SDK: New additionalDirectories option to search custom paths, improved slash command processing
- Settings: Validation prevents invalid fields in .claude/settings.json files
- MCP: Improve tool name consistency
- Bash: Fix crash when Claude tries to automatically read large files

## 1.0.81

- Released output styles, including new built-in educational output styles "Explanatory" and "Learning". Docs: https://code.claude.com/docs/en/output-styles
- Agents: Fix custom agent loading when agent files are unparsable

## 1.0.80

- UI improvements: Fix text contrast for custom subagent colors and spinner rendering issues

## 1.0.77

- Bash tool: Fix heredoc and multiline string escaping, improve stderr redirection handling
- SDK: Add session support and permission denial tracking
- Fix token limit errors in conversation summarization
- Opus Plan Mode: New setting in `/model` to run Opus only in plan mode, Sonnet otherwise

## 1.0.73

- MCP: Support multiple config files with `--mcp-config file1.json file2.json`
- MCP: Press Esc to cancel OAuth authentication flows
- Bash: Improved command validation and reduced false security warnings
- UI: Enhanced spinner animations and status line visual hierarchy
- Linux: Added support for Alpine and musl-based distributions (requires separate ripgrep installation)

## 1.0.72

- Ask permissions: have Claude Code always ask for confirmation to use specific tools with /permissions

## 1.0.71

- Background commands: (Ctrl-b) to run any Bash command in the background so Claude can keep working (great for dev servers, tailing logs, etc.)
- Customizable status line: add your terminal prompt to Claude Code with /statusline

## 1.0.70

- Performance: Optimized message rendering for better performance with large contexts
- Windows: Fixed native file search, ripgrep, and subagent functionality
- Added support for @-mentions in slash command arguments

## 1.0.69

- Upgraded Opus to version 4.1

## 1.0.68

- Fix incorrect model names being used for certain commands like `/pr-comments`
- Windows: improve permissions checks for allow / deny tools and project trust. This may create a new project entry in `.claude.json` - manually merge the history field if desired.
- Windows: improve sub-process spawning to eliminate "No such file or directory" when running commands like pnpm
- Enhanced /doctor command with CLAUDE.md and MCP tool context for self-serve debugging
- SDK: Added canUseTool callback support for tool confirmation
- Added `disableAllHooks` setting
- Improved file suggestions performance in large repos

## 1.0.65

- IDE: Fixed connection stability issues and error handling for diagnostics
- Windows: Fixed shell environment setup for users without .bashrc files

## 1.0.64

- Agents: Added model customization support - you can now specify which model an agent should use
- Agents: Fixed unintended access to the recursive agent tool
- Hooks: Added systemMessage field to hook JSON output for displaying warnings and context
- SDK: Fixed user input tracking across multi-turn conversations
- Added hidden files to file search and @-mention suggestions

## 1.0.63

- Windows: Fixed file search, @agent mentions, and custom slash commands functionality

## 1.0.62

- Added @-mention support with typeahead for custom agents. @<your-custom-agent> to invoke it
- Hooks: Added SessionStart hook for new session initialization
- /add-dir command now supports typeahead for directory paths
- Improved network connectivity check reliability

## 1.0.61

- Transcript mode (Ctrl+R): Changed Esc to exit transcript mode rather than interrupt
- Settings: Added `--settings` flag to load settings from a JSON file
- Settings: Fixed resolution of settings files paths that are symlinks
- OTEL: Fixed reporting of wrong organization after authentication changes
- Slash commands: Fixed permissions checking for allowed-tools with Bash
- IDE: Added support for pasting images in VSCode MacOS using ⌘+V
- IDE: Added `CLAUDE_CODE_AUTO_CONNECT_IDE=false` for disabling IDE auto-connection
- Added `CLAUDE_CODE_SHELL_PREFIX` for wrapping Claude and user-provided shell commands run by Claude Code

## 1.0.60

- You can now create custom subagents for specialized tasks! Run /agents to get started

## 1.0.59

- SDK: Added tool confirmation support with canUseTool callback
- SDK: Allow specifying env for spawned process
- Hooks: Exposed PermissionDecision to hooks (including "ask")
- Hooks: UserPromptSubmit now supports additionalContext in advanced JSON output
- Fixed issue where some Max users that specified Opus would still see fallback to Sonnet

## 1.0.58

- Added support for reading PDFs
- MCP: Improved server health status display in 'claude mcp list'
- Hooks: Added CLAUDE_PROJECT_DIR env var for hook commands

## 1.0.57

- Added support for specifying a model in slash commands
- Improved permission messages to help Claude understand allowed tools
- Fix: Remove trailing newlines from bash output in terminal wrapping

## 1.0.56

- Windows: Enabled shift+tab for mode switching on versions of Node.js that support terminal VT mode
- Fixes for WSL IDE detection
- Fix an issue causing awsRefreshHelper changes to .aws directory not to be picked up

## 1.0.55

- Clarified knowledge cutoff for Opus 4 and Sonnet 4 models
- Windows: fixed Ctrl+Z crash
- SDK: Added ability to capture error logging
- Add --system-prompt-file option to override system prompt in print mode

## 1.0.54

- Hooks: Added UserPromptSubmit hook and the current working directory to hook inputs
- Custom slash commands: Added argument-hint to frontmatter
- Windows: OAuth uses port 45454 and properly constructs browser URL
- Windows: mode switching now uses alt + m, and plan mode renders properly
- Shell: Switch to in-memory shell snapshot to fix file-related errors

## 1.0.53

- Updated @-mention file truncation from 100 lines to 2000 lines
- Add helper script settings for AWS token refresh: awsAuthRefresh (for foreground operations like aws sso login) and awsCredentialExport (for background operation with STS-like response).

## 1.0.52

- Added support for MCP server instructions

## 1.0.51

- Added support for native Windows (requires Git for Windows)
- Added support for Bedrock API keys through environment variable AWS_BEARER_TOKEN_BEDROCK
- Settings: /doctor can now help you identify and fix invalid setting files
- `--append-system-prompt` can now be used in interactive mode, not just --print/-p.
- Increased auto-compact warning threshold from 60% to 80%
- Fixed an issue with handling user directories with spaces for shell snapshots
- OTEL resource now includes os.type, os.version, host.arch, and wsl.version (if running on Windows Subsystem for Linux)
- Custom slash commands: Fixed user-level commands in subdirectories
- Plan mode: Fixed issue where rejected plan from sub-task would get discarded

## 1.0.48

- Fixed a bug in v1.0.45 where the app would sometimes freeze on launch
- Added progress messages to Bash tool based on the last 5 lines of command output
- Added expanding variables support for MCP server configuration
- Moved shell snapshots from /tmp to ~/.claude for more reliable Bash tool calls
- Improved IDE extension path handling when Claude Code runs in WSL
- Hooks: Added a PreCompact hook
- Vim mode: Added c, f/F, t/T

## 1.0.45

- Redesigned Search (Grep) tool with new tool input parameters and features
- Disabled IDE diffs for notebook files, fixing "Timeout waiting after 1000ms" error
- Fixed config file corruption issue by enforcing atomic writes
- Updated prompt input undo to Ctrl+\_ to avoid breaking existing Ctrl+U behavior, matching zsh's undo shortcut
- Stop Hooks: Fixed transcript path after /clear and fixed triggering when loop ends with tool call
- Custom slash commands: Restored namespacing in command names based on subdirectories. For example, .claude/commands/frontend/component.md is now /frontend:component, not /component.

## 1.0.44

- New /export command lets you quickly export a conversation for sharing
- MCP: resource_link tool results are now supported
- MCP: tool annotations and tool titles now display in /mcp view
- Changed Ctrl+Z to suspend Claude Code. Resume by running `fg`. Prompt input undo is now Ctrl+U.

## 1.0.43

- Fixed a bug where the theme selector was saving excessively
- Hooks: Added EPIPE system error handling

## 1.0.42

- Added tilde (`~`) expansion support to `/add-dir` command

## 1.0.41

- Hooks: Split Stop hook triggering into Stop and SubagentStop
- Hooks: Enabled optional timeout configuration for each command
- Hooks: Added "hook_event_name" to hook input
- Fixed a bug where MCP tools would display twice in tool list
- New tool parameters JSON for Bash tool in `tool_decision` event

## 1.0.40

- Fixed a bug causing API connection errors with UNABLE_TO_GET_ISSUER_CERT_LOCALLY if `NODE_EXTRA_CA_CERTS` was set

## 1.0.39

- New Active Time metric in OpenTelemetry logging

## 1.0.38

- Released hooks. Special thanks to community input in https://github.com/anthropics/claude-code/issues/712. Docs: https://code.claude.com/docs/en/hooks

## 1.0.37

- Remove ability to set `Proxy-Authorization` header via ANTHROPIC_AUTH_TOKEN or apiKeyHelper

## 1.0.36

- Web search now takes today's date into context
- Fixed a bug where stdio MCP servers were not terminating properly on exit

## 1.0.35

- Added support for MCP OAuth Authorization Server discovery

## 1.0.34

- Fixed a memory leak causing a MaxListenersExceededWarning message to appear

## 1.0.33

- Improved logging functionality with session ID support
- Added prompt input undo functionality (Ctrl+Z and vim 'u' command)
- Improvements to plan mode

## 1.0.32

- Updated loopback config for litellm
- Added forceLoginMethod setting to bypass login selection screen

## 1.0.31

- Fixed a bug where ~/.claude.json would get reset when file contained invalid JSON

## 1.0.30

- Custom slash commands: Run bash output, @-mention files, enable thinking with thinking keywords
- Improved file path autocomplete with filename matching
- Added timestamps in Ctrl-r mode and fixed Ctrl-c handling
- Enhanced jq regex support for complex filters with pipes and select

## 1.0.29

- Improved CJK character support in cursor navigation and rendering

## 1.0.28

- Slash commands: Fix selector display during history navigation
- Resizes images before upload to prevent API size limit errors
- Added XDG_CONFIG_HOME support to configuration directory
- Performance optimizations for memory usage
- New attributes (terminal.type, language) in OpenTelemetry logging

## 1.0.27

- Streamable HTTP MCP servers are now supported
- Remote MCP servers (SSE and HTTP) now support OAuth
- MCP resources can now be @-mentioned
- /resume slash command to switch conversations within Claude Code

## 1.0.25

- Slash commands: moved "project" and "user" prefixes to descriptions
- Slash commands: improved reliability for command discovery
- Improved support for Ghostty
- Improved web search reliability

## 1.0.24

- Improved /mcp output
- Fixed a bug where settings arrays got overwritten instead of merged

## 1.0.23

- Released TypeScript SDK: import @anthropic-ai/claude-code to get started
- Released Python SDK: pip install claude-code-sdk to get started

## 1.0.22

- SDK: Renamed `total_cost` to `total_cost_usd`

## 1.0.21

- Improved editing of files with tab-based indentation
- Fix for tool_use without matching tool_result errors
- Fixed a bug where stdio MCP server processes would linger after quitting Claude Code

## 1.0.18

- Added --add-dir CLI argument for specifying additional working directories
- Added streaming input support without require -p flag
- Improved startup performance and session storage performance
- Added CLAUDE_BASH_MAINTAIN_PROJECT_WORKING_DIR environment variable to freeze working directory for bash commands
- Added detailed MCP server tools display (/mcp)
- MCP authentication and permission improvements
- Added auto-reconnection for MCP SSE connections on disconnect
- Fixed issue where pasted content was lost when dialogs appeared

## 1.0.17

- We now emit messages from sub-tasks in -p mode (look for the parent_tool_use_id property)
- Fixed crashes when the VS Code diff tool is invoked multiple times quickly
- MCP server list UI improvements
- Update Claude Code process title to display "claude" instead of "node"

## 1.0.11

- Claude Code can now also be used with a Claude Pro subscription
- Added /upgrade for smoother switching to Claude Max plans
- Improved UI for authentication from API keys and Bedrock/Vertex/external auth tokens
- Improved shell configuration error handling
- Improved todo list handling during compaction

## 1.0.10

- Added markdown table support
- Improved streaming performance

## 1.0.8

- Fixed Vertex AI region fallback when using CLOUD_ML_REGION
- Increased default otel interval from 1s -> 5s
- Fixed edge cases where MCP_TIMEOUT and MCP_TOOL_TIMEOUT weren't being respected
- Fixed a regression where search tools unnecessarily asked for permissions
- Added support for triggering thinking non-English languages
- Improved compacting UI

## 1.0.7

- Renamed /allowed-tools -> /permissions
- Migrated allowedTools and ignorePatterns from .claude.json -> settings.json
- Deprecated claude config commands in favor of editing settings.json
- Fixed a bug where --dangerously-skip-permissions sometimes didn't work in --print mode
- Improved error handling for /install-github-app
- Bugfixes, UI polish, and tool reliability improvements

## 1.0.6

- Improved edit reliability for tab-indented files
- Respect CLAUDE_CONFIG_DIR everywhere
- Reduced unnecessary tool permission prompts
- Added support for symlinks in @file typeahead
- Bugfixes, UI polish, and tool reliability improvements

## 1.0.4

- Fixed a bug where MCP tool errors weren't being parsed correctly

## 1.0.1

- Added `DISABLE_INTERLEAVED_THINKING` to give users the option to opt out of interleaved thinking.
- Improved model references to show provider-specific names (Sonnet 3.7 for Bedrock, Sonnet 4 for Console)
- Updated documentation links and OAuth process descriptions

## 1.0.0

- Claude Code is now generally available
- Introducing Sonnet 4 and Opus 4 models

## 0.2.125

- Breaking change: Bedrock ARN passed to `ANTHROPIC_MODEL` or `ANTHROPIC_SMALL_FAST_MODEL` should no longer contain an escaped slash (specify `/` instead of `%2F`)
- Removed `DEBUG=true` in favor of `ANTHROPIC_LOG=debug`, to log all requests

## 0.2.117

- Breaking change: --print JSON output now returns nested message objects, for forwards-compatibility as we introduce new metadata fields
- Introduced settings.cleanupPeriodDays
- Introduced CLAUDE_CODE_API_KEY_HELPER_TTL_MS env var
- Introduced --debug mode

## 0.2.108

- You can now send messages to Claude while it works to steer Claude in real-time
- Introduced BASH_DEFAULT_TIMEOUT_MS and BASH_MAX_TIMEOUT_MS env vars
- Fixed a bug where thinking was not working in -p mode
- Fixed a regression in /cost reporting
- Deprecated MCP wizard interface in favor of other MCP commands
- Lots of other bugfixes and improvements

## 0.2.107

- CLAUDE.md files can now import other files. Add @path/to/file.md to ./CLAUDE.md to load additional files on launch

## 0.2.106

- MCP SSE server configs can now specify custom headers
- Fixed a bug where MCP permission prompt didn't always show correctly

## 0.2.105

- Claude can now search the web
- Moved system & account status to /status
- Added word movement keybindings for Vim
- Improved latency for startup, todo tool, and file edits

## 0.2.102

- Improved thinking triggering reliability
- Improved @mention reliability for images and folders
- You can now paste multiple large chunks into one prompt

## 0.2.100

- Fixed a crash caused by a stack overflow error
- Made db storage optional; missing db support disables --continue and --resume

## 0.2.98

- Fixed an issue where auto-compact was running twice

## 0.2.96

- Claude Code can now also be used with a Claude Max subscription (https://claude.ai/upgrade)

## 0.2.93

- Resume conversations from where you left off from with "claude --continue" and "claude --resume"
- Claude now has access to a Todo list that helps it stay on track and be more organized

## 0.2.82

- Added support for --disallowedTools
- Renamed tools for consistency: LSTool -> LS, View -> Read, etc.

## 0.2.75

- Hit Enter to queue up additional messages while Claude is working
- Drag in or copy/paste image files directly into the prompt
- @-mention files to directly add them to context
- Run one-off MCP servers with `claude --mcp-config <path-to-file>`
- Improved performance for filename auto-complete

## 0.2.74

- Added support for refreshing dynamically generated API keys (via apiKeyHelper), with a 5 minute TTL
- Task tool can now perform writes and run bash commands

## 0.2.72

- Updated spinner to indicate tokens loaded and tool usage

## 0.2.70

- Network commands like curl are now available for Claude to use
- Claude can now run multiple web queries in parallel
- Pressing ESC once immediately interrupts Claude in Auto-accept mode

## 0.2.69

- Fixed UI glitches with improved Select component behavior
- Enhanced terminal output display with better text truncation logic

## 0.2.67

- Shared project permission rules can be saved in .claude/settings.json

## 0.2.66

- Print mode (-p) now supports streaming output via --output-format=stream-json
- Fixed issue where pasting could trigger memory or bash mode unexpectedly

## 0.2.63

- Fixed an issue where MCP tools were loaded twice, which caused tool call errors

## 0.2.61

- Navigate menus with vim-style keys (j/k) or bash/emacs shortcuts (Ctrl+n/p) for faster interaction
- Enhanced image detection for more reliable clipboard paste functionality
- Fixed an issue where ESC key could crash the conversation history selector

## 0.2.59

- Copy+paste images directly into your prompt
- Improved progress indicators for bash and fetch tools
- Bugfixes for non-interactive mode (-p)

## 0.2.54

- Quickly add to Memory by starting your message with '#'
- Press ctrl+r to see full output for long tool results
- Added support for MCP SSE transport

## 0.2.53

- New web fetch tool lets Claude view URLs that you paste in
- Fixed a bug with JPEG detection

## 0.2.50

- New MCP "project" scope now allows you to add MCP servers to .mcp.json files and commit them to your repository

## 0.2.49

- Previous MCP server scopes have been renamed: previous "project" scope is now "local" and "global" scope is now "user"

## 0.2.47

- Press Tab to auto-complete file and folder names
- Press Shift + Tab to toggle auto-accept for file edits
- Automatic conversation compaction for infinite conversation length (toggle with /config)

## 0.2.44

- Ask Claude to make a plan with thinking mode: just say 'think' or 'think harder' or even 'ultrathink'

## 0.2.41

- MCP server startup timeout can now be configured via MCP_TIMEOUT environment variable
- MCP server startup no longer blocks the app from starting up

## 0.2.37

- New /release-notes command lets you view release notes at any time
- `claude config add/remove` commands now accept multiple values separated by commas or spaces

## 0.2.36

- Import MCP servers from Claude Desktop with `claude mcp add-from-claude-desktop`
- Add MCP servers as JSON strings with `claude mcp add-json <n> <json>`

## 0.2.34

- Vim bindings for text input - enable with /vim or /config

## 0.2.32

- Interactive MCP setup wizard: Run "claude mcp add" to add MCP servers with a step-by-step interface
- Fix for some PersistentShell issues

## 0.2.31

- Custom slash commands: Markdown files in .claude/commands/ directories now appear as custom slash commands to insert prompts into your conversation
- MCP debug mode: Run with --mcp-debug flag to get more information about MCP server errors

## 0.2.30

- Added ANSI color theme for better terminal compatibility
- Fixed issue where slash command arguments weren't being sent properly
- (Mac-only) API keys are now stored in macOS Keychain

## 0.2.26

- New /approved-tools command for managing tool permissions
- Word-level diff display for improved code readability
- Fuzzy matching for slash commands

## 0.2.21

- Fuzzy matching for /commands
