# Claude Code

![](https://img.shields.io/badge/Node.js-18%2B-brightgreen?style=flat-square) [![npm]](https://www.npmjs.com/package/@anthropic-ai/claude-code)

[npm]: https://img.shields.io/npm/v/@anthropic-ai/claude-code.svg?style=flat-square

Claude Code is an agentic coding tool that lives in your terminal, understands your codebase, and helps you code faster by executing routine tasks, explaining complex code, and handling git workflows -- all through natural language commands. Use it in your terminal, IDE, or tag @claude on Github.

**Learn more in the [official documentation](https://code.claude.com/docs/en/overview)**.

<img src="./demo.gif" />

## Get started
> [!NOTE]
> Installation via npm is deprecated. Use one of the recommended methods below.

For more installation options, uninstall steps, and troubleshooting, see the [setup documentation](https://code.claude.com/docs/en/setup).

1. Install Claude Code:

    **MacOS/Linux (Recommended):**
    ```bash
    curl -fsSL https://claude.ai/install.sh | bash
    ```

    **Homebrew (MacOS/Linux):**
    ```bash
    brew install --cask claude-code
    ```

    **Windows (Recommended):**
    ```powershell
    irm https://claude.ai/install.ps1 | iex
    ```

    **WinGet (Windows):**
    ```powershell
    winget install Anthropic.ClaudeCode
    ```

    **NPM (Deprecated):**
    ```bash
    npm install -g @anthropic-ai/claude-code
    ```

2. Navigate to your project directory and run `claude`.

## Plugins

Anthropic's Claude Code plugins are developed in [claude-plugins-official](https://github.com/anthropics/claude-plugins-official). See the [plugins directory](./plugins/README.md) for more about plugins.

## Reporting Bugs

We welcome your feedback. Use the `/bug` command to report issues directly within Claude Code, or file a [GitHub issue](https://github.com/anthropics/claude-code/issues).

## Connect on Discord

Join the [Claude Developers Discord](https://anthropic.com/discord) to connect with other developers using Claude Code. Get help, share feedback, and discuss your projects with the community.

## Data collection, usage, and retention

When you use Claude Code, we collect feedback, which includes usage data (such as code acceptance or rejections), associated conversation data, and user feedback submitted via the `/bug` command.

### How we use your data

See our [data usage policies](https://code.claude.com/docs/en/data-usage).

### Privacy safeguards

We have implemented several safeguards to protect your data, including limited retention periods for sensitive information, restricted access to user session data, and clear policies against using feedback for model training.

For full details, please review our [Commercial Terms of Service](https://www.anthropic.com/legal/commercial-terms) and [Privacy Policy](https://www.anthropic.com/legal/privacy).
