# Security Policy
Thank you for helping us keep Claude Code secure!

## Reporting Security Issues

The security of our systems and user data is Anthropic's top priority. We appreciate the work of security researchers acting in good faith in identifying and reporting potential vulnerabilities.

Our security program is managed on HackerOne and we ask that any validated vulnerability in this functionality be reported through their [submission form](https://hackerone.com/4f1f16ba-10d3-4d09-9ecc-c721aad90f24/embedded_submissions/new).

## Anthropic Bug Bounty

Our Bug Bounty Program Guidelines are defined on our [HackerOne program page](https://hackerone.com/anthropic).
